Claude Sonnet 4 now supports 1M tokens of context

Claude Sonnet 4 now supports up to 1 million tokens of context—a 5x increase that lets you process entire codebases, synthesize extensive document sets, and build agents that maintain coherence across hundreds of tool calls.

  • ProductClaude apps
  • DateAugust 12, 2025
  • Reading time4 min
  • Share

Update: Now available on Google Cloud's Vertex AI (Aug 26, 2025)

Claude Sonnet 4 now supports up to 1 million tokens of context on the Anthropic API—a 5x increase that lets you process entire codebases with over 75,000 lines of code or dozens of research papers in a single request.

Long context support for Sonnet 4 is now in public beta on the Claude Developer Platform natively, and in Amazon Bedrock and Google Cloud’s Vertex AI.

Longer context, more use cases

With longer context, developers can run more comprehensive and data-intensive use cases with Claude, including:

  • Large-scale code analysis: Load entire codebases including source files, tests, and documentation. Claude can understand project architecture, identify cross-file dependencies, and suggest improvements that account for the complete system design.
  • Document synthesis: Process extensive document sets like legal contracts, research papers, or technical specifications. Analyze relationships across hundreds of documents while maintaining full context.
  • Context-aware agents: Build agents that maintain context across hundreds of tool calls and multi-step workflows. Include complete API documentation, tool definitions, and interaction histories without losing coherence.

API pricing

To account for increased computational requirements, pricing adjusts for prompts over 200K tokens:

Claude Sonnet 4 pricing on the Anthropic API
InputOutput
Prompts ≤ 200K$3 / MTok$15 / MTok
Prompts > 200K$6 / MTok$22.50 / MTok

When combined with prompt caching, users can reduce latency and costs for Claude Sonnet 4 with long context. The 1M context window can also be used with batch processing for an additional 50% cost savings.

Customer spotlight: Bolt.new

Bolt.new transforms web development by integrating Claude into their browser-based development platform.

“Claude Sonnet 4 remains our go-to model for code generation workflows, consistently outperforming other leading models in production. With the 1M context window, developers can now work on significantly larger projects while maintaining the high accuracy we need for real-world coding," said Eric Simons, CEO and Co-founder of Bolt.new.

Customer spotlight: iGent AI

London-based iGent AI is advancing the field of software development with Maestro, an AI partner that transforms conversations into executable code.

"What was once impossible is now reality: Claude Sonnet 4 with 1M token context has supercharged autonomous capabilities in Maestro, our software engineering agent at iGent AI. This leap unlocks true production-scale engineering—multi-day sessions on real-world codebases—establishing a new paradigm in agentic software engineering," said Sean Ward, CEO and Co-founder of iGent AI.

Get started

Long context support for Sonnet 4 is now in public beta on the Claude Developer Platform for customers with Tier 4 and custom rate limits, with broader availability rolling out over the coming weeks. Long context is also available in Amazon Bedrock and on Google Cloud's Vertex AI. We’re also exploring how to bring long context to other Claude products.

To learn more about Sonnet 4 and the 1M context window, see our documentation and pricing page.

Transform how your organization operates with Claude

Get the developer newsletter

Product updates, how-tos, community spotlights, and more. Delivered monthly to your inbox.

Please provide your email address if you'd like to receive our monthly developer newsletter. You can unsubscribe at any time.

Claude Sonnet 4 now supports 1M tokens of context | Claude by Anthropic