1M context is now generally available for Opus 4.6 and Sonnet 4.6
Standard pricing now applies across the full 1M window for both models, with no long-context premium. Media limits expand to 600 images or PDF pages.
Claude Opus 4.6 and Sonnet 4.6 now include the full 1M context window at standard pricing on the Claude Platform. Standard pricing applies across the full window — $5/$25 per million tokens for Opus 4.6 and $3/$15 for Sonnet 4.6. There's no multiplier: a 900K-token request is billed at the same per-token rate as a 9K one.
What's new with general availability:
- One price, full context window. No long-context premium.
- Full rate limits at every context length. Your standard account throughput applies across the entire window.
- 6x more media per request. Up to 600 images or PDF pages, up from 100. Available today on Claude Platform natively, Microsoft Foundry, and Google Cloud’s Vertex AI.
- No beta header required. Requests over 200K tokens work automatically. If you're already sending the beta header, it's ignored so no code changes are required.
1M context is now included in Claude Code for Max, Ultra, Team, and Enterprise users with Opus 4.6. Opus 4.6 sessions can use the full 1M context window automatically, meaning fewer compactions and more of the conversation kept intact. 1M context previously required extra usage.
Long context that holds up
A million tokens of context only matters if the model can recall the right details and reason across them. Opus 4.6 scores 78.3% on MRCR v2, the highest among frontier models at that context length.

That means you can load an entire codebase, thousands of pages of contracts, or the full trace of a long-running agent — tool calls, observations, intermediate reasoning — and use it directly. The engineering work, lossy summarization, and context clearing that long-context work previously required are no longer needed. The full conversation stays intact.
“Claude Code can burn 100K+ tokens searching Datadog, Braintrust, databases, and source code. Then compaction kicks in. Details vanish. You're debugging in circles. With 1M context, I search, re-search, aggregate edge cases, and propose fixes — all in one window.”
“Before Opus 4.6's 1M context window, we had to compact context as soon as users loaded large PDFs, datasets, or images — losing fidelity on exactly the work that mattered most. We've seen a 15% decrease in compaction events. Now our agents hold it all and run for hours without forgetting what they read on page one.”
“Opus 4.6 with 1M context window made our Devin Review agent significantly more effective. Large diffs didn't fit in a 200K context window so the agent had to chunk context, leading to more passes and loss of cross-file dependencies. With 1M context, we feed the full diff and get higher-quality reviews out of a simpler, more token-efficient harness.”
“Eve defaults to 1M context because plaintiff attorneys' hardest problems demand it. Whether it's cross-referencing a 400-page deposition transcript or surfacing key connections across an entire case file, the expanded context window lets us deliver materially higher-quality answers than before.”
“Scientific discovery requires reasoning across research literature, mathematical frameworks, databases, and simulation code simultaneously. Claude Opus 4.6’s 1M context and expanded media limits let our agentic systems synthesize hundreds of papers, proofs, and codebases in a single pass, helping us dramatically accelerate fundamental and applied physics research.”

“With Claude's 1M context, an in-house lawyer can bring five turns of a 100-page partnership agreement into one session and finally see the full arc of a negotiation. No more toggling between versions or losing track of what changed three rounds ago.”
“Large-scale production systems have endless context, and production incidents can get very complex. With Claude's 1M context window, we are able to keep every entity, signal, and working theory in view from first alert to remediation without having to repeatedly compact or compromise the nuances of these systems.”
“We raised our Opus context window from 200k to 500k and the agent runs more efficiently — it actually uses fewer tokens overall. Less overhead, more focus on the goal at hand.”
“Real-world spreadsheet tasks require deep research and complex multi-step plans. Claude's 1M context window let’s us maintain task adherence and attention to detail.”
Getting started
1M context is available today on the Claude Platform natively and through Amazon Bedrock, Google Cloud’s Vertex AI, and Microsoft Foundry. Claude Code Max, Ultra, Team, and Enterprise users on Opus 4.6 will default to 1M context automatically.
See our documentation and pricing for details.