A field guide to Claude Fable 5: Finding your unknowns

  • ProductClaude Code
  • DateJuly 6, 2026
  • Reading time2 min
  • Share

When working with Claude Code, I’m often reminded of the difference between the map and the territory.

The map, a representation of the work to be done, is my prompts and skills and context, it’s what I give Claude. The territory is where the work needs to happen, the codebase, the real world, its actual constraints.

The difference between the map and the territory is what I call unknowns. When Claude runs into an unknown, it needs to make a decision based on its best guess of what I want. The more work being done, the more unknowns Claude might run into.

Claude Fable is the first model where I find the quality of the work is bottlenecked by my ability to clarify its unknowns.

Importantly, just planning ahead isn’t always enough. You can find unknowns deep in implementation, or your unknowns may point you to the fact that you should actually be solving the problem in a different way altogether.

I’ve found that working with Fable is an iterative process of discovering my unknowns before, during, and after implementation.

Knowing your unknowns

What are your unknowns? When I come to Claude with a problem I tend to break it down in 4 ways:

  • Known Knowns: This is essentially what is in my prompt. What do I tell the agent that I want?
  • Known Unknowns: What haven't I figured out yet, but I’m aware that I haven’t?
  • Unknown Knowns: What's so obvious I’d never write it down, but would recognize it if I saw it?
  • Unknown Unknowns: What haven't I considered at all? What knowledge am I not aware of? Do I know how good something can be?

The best agentic coders have relatively few unknowns. Watching someone like Boris or Jarred prompt, it is obvious to me that they know what they want in-detail. They are deeply in-sync with both the codebase and the model behaviors.

But they also assume unknowns. In many ways, reducing and planning for your unknowns is the skill of agentic coding. But luckily, this is a skill you can improve at, by working with Claude.

Help Claude help you

Instructing Claude is a delicate balance. If you are too specific, Claude will follow your instructions even when a pivot may be more appropriate. If you are too vague, Claude will often make choices and assumptions based on industry best practices that may not be a fit for your task.

When you don’t account for your unknowns, you fail both ways. You don't know when the path will be filled with obstacles, and you don’t know when the path will be clear, but you still want Claude to veer.

Claude can help you discover your unknowns faster. It can search through your codebase and the internet extremely quickly, and it knows much more about the average topic than you. It can also iterate from failure faster.

The most important part of this process is to give Claude context about your starting point. For example, tell it where you are in your thought process; disclose your experience with the problem and codebase; and let it work with you like a thought partner.

In this article I detail some of the patterns I use to uncover these unknowns including:

Pre-implementation:

  • Blind spot pass
  • Brainstorms and prototype
  • Interviews
  • References
  • Implementation plan

During implementation:

  • Implementation notes

Post implementation

  • Pitches and explainers
  • Quizzes

Pre-implementation

Blind Spot Pass

When starting work, one of the most useful things you can do is understand your blind spots. For example, if you’re writing a feature in a new part of the codebase, or using Claude to help you with unfamiliar work like iterating on a design, you’re likely to have a lot of unknown unknowns.

You may not know what questions to ask, what good looks like, what historical work has been done, or what potholes to avoid.

In these situations, you can ask Claude to help you find your unknown unknowns and explain them to you. I like to use the literal words “blind spot pass” and “unknown unknowns.” Giving it context on who you are and what you know is usually important for Claude to understand the best way to start collaborating with you.

Example prompts:

  • “I'm working on adding a new auth provider but I know nothing about the auth modules in this codebase. Can you do a blind spot pass to help me figure out my relevant unknown unknowns and help me prompt you better.”
  • “I don’t know what color grading is but I need to grade this video. Can you teach me to understand my unknown unknowns about color grading, so that I can prompt better?”

Brainstorms and prototypes

When I’m working in an area with a lot of unknown knowns, involving criteria I only know to define when I see it, I like to ask Claude to brainstorm and prototype with me.

It’s extremely valuable to identify and verbalize unknown knowns early during prototyping, because finding them out during implementation can be (relatively) expensive. Small changes in a feature or spec can cause drastically different implementations in code, and it can be more difficult for your agent to revert previous changes.

For example, you may just want to see how a button added to a frame looks without having to wire up a backend route or maintain additional state in the frontend.

Another example is visual design, which for me, is something that is difficult to articulate, but I know what I want when I see it. In these cases, I’ll ask for several design approaches to an artifact.

I also start almost every coding session with an exploration or brainstorming phase. This helps me start with intent to define the project’s scope. Claude often finds high-value approaches I would have missed, and sometimes misses the forest through the trees. Brainstorming prevents me from setting too narrow or too wide a scope.

Example prompts:

  • "I want a dashboard for this data but I have no visual taste and don't know what's possible. Make me an HTML page with 4 wildly different design directions so I can react to them.”
  • “Before wiring anything up, make a single HTML file mocking the new editor toolbar with fake data. I want to react to the layout before you touch the real app."
  • "Here's my rough problem: users churn after onboarding. Search the codebase and brainstorm 10 places we could intervene, from cheapest to most ambitious. I'll tell you which ones resonate."

Interviews

Once I’ve done sufficient brainstorming, I likely still have unknowns.

In this case, I ask Claude to interview me about any unknowns or ambiguities. When asking Claude to interview you, try and give it context about your problem to guide its questions.

‍Example prompt:

  • "Interview me one question at a time about anything ambiguous, prioritize questions where my answer would change the architecture."

References

Sometimes you can’t describe what you want in detail. For example, you might not have the language or it might be so complicated that it would take you quite a while.

In this case, the best approach is a reference. While you can include diagrams, documentation or pictures, the absolute best reference is source code.

If you have a library that implements something in a certain way or a design component you really like, just point Fable at the folder and tell it what to look for, even if it’s in a different language. This provides Claude much richer detail around the markup and structure, compared to for example a screenshot.

Example prompts:

  • "This Rust crate in vendor/rate-limiter implements the exact backoff behavior I want. Read it and reimplement the same semantics in our TypeScript API client."

Implementation Plans

When I think I’m ready to implement, I tend to ask Claude to put together an implementation plan for me to review. The plan focuses on the parts that might be most likely to change such as data models, type interfaces, or UX flows. This allows Claude to surface things I might actually need to alter.

Example prompt:

  • "Write an implementation plan in HTML, but lead with the decisions I'm most likely to tweak with: data model changes, new type interfaces, and anything user-facing. Bury the mechanical refactoring at the bottom, I trust you on that part."

During implementation

Implementation notes

Once I am satisfied with my plan, I make a new session and pass any artifacts to the prompt. This gives Claude a fresh context window but with all of the information it compiled from your planning. For example, I might pass in a spec file and a prototype and ask an agent to implement it.

But the truth is that no matter how much planning you do, there are always unknown unknowns lurking. The agent may find during its work that it needs to take a different tack due to an edge case it found in the code.

I ask Claude Code to keep a temporary ‘implementation-notes.md’ (or .html) file where it keeps track of decisions it makes so we can learn for our next attempt.

Example prompt:

  • "Keep an implementation-notes.md file. If you hit an edge case that forces you to deviate from the plan, pick the conservative option, log it under 'Deviations', and keep going."

Post implementation

Pitches and explainers

One of the most important parts of shipping something is getting buy-in and approvals. Building pitch and explainer artifacts in the final document helps:

  • Accelerate understanding when reviewers start with the same unknowns you did
  • Accelerate approvals when experts want to see you accounted for the unknowns and common failure points they would have anticipated

Example prompt:

  • "Package the prototype, the spec, and the implementation notes into a single doc I can drop in Slack to get buy-in. Lead with the demo GIF."

Quizzes

After a long working session, Claude might have accomplished a lot more than I realized. Reading the code diffs can only give me a light understanding of what happened, since much of the behavior will depend on existing code paths.

Asking Claude to quiz me about the change after giving me a bunch of context helps me understand what happens. I only merge after I pass the quiz perfectly.

Example prompt:

  • “I want to make sure I understand everything that's happened in this change. Give me an HTML report on the changes for me to read and understand with context, intuition, what was done, etc. and a quiz at the bottom on the changes that I must pass.”

How this comes together: launching Fable

The launch video for Fable was edited end-to-end using Claude Code. This was a new domain for me and I’m by no means an expert.

So I started with what I did know. I knew that Claude could use code to edit videos and transcribe them, but I wasn’t sure if it was accurate enough. I then asked Claude to explain to me how transcription like Whisper worked, and whether I would be able to accurately cut out things like ums or large pauses using ffmpeg.

I wanted Claude to create a UI that was timed with the words I was saying, but wasn’t sure it was possible so I asked Claude to create a prototype video using Remotion and a transcription to see if it would work.

Finally, the video itself looked a bit muted, which I knew was the result of color grading but I didn’t really know what color grading was. My first pass attempt was to try and get Claude to do a few variations to pick, but I realized that I didn’t know what “good” looked like when it came to color grading. So instead, I asked Claude to teach me about color grading to discover my unknowns.

Matching the Map and Territory

The better models get, the more you can achieve with the right approach. When a long-horizon task comes back wrong, it's likely you need to spend more time defining your unknowns or creating an implementation plan that allows for you and Claude to adapt through them.

Every explainer, brainstorm, interview, prototype, and reference is a cheap way to find out what you didn't know before it gets expensive to fix.

So start your next project by asking Claude to help you find your unknowns.

For the context side of working with Fable-generation models, see the new rules of context engineering.

This article was written by Thariq Shihipar, member of technical staff, Anthropic.

Transform how your organization operates with Claude

Get the developer newsletter

Product updates, how-tos, community spotlights, and more. Delivered monthly to your inbox.

Please provide your email address if you'd like to receive our monthly developer newsletter. You can unsubscribe at any time.