New capabilities for building agents on the Anthropic API

Claude now offers code execution, MCP server connections, file storage, and extended prompt caching through the API—giving developers powerful tools to build agents that analyze data, connect to external systems, and maintain context for longer periods of time.

  • ProductClaude Platform
  • DateMay 22, 2025
  • Reading time7 min
  • Share

Today, we're announcing four new capabilities on the Anthropic API that enable developers to build more powerful AI agents: the code execution tool, MCP connector, Files API, and the ability to cache prompts for up to one hour.

Building better AI agents

Together with Claude Opus 4 and Sonnet 4, these beta features enable developers to build agents that execute code for advanced data analysis, connect to external systems through MCP servers, store and access files efficiently across sessions, and maintain context for up to 60 minutes with cost-effective caching—without building custom infrastructure.

For example, a project management AI agent can use the MCP connector with Asana to reference tasks and assign work, upload relevant reports via the Files API, analyze progress and risks with the code execution tool, and maintain full context throughout—all while keeping costs down through extended prompt caching.

These capabilities join existing features like web search and citations as part of a comprehensive toolkit for building AI agents. Read on to explore each new capability in detail.

Code execution tool

We're introducing a code execution tool on the Anthropic API, giving Claude the ability to run Python code in a sandboxed environment to produce computational results and data visualizations. This transforms Claude from a code-writing assistant into a data analyst that can iterate on visualizations, clean datasets, and derive insights directly within API calls.

With the code execution tool, Claude can load datasets, generate exploratory charts, identify patterns, and iteratively refine outputs based on execution results—all within a single interaction. This means that Claude can handle complex analytical tasks end-to-end, rather than just suggesting code for you to run separately.

Key use cases include:

  • Financial modeling: Generate financial projections, analyze investment portfolios, and calculate complex financial metrics.
  • Scientific computing: Execute simulations, process experimental data, and analyze research datasets.
  • Business intelligence: Create automated reports, analyze sales data, and generate performance dashboards.
  • Document processing: Extract and transform data across formats, generate formatted reports, and automate document workflows.
  • Statistical analysis: Perform regression analysis, hypothesis testing, and predictive modeling on datasets.

Organizations receive 50 free hours of usage with the code execution tool per day, then pay $0.05 per hour per container for additional usage. Explore the documentation to learn more about pricing.

MCP connector

The MCP connector on the Anthropic API enables developers to connect Claude to any remote Model Context Protocol (MCP) server without writing client code.

Previously, connecting to MCP servers required building your own client harness to handle MCP connections. Now, the Anthropic API handles all connection management, tool discovery, and error handling automatically. Simply add a remote MCP server URL to your API request and you can immediately access powerful third-party tools, dramatically reducing the complexity of building tool-enabled agents.

When Claude receives a request with MCP servers configured, it automatically:

  • Connects to the specified MCP servers
  • Retrieves available tools
  • Reasons about what tool to call and what arguments to pass
  • Executes tool calls agentically until a sufficient result is achieved
  • Manages authentication and error handling
  • Returns the enhanced response with integrated data

The growing ecosystem of remote MCP servers means you can easily add capabilities to your AI applications without building one-off integrations. You can integrate with any remote MCP server, including those from Zapier and Asana. See more remote MCP servers in our documentation.

Files API

The Files API simplifies how developers store and access documents when building with Claude. Instead of managing file uploads in every request, you can now upload documents once and reference them repeatedly across conversations.

This streamlines development workflows, particularly for applications that need to work with large document sets such as knowledge bases, technical documentation, or datasets.

The Files API will integrate with the code execution tool, enabling Claude to access and process uploaded files directly during code execution and produce files such as charts and graphs as part of the response. This means developers can upload a dataset through the Files API once, then have Claude analyze it across multiple sessions without re-uploading.

Extended prompt caching

Developers can now choose between our standard 5-minute time to live (TTL) for prompt caching or opt for an extended 1-hour TTL at an additional cost—a 12x improvement that can reduce expenses for long-running agent workflows. With extended caching, customers can provide Claude with extensive background knowledge and examples while reducing costs by up to 90% and latency by up to 85% for long prompts.

This makes it practical to build agents that maintain context over extended periods, whether they're handling multi-step workflows, analyzing complex documents, or coordinating with other systems. Long-running agent applications that previously faced prohibitive costs can now operate efficiently at scale.

Getting started

All of these features are now available in public beta on the Anthropic API. Visit our documentation to learn more or watch the keynote from our developer conference to see these capabilities in action.

Transform how your organization operates with Claude

Get the developer newsletter

Product updates, how-tos, community spotlights, and more. Delivered monthly to your inbox.

Please provide your email address if you'd like to receive our monthly developer newsletter. You can unsubscribe at any time.