Agent identity in Claude Tag: a new access model for autonomous, team-wide AI

How Claude Tag’s agent identity access model works, and best practices for configuring it in your team’s workspace.

For an AI agent to do its best work on a human-agent team, it needs access to the same tools, documents, and context humans have.

In a “single player” AI experience (where one person chats with one assistant), that’s straightforward: you connect your own accounts and the agent acts on your behalf. But in a “multiplayer” AI experience like Claude Tag, Claude sits in a shared channel alongside many people at once, and it draws on the tools and context that belong to the workspace, rather than any one individual.

To make multiplayer experiences work, Claude needs its own accounts for those tools, set up by an admin and tied to the workspace. We call this access model agent identity.

In this post, we explain how agent identity works, how it moves permissions from per-user to per-channel, and how to scope it well in your own workspace.

Why “act as the user” breaks down

When you use AI as a personal assistant, you can connect platforms like Google Drive, GitHub, and your calendar, and let the model use your access permissions to read and write in them.

This model doesn’t work for Claude Tag for two reasons:

  • Increasing agent autonomy. The length of a task that an AI agent can reliably complete on its own has been doubling roughly every four months. Agents now schedule their own tasks for later and respond to events long after the person who asked has logged off. While users set up routines that trigger them to act given certain situations, the agent works largely autonomously.
  • Multiplayer teams. Claude Tag places Claude in shared spaces where teams are already working—e.g., a channel where three engineers and a PM are debugging together. But when more than one person is steering, whose permissions apply? There’s no single choice of person that’d be right all of the time. This gives admins the ability to define what an agent can do in Slack independent from the humans involved, and a distinct tracking of what is done in Slack.

Claude acts as itself

In a channel where Claude Tag is active, Claude isn’t acting on behalf of a single user. It has its own account in each system it touches: it posts in Slack as the Claude app, opens pull requests as the Claude GitHub App, and queries your warehouse under a service account provisioned by an admin.

And because there are no personal user credentials in play, a shared channel can never become a side door into someone’s private documents.

Inheriting permissions

In the agent identity model, admins define an identity—the baseline set of connections and skills Claude holds everywhere—at the workspace level, and every channel inherits it by default. Then, where it makes sense, they can override it at the channel level, such as by granting the engineering channel access to GitHub and the data warehouse, or confining a CRM connection to a single private channel.

In addition to credentials, admins also define:

  • Repository access: which repos Claude can read and write to.
  • Connectors: the tools and API keys that Claude uses to do its job. Across an organization, different API keys can connect to the same service at different permission levels (e.g., Claude might be given read-only warehouse access in a general channel, and write access in the data team’s private one).
  • Skills and plugins: folders of instructions, scripts, and resources Claude loads dynamically to improve performance on specialized tasks.
  • Standing instructions: custom instructions and context for each channel.

Because this model works around distinct Claude identities, revoking the identity ends Claude’s access everywhere that the identity was used. This takes much less effort to manage than auditing individual agent actions across dozens of user accounts.

How the agent identity model works

Agent identity replaces the question “what can this user do?” with “what can this agent do in this compartment?” That’s a departure from per-user Access Control Lists: it means that a channel member without direct access to the repo can ask Claude to read that repo, if the channel’s profile grants Claude that permission.

This is unusual, but we think it is a necessary step toward an access model that works for autonomous, multiplayer agents. Below, we sketch out how to think about setting those boundaries.

How identity boundaries work

Claude Tag creates a distinct identity for each private channel; public channels in a workspace share a workspace-level identity. Claude's identity in a legal channel can't reach code that wasn't granted there, and its identity in an engineering channel can't read legal documents that weren't granted there. Memory and access respect those boundaries: what Claude learns in a private channel never appears in the wider workspace.

The identity belongs to the channel, so anyone in it can tag Claude by default, and admins can scope each channel's profile to the least-privileged member. On Enterprise plans, role-based access control lets admins go further and decide which members can invoke Claude at all, so a channel governs both what the agent can reach and who can ask.

Broad default access to tools and context

How teams scope Claude's tool access in Claude Tag: broad, low-risk integrations run in shared channels under an agent identity, while personal or team-specific tools stay in DMs and run as the user.

Running Claude Tag inside Anthropic, we found that its value compounds with tool and context access. Each connected system makes every other one more useful, because Claude can combine context across them—pulling a thread from Slack, a doc from Drive, a ticket from a tracker, and a query from a warehouse into one answer that no single tool could provide.

The teams that get the most out of Claude are the ones that grant it generous access from the start, and pare access back depending on their organization’s admin preferences. Agent identity gives admins broad enough scope for Claude to do useful cross-system work, with boundaries firm enough that the access never travels somewhere it wasn’t granted. Our advice is to start with a baseline profile in a few channels, read the audit trail, and then extend access where the work justifies it, one deliberate grant at a time.

For organizations that require even more granularity, admins can disable Claude Tag in specific channels. Admins can also apply role-based access controls (RBAC) to limit access to Claude Tag to specific users.

Direct messages

With Claude Tag, direct messages work differently than in shared channels. DMs run on users’ individual claude.ai accounts—their connectors, credentials, and name on the result. This makes DMs the right place to work with Claude on tasks and with tools that should never live in a channel, like email drafts or software only you have a license for.

Security and audit

When an admin adds a connection to a channel's profile, the credential is stored independently and mapped to that channel's identity, then injected at the network boundary at request time. Outbound traffic to any host an admin hasn't allowed is blocked outright. On the audit side, every routine, memory write, and network call made with agent credentials is recorded, and because Claude acts under its own service accounts, those actions also land in each connected system's own logs.

What’s next

Agent identity is the foundation of Claude Tag's access model. In the future, we plan to strengthen Claude Tag’s security offerings to include just-in-time credential grants—so that a user can approve a single sensitive action in the moment without permanently widening the agent's scope—and an identity-aware overlay for organizations with more complex clearance structures. This will add user-level checks on top of an agent’s scope, so Claude only acts when both the channel's profile and the requesting user's own permissions allow it.

The shift from single player to multiplayer AI in products like Claude Tag makes long-running, team-based work possible. Agent identity ensures that Claude’s access to tools is broad enough to be useful, but scoped enough to be secure at enterprise scale.

Learn more about Claude Tag.

This article was written by Noah Zweben, a member of technical staff on the Claude Code team.

Transform how your organization operates with Claude

Get the developer newsletter

Product updates, how-tos, community spotlights, and more. Delivered monthly to your inbox.

Please provide your email address if you'd like to receive our monthly developer newsletter. You can unsubscribe at any time.