Agent observability on the Claude Platform

Announcing OpenTelemetry traces from Claude Managed Agents, the Messages API, and Anthropic SDKs on the Claude Platform.

  • Date October 14, 2026
  • Reading time 3 min
  • Share

You can now send OpenTelemetry (OTel) traces from Claude Managed Agents, the Messages API, and Anthropic SDKs to any OTel tool, and follow each step your agents take. If you already send Claude Code or Cowork traces to your observability tool, the agents you build on the Claude Platform can also show up in the same place.

Trace agents with OpenTelemetry

Trusting an agent with more access starts with tracing its model calls, tool use, and MCP server calls. Review its traces, then widen its access as it proves reliable.

Add a destination in the Claude Console, and every agent turn, model call, and tool use arrives in your observability tool as a standard OpenTelemetry trace, with latency, tokens, and IDs.

How OpenTelemetry traces work

Works with your observability tools

Claude traces follow the OpenTelemetry GenAI semantic conventions, so data from Claude and other providers works in the same tools and dashboards.

Claude traces also work with any other OpenTelemetry tool that accepts a standard OTLP endpoint.

Get started

OpenTelemetry traces on the Claude Platform is available in public beta. Managed Agents and the Messages API need a destination in the Claude Console, while Anthropic SDKs export traces automatically.

See the docs to get started.

Transform how your organization operates with Claude

Get the developer newsletter

Product updates, how-tos, community spotlights, and more. Delivered monthly to your inbox.

Please provide your email address if you'd like to receive our monthly developer newsletter. You can unsubscribe at any time.