Agent view in Claude Code

  • Product Claude Code
  • Date May 11, 2026
  • Reading time 3 min
  • Share

Today we're introducing agent view in Claude Code: one place to manage all your Claude Code sessions.

When running agents in parallel before, you've probably had to manage multiple terminal tabs, a tmux grid, and an overloaded mental ledger of what you need to tackle next.

With agent view in Claude Code, you can kick off new agents, send them to the background, and jump in only when Claude needs you. See at a glance which agents are waiting on you, which are still working, and which are done, so you can easily steer many all at once.

How it works

Agent view improves visualizing and interacting with your Claude Code sessions in the CLI.

See everything at once

Press the left arrow from any session or run claude agents from the terminal to open agent view. Each row shows the session, whether it needs your input, the contents of its last response, and when you last interacted with it.

Peek and reply without leaving

Select a session to peek at the last turn. If a session is waiting on a decision, answer inline and the session picks back up. Press enter to attach directly to sessions where you want to explore the full transcript.

Background anything

Lastly, users can take any existing session and add it to agent view using /bg or skip the foreground entirely using claude --bg [task] to launch a fresh session.

How developers are using agent view

A few patterns we have seen from early users:

  • Scaling the number of concurrent sessions: Dispatch several ideas at once, each optionally paired with a skill, and return to a list of pull requests ready for review.
  • Manage long running agents: PR babysitters, dashboard updaters, and other looping jobs show their next run time right in the list.
  • Navigate between separate sessions: When you’re in the middle of a session, press the left arrow, start a related task or quick codebase question, then arrow right back into what you were doing. Peek shows the answer when it lands.
  • See what shipped: Status indicators on each row plus the title in peek make it easy to scan which sessions produced a PR.

Getting started

Agent view is available today as a Research Preview on Pro, Max, Ultra, Team, Enterprise, and Claude API plans. Opt-in by running claude agents. Usual rate limits apply. See the docs for more information.

Transform how your organization operates with Claude

Get the developer newsletter

Product updates, how-tos, community spotlights, and more. Delivered monthly to your inbox.

Please provide your email address if you'd like to receive our monthly developer newsletter. You can unsubscribe at any time.