Agentic coding is straining CI. Here’s how we scaled test impact analysis at Anthropic

Our CI job volume increased 25x over 6 months. We patched our test selection service three times before finding a sustainable solution.

  • Product Claude Code, Claude Enterprise, Claude Tag
  • Author Sachin Malhotra
  • Date September 14, 2026
  • Reading time 10 min
  • Share

AI is evolving CI

Anthropic engineers on average ship 8x as much code per quarter as they did from 2021-2025. Claude authors 80% of that code and it also plays a large role in reviewing and approving PRs as well.

Writing code is no longer the constraint, and once PR review gets accelerated, CI starts feeling the pressure.

On top of that, the amount of tests across our codebase grew 10x and we added a nominal amount of engineers. This all led to a 25x increase in CI jobs over a six month period (in case you are trying to do the math, not every test runs on every PR as I will explain).

This threatened to overload our test impact analysis service several times. To avoid becoming the next bottleneck, we blew up the whole thing and reimagined what the service's architecture looks like. But getting there was a bumpy path that started with three quick fixes, which lasted 70 days, then 29 days, and then less than a day respectively.

Scaling CI is a challenge more engineering teams are likely to soon face as agents continue to accelerate code generation and review. For the companion piece on merges, see Redesigning source control at Anthropic. I anticipate horizontally scaled test selection architecture will become industry standard as teams running agents create both more PRs and more tests.

In this article, I’ll discuss how we scaled our test impact analysis service at Anthropic and the lesson I learned the hard way: always plan for the exponential. The specific scaling techniques–buying bigger machines, parallelizing processes, or restarting the service (yeah, this one still works surprisingly well) – are common and not the insights to take from this article.

The point is that each of these techniques bought a fraction of the time they did a year ago. On the other hand, overhauling and completely redesigning a service also takes a fraction of the time and is much more sustainable now that writing code is no longer the bottleneck.

The more you can anticipate this strain and plan how your architecture will evolve with it, the less time you will waste on half-measures.

The test impact analysis architecture

Many of my peers work at organizations where every test is still run on every change. This works up to a point, but doesn’t scale: CI gates get increasingly long, expensive, and untrustworthy.

Additionally, humans are great at determining which test failures don’t apply to them while agents will require more context and direction. When they get a specific set of valid tests, they can self-verify and iterate more effectively.

At Anthropic, we built a deterministic test impact analysis or test selection service that determines which tests run on each change based on past performance and package relevance. This isn’t an uncommon practice, and there is a category of vendors with offerings in this area.

Our service depends on two deterministic components staying in sync:

  • A “listener” records the test results from every CI run.
  • A “selector” reads the test result history and determines which tests run on which opened PRs.

This is effective, but when there are multiple CI jobs running every second, the listener starts to increasingly fall behind the PR queue. For an AI-native SDLC, a small lag can have a big impact. For example, 20 minutes of listener lag can translate into tens of thousands of test updates not being applied to the selector.

  • If a bad change gets merged, then a test will start failing for everyone else causing multiple unnecessary investigations.
  • If a dependency starts flaking, then flaky reds start blocking merges.
  • If a test gets fixed or a new one gets added, it won't run until the listener catches up risking a regression.

All of this ran as a single process because keeping a running history per test meant a single writer needed to apply the results. This v0 design prevented us from being able to horizontally shard.

The bumpy road to redesign

By October of last year the service was already showing signs of strain, and we got paged two days straight.

Patch 1: A bigger machine

The first fix was easy: we doubled the cores running the service. We also knew it would be fleeting.

Conversation recreated. Based on real events.

Even when the trend line was clear, ownership was murky. No one wanted to own another piece of infrastructure. Also, the CI team had bigger fish to fry.

Patch 2: Sharding

At this point we were getting paged pretty frequently by the lag building up in the listener of this service. To drive some long-term fixes, I started a long-running session in an internal version of Claude Tag dedicated to monitoring the service. Anytime the listener lag would get more than 50,000 jobs behind, Claude would ping me and resume our conversation on next steps.

This would go on for months, and it was helpful not having to constantly remind it of past efforts or context. Claude often argued for an overhaul, but we usually settled on another patch.

Verbatim conversation on an internal version of Claude Tag with some redactions.

In February, the exponential growth of CI jobs started to strain the service once again. This time, we decided to parallelize.

The listener didn’t need a single writer to order test results correctly, it needed a single writer per package to order the test results for each section of our codebase correctly. Claude generated the code for us to split each package’s state into a shard with its own worker.

We also knew this fix would be fleeting, but we didn’t realize it would only buy us 29 days.

Patch 3: Daily restarts

In March, the process reached its memory limit by mid-afternoon on most weekdays. Again, we looked for quick fixes but:

  • We only found four bugs.
  • Swapping the memory allocator as a quick-hack did nothing. We were trying to optimize garbage collection but that wasn’t really the solution.
  • We didn’t want to risk memory profiling a singleton already under a heavy load.
  • Restarting bought us less than a day.

We also discovered daily restarts were resulting in the service gradually falling further behind. When it fell behind for more than an hour, which happened several times, a ton of job results weren’t recorded by the listener.

To be clear, this doesn’t mean CI never ran on those PRs, or that untested code was pushed to production. What it meant was that the listener didn’t pick up some results, which meant our test-selection component was using stale data to decide what to run and what not to on PRs. Mostly this translated into us running tests that were already super flaky or widespread-failing across the board.

The redesign

It was (past) time to redesign the service, and we took Claude’s advice: we gave the test selection service a database, or an in-memory data store to be exact. By doing so, we effectively offloaded a huge chunk of in-memory processing that the singleton used to do.

Now, any listener worker can process any result, append it to a journal in the in-memory store, and move on without holding anything in memory - stateless and hence, horizontally scalable. A small separate consumer process rolls the journal up into per-test history every few seconds, and the selector can look up relevant result history quickly.

This distributed architecture is more expensive to run, but it is much easier to scale and memory profile than a shaky singleton. This project took three weeks for a single engineer. A year ago it would have been closer to a quarter.

Queued, unprocessed job-result events, hourly max. Before: a backlog built up most days and grew week over week. After cutover and tuning: flat.

There was some fine tuning (sizing the journal and number of workers) which Claude did largely autonomously, but our service has remained stable since.

What I would do differently

If I was sent back in time to October 2025, I would have approached this and other projects differently with what I now know.

The first difference is that I would account for the AI exponential. CI jobs increase exponentially as the average number of agents per engineer rises and as accelerated PR approval becomes more sophisticated.

This has changed the shape of PRs over time at Anthropic as Claude prefers smaller, more granular PRs (another good reason not to run every test against every PR). This has translated into more CI jobs in a given day. Also, the activity level floor is raised as agents push overnight and on weekends, but it remains bursty as human engineers still drive and approve a significant amount of PRs.

My advice to engineering teams is, whether you build or buy, assume your architecture will be at a 25x load within two quarters. Over-engineering as a concept is starting to slightly fade away, or at least the bar is moving much higher. You can now start to account for 10-20x the perceived scale in your v0 designs as long as your budget allows for it.

Instrument your services to act as Claude’s eyes and ears. It allows Claude to hill-climb and fix problems incrementally much better and faster than we could manually. In particular, ensure that the same number of CI jobs coming in equals the same going out.

Keep state out of the process from the start. I’d also avoid running any critical service as a single instance unless you can measure it and any canary changes. CI is evolving too quickly to proceed any other way.

Additional CI resources

I’ve also written how we accelerated CI on call using Claude Tag.

Transform how your organization operates with Claude

Get the developer newsletter

Product updates, how-tos, community spotlights, and more. Delivered monthly to your inbox.

Please provide your email address if you'd like to receive our monthly developer newsletter. You can unsubscribe at any time.