Agents you can coach: how Asana builds human-agent teams with Claude

Arnab Bose, Chief Product Officer at Asana, on how Asana runs AI agents as teammates with scoped roles, shared memory, and work that everyone can see.

‍

  • Product Claude Platform
  • Authors Aleksandra Todorova, Kristen Swanson
  • Date September 29, 2026
  • Reading time 15 min
  • Share

This is the third post in our series on building human-agent teams. The first shared what we’ve learned working with multiplayer AI at Anthropic. The second shared how Slack turns workplace conversation into the context agents need. This one looks at what changes when agents operate on the same platform where teams work.

Years before they introduced AI agents, teams at Asana were iterating on ways to encode structure and accountability into how teams work together. They ultimately built the Work Graph® model, which maps out every task, project, goal, and conversation on a web of relationships, with defined owners, contributors, and dependencies.

When they started building AI agents, they decided that rather than adding new context structures for AI, agents would operate within this same model. They would have defined roles, be assigned tasks, read and write messages, and show up in activity feeds alongside human collaborators—with additional safeguards around what agents can access, and share.

We talked with Arnab Bose, Asana’s Chief Product Officer, about how Asana’s own teams use Claude and work alongside these agents, where Claude models power complex tasks: how each agent gets its role and access, who trains it, how work stays visible to everyone, and the types of jobs agents have on human-agent teams at Asana.

Think through and structure your work before agents act on it

For Asana employees, Claude is the default AI tool, connected to the platforms employees use to work, including Google Drive, Slack, and of course, Asana.

"A person makes sense of their day by taking unstructured data, an idea they have, a conversation in Slack, a meeting recording in Zoom, a Databricks report, information from Google Docs,” Arnab says. “They talk it through with Claude, and then they can pump all of that into the structure that Asana provides with projects and tasks." Once the structure is in place, agents can act on it, with the three capabilities we described in the first post of this series, Building effective human agent teams: persistent memory, their own credentials, and shared context.

How to put this into practice:

  • Start with your own ideas. Bring the unstructured pieces of your day, an idea, a Slack conversation, or notes spread across docs, to Claude.
  • Debate and discuss with Claude. Use it as a thinking partner: talk the idea through until the next steps are clear.
  • Log the actionable items to the Work Graph. Move what's actionable into projects and tasks, where agents and colleagues can pick it up.

Give every agent a role and the tools and access it needs

Asana employees can work with AI agents in any project like they would with a human colleague. Humans design the teams they work on; each employee gets a list of recommended agents they can use to augment their teams’ goals.

Agents are built around roles or types of work, for example, content writer, insights analyst, project manager, work intake specialist, campaign analyst, or campaign coordinator. Each agent comes with pre-built skills based on Asana’s research into how its customers do that work, and with the integrations they would need, such as Hubspot or a document drive.

Each agent also has a profile page that lists its name and purpose, the people who can use it, the administrators, instructions, skills, integrations, and permissions. Asana gives you the tools to make access intentional. “Asana is a contained work surface,” Arnab says. “You could choose to grant access to a specific set of projects versus everything, or a specific set of documents, or a combination of documents and apps.”

Like human users, agents are subject to explicit access controls, but have an additional safeguard: Asana says an agent’s effective access is bounded by the permissions of the person who triggers it. This allows agents to have broad access to public content, while minimizing the risk of anyone accessing information the agent has learned in a private context.

How to put this into practice:

  • Define the role before you create the agent. Think about the types of jobs that agents can do on your team, then write down the agent’s purpose, instructions, and which specific jobs it owns, the way you would for a new hire’s first quarter.
  • Scope access. Decide which projects and documents the agent can read, which applications it can access, and which actions it can take.
  • Name users and admins separately. Many people can work with an agent, but only a small, named group should govern what it can access and how it behaves.

Separate working with an agent from training it

A key feature of Asana’s agents, which it calls AI teammates, is shared memory, which enables an agent to retain information from previous instructions, allowing multiple users to reuse that memory to complete tasks or jobs faster. “AI teammates can be coached and trained as if they were a person on your team,” Arnab says.

There is one role-based restriction in how shared memory works. While anyone can give an agent feedback on a task, only admins and editors can commit feedback to permanent memory, as well as undo, or delete from that memory. For everyone else, the feedback they provide applies only to the current task.

The split is intentional, Arnab says. Asana's communications team hold the pen on the company's voice and tone, so they would be the editors and admins of an agent that writes. Arnab can draft with it, but he can't modify its behavior. And most people never need to touch the machinery at all: "Not everybody on the team needs to understand these concepts, like skills and behavior and memory. There are one or two people on the team who become experts, they set it up correctly, and all the other human beings on the team get the same benefits going forward."

How to put this into practice:

  • Decide who trains each agent, and who works with it. Identify subject matter experts inside your business who can help build the agents that the team uses. Everyone else can provide feedback on tasks, but cannot rewrite the agent.
  • Match editors to expertise. The team that owns the standard the agent applies, like brand voice or planning conventions, owns (or administers) the agent.
  • Build the memory as you work. Feedback can improve the agent with time. Ask the agent to remember decisions worth keeping, or delete ones that are no longer relevant or true.

Keep the agent’s work where everyone can see it

Similar to how agents in Slack post transparently in channels, when a task is assigned to an AI teammate everyone can see that an agent is doing it, and what it does. The agent posts activity, including its research plan and the steps it took, so everyone with access to that task can read what it did, comment, and steer it toward the result they want.

When Asana’s communications team asked Arnab to review a briefing document for a speaking engagement, he @-mentioned the agent on the task and asked it to also factor in his talk track from an earlier talk. The message was brief because he had used that agent many times and the material he referenced was already in the Work Graph. A colleague on the communications team could see his request and the agent’s response, and go back and forth with the agent at the same time.

"You could probably get great quality responses from a one-on-one AI agent if you are highly AI fluent, get that document out, and post it back into Slack or into Asana," Arnab says. "But at that point, the other human beings who are reviewing that content don't know what the prompt was and what the back-and-forth was. If they disagree with some of the guidance you provided, that's impossible for them to get aligned on." On a shared task, the request, the pushback, and the output are in one place, and the people reviewing the output can also revise the instructions that produced it.

How to put this into practice

  • Bring in agents where your team reviews work. This way, the request, the agent’s steps, and the results are in one place, and reviewers can change the instructions or the output.
  • Make agent work visibly agent work. This way, people will know the work is being done by an AI agent rather than a human colleague.
  • Enable reviewers to coach the agent’s work. Asana’s agents post their plan and steps in the shared task, so other reviewers can provide further instructions or feedback.

Three jobs Asana has handed to agents

Claude powers any agentic work that generates documents or runs complex tasks at Asana. Here are three examples from different teams across the company:

Answering product questions from a Slack channel

As Asana launches features, sellers and customer success staff can ask questions in a shared Slack channel. Before AI teammates, the same questions were posted repeatedly and subject-matter experts were @-mentioned each time. A searchable knowledge base wasn’t a practical solution, Arnab says, because the answers are nuanced and they change. "You kind of need to have some amount of taste-making around what is the current state of the product," he says.

Those questions still go to Slack, because that's the simplest place for the field to ask. Now, an Asana app in the channel turns each question into an Asana task, and an agent picks it up. If approved guidance exists, the agent replies with source links. If there is no approved answer and the question points to a gap in the product, the agent creates a task in the product team's intake project and adds it to the backlog. And if the same question keeps coming up and the agent keeps posting the same record, it creates a task for the enablement team to update the training material and documentation.

This process frees up valuable time for the enablement team to focus on strategic, higher priority work, while also informing other areas of the business. For example, if there are a lot of questions on a particular topic around a new product, that’s a signal for the enablement team to focus on it with extra training or information.

Briefing executives on at-risk renewals

Asana's Chief Customer Officer, Josh Abdulla, used to produce a weekly at-risk renewals briefing for the executive team based on updates from customer success managers (CSMs) who flagged at-risk renewals and updated accounts as conditions changed. Across thousands of customers globally, the volume of updates made it impossible to stay current without a dedicated person synthesizing them, which was tedious work, and it made the process reactive. "Josh knew about problems when leaders told him, not when the data first showed it," Arnab says.

The customer experience organization built an agent AI teammate in Asana called At-Risk Renewal. It reads every at-risk renewal task across the global portfolio, including each CSM's updates, status notes, and comments, and generates a structured daily digest organized into three buckets: positive momentum, negative momentum, and recommended follow-ups. It runs a global view first, then cuts by region, and pushes the digest automatically each morning to the Chief Customer Officer, the Chief Revenue Officer, and every regional customer success leader. Because the digest lands in a shared space, those leaders can ask follow-up questions, such as what the leading indicators were behind a particular account's churn forecast, and coach the agent to remember things for the next run, so the report improves each morning.

"They could probably have Claude generate a report for themselves," Arnab says. "But how do we get to the place where there's standardization of the report, there's a shared workspace, and it keeps getting better with every single run?"

Planning engineering cycles with Command

When Asana ran automated coding loops on its own product, its cycle times and releases slipped, because the cycles were getting bloated by automatically generated changes. The loop itself has become common at software companies: gather customer feedback from various channels, synthesize it, and trigger coding agents to turn it into pull requests (PRs). "Code generation is now no longer the bottleneck," Arnab says. "The bottleneck is around planning, decision-making, and refinement." Asana's engineering organization now runs on Command by Asana, a product for managing large engineering teams, and uses it to manage that loop.

In Command, a team space holds a group of 10 to 12 engineers who work on one product. Agents populate the team's unplanned board with tickets pulled from customer feedback and from comments in the team's feedback channel in Slack. People decide what moves from that board into the cycle, and Command predicts time to completion for the cycle with optimistic, balanced, and conservative estimates.

A ticket can be assigned to a person or to a coding agent, and because the cycle data is all in one place, a manager can ask in chat why a release is off track and what tradeoffs would bring it back. Command answers from the data with what's driving the signal and which changes to trade. All of it is exposed through Asana's MCP server, the connection that lets an assistant like Claude read it, so someone like Arnab or his CTO counterpart can ask Claude what's on track without opening Command.

“Humanity thrives when teams can work together effortlessly, and today every team is part human, part agent,” Arnab says. “That’s the kind of work we design for: one shared context that both humans and agents can work from, with a distinct identity for every agent so its contributions and access can be audited, and a durable record of what agents can learn so the team’s knowledge compounds instead of evaporating.”

Transform how your organization operates with Claude

Get the developer newsletter

Product updates, how-tos, community spotlights, and more. Delivered monthly to your inbox.

Please provide your email address if you'd like to receive our monthly developer newsletter. You can unsubscribe at any time.