Claude on call: How Claude Tag serves as Anthropic’s first responder for CI/CD failures

An engineer on our Continuous Integration team walks through the agent he built that powers CI incident response at Anthropic.

  • ProductClaude Tag
  • AuthorSachin Malhotra
  • DateAugust 18, 2026
  • Reading time13 min
  • Share

Set up your own Claude on-call with our setup kit.

AI incident response for CI/CD: Claude on call at Anthropic

A few weeks ago, I was on-call and my colleague Slacked me a message at 10pm: roughly 44 tests on a new service weren’t firing.

In the past, I would have stopped what I was doing, sat down with my laptop, sighed wearily, and began an hour-long investigate-and-fix process. But now, my workflow is entirely different: I pull in @Claude, and ask what it sees.

In this case, Claude found the tests disappeared when a feature flag got turned on that morning, and also that it would be safe to revert. I asked my colleague to revert the flag. Claude pinged me on Slack 3 minutes later to verify the skip rules had indeed been removed and the error rate was back to baseline.

Redesigned from a real exchange for clarity.

For the last several months Claude Tag has been the on-call first responder for CI/CD failures at Anthropic. Not only has this helped with our social lives, it has given every CI incident an instant first responder: Claude authored the first situation report in every recent incident that had one, typically publishing its first analysis within 15 minutes.

In this article we’ll walk through what we built and how it works so you can build it yourself and stop dreading your turn in the rotation.

Our Claude on call setup

Before we go into each stage of the incident response process, I’ll provide a general overview of our setup here so you have the big picture in mind as we fill in the details.

An on-call agent needs memory so it remembers what’s been done; connections and access so it can investigate, understand, and act; schedules so it knows when to get back to work; and instructions so it knows what to do.

Claude Tag is the backbone of our on-call agent. Claude Tag holds memory across our on-call Slack channel and the interface to provide per-turn instructions during an incident. Claude also reacts in real time to events in the on-call channel and others. The scheduling of routines, or the regular actions Claude takes, happens on this channel as well with natural language prompts like “run CI handoff every Monday at 9:00am EST.”

Claude Tag has its own service account and access to the tools an Anthropic CI engineer needs such as Datadog or Grafana. This was set up one time by an administrator for the channel (here’s how).

In addition to the on-call channel, we set up Claude to watch other relevant channels that also have Claude Tag as a member so it can get additional context like service alerts, configuration changes, or updates on PRs.

Standing instructions are in markdown files as skills, committed in a GitHub repository. This way multiple teammates can iterate on them and we can manage changes just like we do code. It also includes key information like routing instructions, policies, and a log of lessons learned as part of a self-improvement loop.

This setup took us hours, not days. We created a generalized on-call setup kit in GitHub that can help get you started with a similar agent. It transforms your team's own incident history into triage playbooks and leaves you with a read-only Claude in your incident channel that diagnoses, escalates, and learns. You can watch it run against a fictional team's history in about ten minutes.

To summarize the steps TL;DR fashion

  • You’ll need a Claude Team or Claude Enterprise plan
  • The organization owner needs to add Claude to the on call Slack channel via Claude Tag
  • The org owner also needs to help connect Claude in the on-call Slack channel to the appropriate connectors, GitHub repo, and set up Claude Code Remote.
  • Add Claude to your incident channel and instruct it to monitor for incidents and immediately triage

Now, let’s dive into the details of what this transformation looks like at each step of an incident.

Detection

Claude doesn’t just transform how you respond to incidents, it transforms how you detect them in the first place. Previously, there were two major failure modes for detecting incidents.

It's hard for humans to have the foresight to set perfect rules with perfect thresholds all the time. It's especially difficult when you don't have enough data to analyze traffic patterns.

To address this, we have Claude analyze the data and incoming alerts for the first few days of a new service to suggest additional rules and to fine-tune any that are overly broad or narrow.

The second major failure mode for detecting incidents was alert fatigue: checking and vetting every alert that fires is tedious. However, Claude doesn’t get fatigued the same way a human does.

Claude monitors every relevant alert in each alert channel and goes through the criteria in the root oncall.md file to determine if it can wait until the morning or if the on-call needs a page. For example, once tuned from analyzing the data, a rule in the file could be, “If the error rate is greater than 2% for longer than 5 minutes AND it's not a known deploy window, page the on-call otherwise write it to lessons.md.”

There are two other ways the Claude on-call alert process can trigger:

  • A member of the CI team can report an issue in the on-call channel, as was the case in the opening example of 44 missing tests; or
  • Anyone in the company can open an incident through an internal page. If it’s marked as a CI infrastructure incident then a Slack channel is provisioned for that incident and our on-call Claude picks it up.

The key takeaway here is that the alerting process is deterministic, while on-call escalation has both deterministic and agentic paths.

Triage

It's one thing to have Claude filter through the alert noise, but the real savings come from the investigation. Claude posts its first evidence-grounded analysis a median of 14 minutes after an incident opens, and in the fastest cases names the root cause within 4 minutes in its first report.

When an alert has been escalated to an incident, Claude is often ready in our Slack channel with a hypothesis grounded in evidence that we can review. Claude Tag kicks off a dynamic workflow with an orchestration agent that spins up executor subagents to investigate each dependency and source of truth.

For us that’s Grafana, our log store, PagerDuty, GitHub, Kubernetes and Slack incident channels–all wired up via MCP Connectors. Claude can chase multiple leads in parallel, helping to reduce MTTR (mean time to resolution).

Executors report the findings back to the orchestration agent which synthesizes and surfaces the information in a coherent SITREP.

The orchestrator and executor agents aren’t searching blind. They are guided by an investigation skill with more detailed reference markdown files for each bug class.

For example, a 617 line investigation skill for shadow divergence bugs encodes every step I take during a typical investigation. I built it by troubleshooting with Claude turn-by-turn during one of the incidents and then had it create the file from that experience.

Lessons.md also guides Claude’s troubleshooting. This markdown file is a running log of every incident we've resolved: what happened, the root cause, the fix, and the gotcha worth remembering. Claude appends to it on its own automatically. Every new investigation starts by reading it, so Claude's first hypothesis starts with what has happened recently.

If the same pattern shows up enough times, we promote it into the investigation skill itself. My favorite entry is one Claude wrote about me. I'd made an assumption from a config file before checking the metrics, and the lessons.md file now states, "query the data first, then theorize. Config tells you what could go wrong; metrics tell you what did."

Even with these tools and context, Claude doesn’t always get it right the first time. Human intuition and experience matter. Claude Tag allows the team to troubleshoot incidents in multi-player mode. Either of us can steer the investigation or add a hypothesis in real-time, together.

Recreated from a real conversation for clarity.

Resolution

If Claude can escalate and troubleshoot alerts, can it fix them too? The answer to this question will vary from team to team, but here’s how we do it.

Most deployments within our team happen behind a feature flag. I have created a separate agent in Claude Code, with my permissions, capable of progressive deployment behind each of these feature flags.

The first stage of our rollout process usually involves Claude managing canary traffic, monitoring for issues, and automatically ramping a given feature flag up or down. This could be an entirely separate article, so I won't go into more detail here.

Other resolution paths that Claude Tag helps my team with are:

  • Letting us know if we need to drain or cordon off certain sections of our Kubernetes cluster;
  • Giving us instructions on how to scale up some of our infrastructure in response to demand surges (this is rare but it’s very helpful when Claude comes back with exactly what we can do for mitigation); and, most frequently,
  • Fixes in the form of a PR that the on-call can review, merge, and then deploy for a swift resolution.

Verification, communication, and handoff

Claude uses many of the same MCP Connectors and tools that it did for its investigation to verify the fix worked as intended. As part of the standing instructions in oncall.md, it writes a post-mortem to lessons.md and for the handoff SITREP.

To communicate the full picture across multiple incidents, we created an agent called ci-weather. It compiles information from each incident Slack channel, build metrics, merge queue stats, and deploy lag. Then it posts a newsroom-style report to one public channel anyone in the company can read. Now, our engineers can reference that channel rather than pinging us when they are trying to determine if they should hold their merges or if they’re trying to answer “what’s wrong with CI?”.

One honest note: we needed to iterate the report format several times. Claude can one-shot a skill that generates a status report, but what makes it readable is team-specific taste. It's human communication, not plumbing.

Finally, while Claude keeps a journal for itself in lessons.md, we also want to produce handoff reports for humans as well every Monday. Claude produces daily and weekly summaries so one member of the team can pick up where the other left off.

From monitoring incidents to monitoring an incident response system

Our software engineers on average ship 8x as much code per quarter as they did from 2021 to 2025. And while we have kept the quality bar high (every PR has a named human owner, every change requires approval to merge, every change goes through the same set of CI gates), the only way to keep up with agentic coding is agentic CI.

Claude has absorbed the tedious parts of my job, the after-hours disruptions and the incident comms, while allowing me to focus on the medium and long term architectural changes that truly move the needle for system reliability.

The best part of what we have built is that it doesn’t feel scattered. Our on-call processes live in Slack, but now Claude has joined the channel.

How to get started:

  • You’ll need a Claude Team or Claude Enterprise plan
  • The organization owner needs to add Claude to the on call Slack channel via Claude Tag
  • The org owner also needs to help connect Claude in the on-call Slack channel to the appropriate connectors, GitHub repo, and set up Claude Code Remote.
  • Add Claude to your incident channel and instruct it to monitor for incidents and immediately triage

Set up your own Claude on-call with our setup kit.

This article was written by Sachin Malhotra, technical member of Anthropic staff with contributions from Michael Segner, Anthropic staff.

Transform how your organization operates with Claude

Get the developer newsletter

Product updates, how-tos, community spotlights, and more. Delivered monthly to your inbox.

Please provide your email address if you'd like to receive our monthly developer newsletter. You can unsubscribe at any time.