How Anthropic runs large-scale code migrations with Claude Code

A step-by-step guide to running large code migrations with AI agents — including Bun's million-line Zig-to-Rust port.

  • Product Claude Code
  • Date July 16, 2026
  • Reading time 7 min
  • Share

Code migrations, projects that port a production codebase to a new language, were multi-year endeavors until recently.

In the last month, individual developers at Anthropic migrated 10 code packages consisting of tens to hundreds of thousands of lines of code using Claude Fable 5, Claude Opus 4.8, and dynamic workflows. In this article we’ll cover two examples along with best practices from these projects.

Jarred Sumner, co-founder of Bun and Member of Technical Staff at Anthropic, used Claude Code to migrate Bun from Zig to Rust. A million lines of code were produced in less than two weeks, with 100% of Bun's existing test suite passing in CI before merge. Nineteen regressions surfaced after merge and have all been fixed. The Rust port was shipped inside Claude Code in June.

Mike Krieger, co-lead of Anthropic Labs, migrated a Python codebase to 165,000 lines of TypeScript over a weekend. This included hundreds of agents, eight phase gates, three adversarial review rounds, and a final parity check that diffed every command's output against the Python original.

Claude Code’s new capabilities change the math for these long-deferred projects. Below is the six-step process we now use, drawn from what these migrations taught us.

The core insight is that you don’t fix the code. You fix the process (loop) that produced the code.

What is an AI code migration?

An AI code migration uses AI agents to port a production codebase to a new language or framework. Instead of translating files by hand, engineers write migration rules and verification loops; agents then translate, compile, and test until the new code's behavior matches the original — compressing multi-year projects into weeks.

Why and when to migrate languages

Before going straight into the how, it’s worth discussing the when and why because the assumptions around these projects have evolved.

Teams launch migrations because of landscape changes between their initial build and current project. Either a known trade-off has become limiting, a better approach has emerged, or the original ecosystem is shrinking.

For example, Jarred originally chose Zig because it offered C-level performance with radical simplicity, ideal for a solo founder “writing Bun in 1 year in a cramped Oakland apartment pre-LLM.” This simplicity came with known tradeoffs, which he writes about here.

Fast forward to 2026. Bun's CLI is getting over 10 million monthly downloads and is used extensively within Claude Code.

As recently as last quarter, those tradeoffs wouldn’t have been enough to justify freezing the roadmap and committing resources to a multi-quarter project. Migrating languages can deliver smaller, faster, and safer systems, but no one wants to pay for them.

Software engineers have also had to contend with the career risk inherent in these formerly mega-projects. You could maintain two parallel code bases for quarters or years, and if the end result was 90% parity, you had a bigger headache than when you started.

Now, the worst case scenario is you delete the branch and try again.

There still needs to be a justifiable business case. While million line migrations no longer cost $3 to $4 million in engineering resources over the course of a four year project, they still cost tens to hundreds of thousands of dollars or more to execute. The Bun migration, for example, consumed 5.9 billion uncached input tokens and 690 million output tokens — around $165,000 at API pricing. The main portion of Mike’s port was 27 million tokens.

Jarred’s million-line PR.

However, the migration case no longer needs to be existential. A year of memory-bug patches in the changelog, or one chronic bottleneck, can now justify it.

The compile step was the impetus for Mike's project. The internal tool his team works on ships to users as a single binary. Producing that binary with the Python toolchain took roughly eight minutes per platform, totaling a 30-minute wait across the build matrix on every release. After the port, the same compile now takes about two seconds, the binary starts 6x faster, and the team was able to retire a separate deployment pipeline.

Why AI changes the code migration math

Claude Fable 5 is our most capable, generally available model. Fable and Opus 4.8 are particularly good at delegating, directing, and verifying parallel workstreams with subagents while finding multiple paths towards stated goals.

Large code migrations are a particularly effective use case for these advanced models because:

  • The work is parallel. Work can be executed across thousands of independent units such as files and crates, so agents can work at the same time rather than have one waiting on the other.
  • Context is clear and comprehensive. The old code serves as a great spec for the model. It also serves as a core reference to help build the guide for translation agents to follow.
  • There is a built-in referee. Many large codebases will include a test suite that agents can use to verify their work. Agents perform their best when verification is objective, because the model can grind against a ground truth for days without a human arbitrating quality.
  • The queue writes itself. When a compiler or test run fails, that becomes the next item for an agent to fix.
  • They require consistency and edge case handling: The process is built so drift has nowhere to hide: reviewers cite the rule behind every finding, so a violation becomes a queue item instead of a quiet divergence. And when an agent does hit an edge case, the fix becomes a rule every subsequent agent follows.

As we will see below, both Mike and Jarred used Fable for key steps in their migration process, particularly in an advisory pattern that used multiple model classes to optimize token consumption.

Six steps for large code migrations

The process below has been generalized to be relevant to multiple languages and scenarios. For additional details, you can read Jarred’s blog. You can also access the Migration starter kit. Note: The starter kit is a generalized template of the process above — it's not what these specific ports ran on.

Prerequisites

A prerequisite before starting on your migration project is to have a strong judge in place, otherwise you won’t have an exit condition or measure of success.

The judge must be able to evaluate both the original code and the target code on equal terms. Test suites written in the original language will often depend on internal functions that won't exist in the target code.

To build this judge:

  • Categorize existing tests. Use Claude to identify which tests are expressible as external calls and which depend on internals that won't port.
  • Rewrite for portability. Convert the external-facing tests into assertions that can run against both the original and the port. Use adversarial agents to verify the rewritten tests don't weaken the assertions.
  • Validate the judge. Run it against the original code to confirm it passes. Then run it against deliberately broken code to confirm it fails — a judge that doesn't catch breakage isn't a judge.

Jarred had a large test suite written in a third language (TypeScript), but that will not be the case for most projects. For his Python-to-TypeScript port, Mike created a parity harness of seven real-world scenarios and considered any behavior change a bug to be fixed.

Before we get into each stage, this graphic may help you follow along. This mostly follows Jarred’s methodology, with reviews and gates at each stage. Mike followed a similar overall structure using similar loop workflows, but he ran the entire migration end to end, revised the rules and the workflow based on the results, and ran it again — discarding the output each time until the third run.

Step 1 — Create the rulebook, dependency map, and gap inventory

In this stage we are creating the foundations of our migration: an inventory of places where code will need to be refactored rather than just translated, a rulebook for how to translate our code, and a dependency map to order our migration implementation workstreams.

The order matters: the rulebook must come before the gap inventory. The gap inventory is defined by what the rulebook's defaults won't cover, and the two are tested together in a joint audit.

Rulebook

The exact shape of the rulebook depends on key architectural decisions you must make at the start. Chief among them, if the new code will follow the same structure, or if it will be completely redesigned.

If it’s the former (Jarred), the rulebook will primarily be lookup tables that translate types and idioms between languages while pointing to the gap inventory for the harder-to-translate components. If it’s the latter (Mike), it will be a design document.

Jarred created his rulebook by chatting with Claude, forming a policy for each area of ambiguity. He also used eight subagents specifically designed to review for 8 different categories of common failure modes based on his own intuition.

Dependency map

You need to understand file dependencies to effectively break up workstreams for a parallel migration so you know which files to migrate first and which files to contain in the same batch. Some languages and codebases have explicit manifests that make this easy, but for legacy codebases and many popular languages like C/C++ and Python, these dependencies need to be discovered and mapped.

Claude Code can deploy agents to create and run a deterministic script to produce this map. The prompt in the migration kit uses a workflow to create a review-and-fix loop. Note: The starter kit is a generalized template of the process laid out in this post — it's not what these specific ports ran on.

Gap inventory and skeptic reviewers

The new language has different requirements from the old language that must be met. For Zig to Rust the difference was manual memory management (C and C++ work the same way). For example:

Zig

fn readConfig(allocator: std.mem.Allocator) ![]u8 {
    const buf = try allocator.alloc(u8, 1024);
    // ...fill buf...
    return buf; // caller must free this — but only the comment says so
}

// A caller that forgets 'defer allocator.free(buf)' still compiles — the leak only surfaces at runtime.

Rust

fn read_config() -> Vec<u8> { 
let buf = vec![0u8; 1024]; 
// ...fill buf... 
buf // ownership moves to the caller; memory is freed automatically 
} 
// Use it after it's moved? Free it twice? Neither compiles. 
// Forget to free it? There's no free call to forget — drop is automatic.

For Python to TypeScript the gap was interfaces and contracts. Python doesn’t require a contract declaring what shape of object it will accept or what it returns, but TypeScript does. For example:

Python

def register(handler):
    handler.setup()
    return handler.run({"retries": 3})

# Any object with .setup() and .run() works here. Which objects actually get passed in? Read the whole codebase to find out.

TypeScript

interface RunResult { ok: boolean } 

interface Handler 
{ setup(): void; 
run(opts: { retries: number }): Promise<RunResult>; 
} 

function register(handler: Handler): Promise<RunResult> { 
handler.setup(); 
return handler.run({ retries: 3 }); } 

// The contract must be written down before this compiles

Both Jarred and Mike created gap inventory files capturing this implicit knowledge. Jarred inventoried these gaps up front, which is what we do here, while Mike chose to translate first and then create the gap inventory by auditing afterwards. You may need to do both.

Check out this sample Claude Code prompt to create a gap inventory file.

Step 2 — Stress-test the rules

This step involves a mini-migration that serves as a “shakedown cruise” for the larger migration.

In this step, Jarred used one agent to translate three files using the rulebook, one agent to translate three files “like a senior Rust engineer,” and one agent to use the diff to create new translation rules. At this stage he caught two critical issues that would have created numerous issues if fanned out across all 1,448 files.

The prompt may look something like this.

This type of stress test only works for structure-preserving migrations, where two translations of the same file are comparable line by line. If your rulebook is a redesign — like Mike's — the equivalent test is attacking the design document directly with adversarial reviewers, then validating it with a disposable end-to-end run.

Regardless, throw out any translated files. The goal is to refine the rules, not make incremental progress.

Step 3 — Translate everything

For the remaining steps, you run the same multi-agent loop architecture: implement, review, and fix.

You can offload implementer work to smaller models and keep reviewers on larger ones. For example, Mike used Claude Sonnet when he fanned out 12 subagents for the main migration.

The work queue should be mechanical. A batch script decides what’s done by checking whether the translated file exists on disk, then slices the pending files into batches for the implementer agents. Because the queue is rebuilt from disk every time, the migration is resumable by construction.

At this stage, agents can be overly cautious with how much work they do. The fix can be a blunt, emphatic prompt instruction with context that the compiler will catch mistakes in the next step.

Anything the translator can’t execute confidently gets flagged with // TODO(port): <reason> to be dealt with in step 4. From here on, the to-do lists write themselves: the compiler enumerates the errors, the smoke tests find the crashes, the suite reports the failures.

Two adversarial reviewers evaluate the work of the implementers using separate contexts and disagreement between reviewers goes to a third agent. When a reviewer keeps catching the same mistake across files, the fix isn't per-file. You add one sentence to the rulebook and regenerate the affected batch. The rulebook keeps growing through this step; the code never gets hand-patched against it.

One important design decision to note in this step is where the compiler sits. Mike ran the TypeScript compiler inside every loop, because it checks a unit in seconds. Jarred banned the compiler from the loop entirely and deferred it to the next step, because cargo takes minutes.

At this step, much of the heavy lifting has been done and the prompts start to get shorter.

Steps 4, 5, 6 — Compile, run, and match behavior

These three steps share the same loop architecture and need progressively less human judgment, so we cover them together.

Step 4, for example, may often dissolve into step 3 depending on the language and size of the migration.

Depending on the size and difficulty of the compiler step, agents may not run this at all. Jarred executed this with an orchestrator script that invoked the compiler once across the whole workspace. “Fixer agents” then ran through the error list in parallel with adversarial review. The build runs again, rinse and repeat.

Reviewing the error list is helpful to catch systemic issues that may require adjustments. For example, Jarred ran into thousands of Rust module errors that surfaced after fixing cyclic imports that Zig's lazy compilation tolerated. He fixed the loop by encoding logic to classify which dependence to delete, move, or restructure the boundary.

Step 5 also has a mechanical source of truth similar to the compiler error list: crashes from the smoke test. Again, the loop fix was to group issues into categories, in this case grouping causes by root cause that are reviewed by adversarial subagents.

Step 6 and the end of our story is comparing the programs’ behavior across the two codebases.

Our files have now been translated, compiled, and smoke tested. Now it's time to shard them and run the test suite (from the prerequisite stage) against them. Tackle failures with "fixer agents" that review the failed tests against both codebases. Adversarial reviewers check their fixes.

The next stage in this loop is a build daemon, which is the only process allowed to rebuild the binary. Fixers write patches; the daemon batches them, rebuilds once, re-runs the affected tests, and feeds the results back. This serializes the most expensive operation instead of letting multiple agents trigger it independently.

When the same failure repeats across many tests, the fix moves upstream: you amend the rule that produced the bug and regenerate only the files that rule touched.

Mike's approach matters here, because many developers won't have a built-out or ported test suite. Mike had Claude create a small script to run 7 real-world scenarios against both the new port and the original Python codebase, and diffed the results. Each failing scenario got its own fix agent, and the loop ran until all seven passed.

Then he went one step further. Claude designed its own end-to-end test suite and ran it autonomously overnight, fixing what broke and re-running four nights in a row. As a result, it caught the paper cuts no scenario list would have predicted.

The lesson is that a missing test suite doesn't block this step. If you can't inherit a referee, have Claude build one. Your original codebase is the ground truth either way.

Code migrations best practices

Every run taught us something the previous one didn't. It’s a safe bet your next migration will teach you things this guide can't. But a few practices held up across every project:

  • Don't follow this guide blindly. Each migration is different. Treat this as a starting point, and plan your specific migration with Claude before committing to it.
  • Don’t focus on individual failures. Individual failures are the loop's job. Fixer agents burn those down. Your attention belongs on the patterns.
  • Make review adversarial and verification mechanical. Adversarial review allows for longer running tasks and is often worth the token consumption. Let scripts — a compiler, a diff, a test suite — be the referee.
  • Don't use the largest model for everything. Token spend concentrates in your loops, so design them deliberately. Smaller models handle the high-volume implementation fan-out well; save your largest model for reviewers and for anything that writes rules other agents will follow.
  • Front-load the human hours. The rulebook and the stress test are the most time-consuming. Everything after is mostly queues burning down.
  • Make the work queue mechanical and resumable. Done should mean "the output file exists on disk."

Review loop results, not code

Jarred’s Bun migration is now in production, although every migration has tradeoffs. For example, about 4% of the Rust code sits inside "unsafe" blocks, mostly single-line pointer operations at C/C++ boundaries.

But the new codebase is measurably better. Every memory leak the team's tooling can detect has been fixed: one benchmark of 2,000 repeated builds dropped from 6,745 MB of memory to 609. The binary is 19% smaller on Linux and Windows. And cross-language optimization made it 2–5% faster across HTTP serving and real-world workloads like next build and tsc.

Consider whether it’s time to re-run the math of your long deferred migration. Pick the codebase you've been tolerating and ask Claude what the migration process looks like for it.

Related

‍

Transform how your organization operates with Claude

Get the developer newsletter

Product updates, how-tos, community spotlights, and more. Delivered monthly to your inbox.

Please provide your email address if you'd like to receive our monthly developer newsletter. You can unsubscribe at any time.