Claude on Amazon Bedrock now available to every AWS customer

Claude is now generally available on Amazon Bedrock.

  • ProductClaude Platform
  • DateSeptember 28, 2023
  • Reading time5 min
  • Share

Claude is now generally available on Amazon Bedrock, the fully managed service that provides Amazon Web Services (AWS) customers with secure cloud access to foundation models and tools for building generative AI applications.

This means that every AWS customer can now build with Claude, and will soon gain access to an exciting roadmap of new experiences - including Agents for Amazon Bedrock, which our team has been instrumental in developing.

Currently available in preview, Agents for Amazon Bedrock can orchestrate and perform API calls using the popular AWS Lambda functions. Through this feature, Claude can take on a more expanded role as an agent to understand user requests, break down complex tasks into multiple steps, carry on conversations to collect additional details, look up information, and take actions to fulfill requests. For example, an e-commerce app that offers a chat assistant built with Claude can go beyond just querying product inventory – it can actually help customers update their orders, make exchanges, and look up relevant user manuals.

We also recently shared that we’ll offer secure customization and fine-tuning of Claude models through the service. This technique optimizes Claude’s performance with AWS customers’ expert knowledge and proprietary data to drive more relevant results, while limiting the potential for harmful outputs.

The general availability of Claude on Amazon Bedrock advances our work in helping enterprises responsibly integrate transformative AI. In the coming months, we’ll be announcing even more application layer solutions to help organizations get the most value out of Claude.

Since announcing our integration with Amazon Bedrock in April, Claude has seen strong organic adoption from leading enterprises including LexisNexis, Lonely Planet and Ricoh USA.

Premier asset management firm Bridgewater Associates is also leveraging our state-of-the-art model Claude to create a novel, AI-enabled Investment Analyst Assistant to support junior members of its team.

Bridgewater seeks to understand the economy in a fundamental way, uncovering the timeless and universal cause-and-effect linkages that drive global markets. In order to reveal those relationships, analysts at Bridgewater spend significant time understanding and systematically stress testing hypotheses, often in code.

For example, an analyst might investigate the impact of the Federal Reserve’s tightening of commodity prices by creating key data visualizations (including charts and tables) to test hypotheses, synthesize findings, and share their research. Bridgewater's team is working with Claude on Amazon Bedrock to make that process more efficient and scalable.

“Claude is the highly capable model behind our upcoming Investment Analyst Assistant on Amazon Bedrock, which is able to take basic instructions, generate Python code, work through errors, and output charts and tables much like a first or second-year analyst would”, said Aaron Linsky, CTO - AI/ML at Bridgewater Associates. “When the Investment Analyst Assistant isn’t certain about the path to take, it will also ask clarifying questions before attempting to execute.”

Linsky continued, “Our Investment Analyst Assistant also enables the editing of code in place, which lets our analysts choose when to leverage Claude, or when to make the simple change themselves. This enables quicker loops and lets the Investment Analyst Assistant iterate on the updated codebase; something that many other chat-style assistants simply don’t offer.”

Getting started with Claude on Amazon Bedrock

We’re pleased to provide even more of the AWS community with access to Claude, and to contribute our technical team’s expertise towards responsible innovation on the Amazon Bedrock service. Get started with Claude on Amazon Bedrock today.

Already set up on Amazon Bedrock? Visit our documentation page for developer resources, prompt engineering guidance, and more.

We can’t wait to see what you build.

Transform how your organization operates with Claude

Get the developer newsletter

Product updates, how-tos, community spotlights, and more. Delivered monthly to your inbox.

Please provide your email address if you'd like to receive our monthly developer newsletter. You can unsubscribe at any time.