Introducing the analysis tool in Claude.ai

Claude can now write and run JavaScript code directly in Claude.ai through the analysis tool, enabling precise data analysis and real-time insights with mathematically accurate results.

  • Product Claude apps
  • Date October 24, 2024
  • Reading time 3 min
  • Share

Update: The analysis tool is being replaced by more powerful code execution capabilities. (November 5, 2025)

Code execution can run all the same analysis, plus generate downloadable files (spreadsheets, CSVs, reports), create visualizations, and handle complex multi-step workflows. Learn more.

‍

We're introducing the analysis tool, a new built-in feature for Claude.ai that enables Claude to write and run JavaScript code. Claude can now process data, conduct analysis, and produce real-time insights. The analysis tool is available for all Claude.ai users in feature preview.

Think of the analysis tool as a built-in code sandbox, where Claude can do complex math, analyze data, and iterate on different ideas before sharing an answer. The ability to process information and run code means you get more accurate answers—building on Claude 3.5 Sonnet’s state-of-the-art coding and data skills.

Analyzing and visualizing data from CSV files

When you need precise, verifiable answers from data, Claude now works more like a real data analyst. Instead of relying on abstract analysis alone, it can systematically process your data—cleaning, exploring, and analyzing it step-by-step until it reaches the correct result.

While Claude could always write code, it can now run that code within Claude.ai to support all types of analysis tasks. With the analysis tool, you get answers that are not just well-reasoned, but are mathematically precise and reproducible.

The analysis tool in Claude.ai can expand capabilities across teams. For example:

  • Marketers can upload customer interactions across the full funnel and Claude will surface opportunities to improve conversions.
  • Sales teams can upload global sales data and Claude will provide country-specific performance analysis.
  • Product managers can upload customer engagement data and Claude will help inform sprint planning and development priorities.
  • Engineers can upload performance logs from various servers and Claude will identify areas for better resource utilization.
  • Finance teams can upload monthly financial data and Claude will create a financial dashboard to convey key trends and inform decision making.

Getting started

You can turn on the analysis tool feature preview by logging into Claude.ai. To manage all feature previews, click on your name in the bottom left corner.

Transform how your organization operates with Claude

Get the developer newsletter

Product updates, how-tos, community spotlights, and more. Delivered monthly to your inbox.

Please provide your email address if you'd like to receive our monthly developer newsletter. You can unsubscribe at any time.