Claude Android app

Claude is now available on Android with full vision, multilingual, and reasoning capabilities across web, iOS, and Android platforms.

  • Product Claude apps
  • Date July 16, 2024
  • Reading time 2 min
  • Share

The new Claude Android app brings the power of Claude—including our most powerful model, Claude 3.5 Sonnet—to Android users. The app is free and accessible with all plans, including Pro and Team.

The Claude Android app works just like Claude on iOS and the web, meaning you get access to:

  • Multi-platform support: Pick up and continue conversations with Claude across web, iOS, and Android apps
  • Vision capabilities: Take new pictures or upload files for real-time image analysis
  • Multilingual processing: Real-time language translation to help communicate or translate aspects of the world around you
  • Advanced reasoning: Claude can help you tackle complex problems, like analyzing contracts while traveling or conducting market research to prepare for a meeting
Four examples of use cases on Android devices

Talk to Claude from anywhere

Use Claude for work or for fun. Whether you're drafting a business proposal between meetings, translating menus while traveling, brainstorming gift ideas while shopping, or composing a speech while waiting for a flight, Claude is ready to assist you.

Get started

To get started with the Claude Android app, download it on Google Play.

Transform how your organization operates with Claude

Get the developer newsletter

Product updates, how-tos, community spotlights, and more. Delivered monthly to your inbox.

Please provide your email address if you'd like to receive our monthly developer newsletter. By submitting, you acknowledge the Anthropic Privacy Policy(opens in new tab) and can unsubscribe at any time.