Claude Code now supports artifacts

Preview your in-progress work as a live, interactive web page—built from your full session context and shareable with your team.

  • ProductClaude Code
  • DateJune 18, 2026
  • Reading time6 min
  • Share

Starting today, Claude Code can capture work progress as an artifact, which turn Claude Code's work into live, shareable visual pages— including PR walkthroughs, system explainers, dashboards, and release checklists—that update themselves as your session works.

A Claude Code session can range from investigating an incident to refactoring a service to analyzing months of data. Artifacts translate the work into a web page anyone can open and explore, like a pull request walkthrough, a dashboard you can filter and sort, or even a release checklist that fills itself out as work gets done. Artifacts make it easier to collaborate on shared work, so teams can spend more time building and less time communicating status updates.

Built on the context from your session

Claude Code builds an artifact using the full context of your session, including your codebase, your connectors, and the conversation itself. A single incident page can bring together the failing test and the function behind it from your code, the error spike from a connected monitoring tool, and the root-cause reasoning from the session you just ran. With artifacts, you don't need to wire up data sources or stand up infrastructure. You ask for a page, and Claude Code builds it from what already exists.

Live pages that update in place

When Claude Code updates an artifact, the open page refreshes in place and teammates see the updates the moment they’re published. Every publish is a new version at the same link, with version history so you can restore at any time, and a gallery lets you browse and manage all artifacts you've made.

From our internal testing, one of our most common use cases has been debugging. These typically look something like: An engineer kicks off an incident investigation before standup. Claude Code works through the logs and publishes an artifact: a timeline, the suspect commits, and an error-rate chart. She shares the link with her team from the page header. By the time standup begins, Claude has republished it twice as the investigation progressed, incorporating the latest information. With artifacts, team members and stakeholders don’t have to "walk us through what the agent found" because they're all looking at the same view, with the same context.

Private to your organization

Every artifact is private to its author by default. When you're ready, share it with your teammates and your organization directly from the page. Artifacts are viewable only by authenticated members of your org and cannot be made public. Admins manage access with an org-level toggle and role-based scoping, set retention policies, and get org-wide visibility through the compliance API.

Getting started

Ask your session for an artifact — or just ask for something visual, here are some ideas by role:

  • Legal / open source: A license audit of every dependency, flagging copyleft, straight from the repo. "Build an artifact listing every third-party dependency and its license, flagging anything copyleft."
  • Privacy: A data-flow map of where personal data is collected, stored, and logged across the code. "Trace where we touch personal data across the codebase into an artifact for the privacy review."
  • Security: Findings that link to the exact line, so the fix is unambiguous. "Build an artifact of the auth findings from this review, each linked to the code."
  • FinOps / platform finance: Cloud resources and cost drivers mapped from your infrastructure-as-code. "Map our cloud resources from the Terraform into an artifact, grouped by service, with the big cost drivers."
  • Software engineers: A PR or bug walkthrough reviewers can actually follow, pulled from the diff and the code around it. "Make an artifact walking through this PR — the diff, the reasoning, and what I tested."
  • Designers & frontend engineers: Several UX directions for a screen, each built from your real components so the one you pick is shippable. "Give me an artifact with 5 UX variations of this signup form, built from our component library."
  • Staff engineers & architects: A map of how a service actually fits together, drawn from the real import graph instead of a whiteboard. "Map how the payments service fits together into an artifact, from the code."
  • SRE & on-call: An incident page that grows as you investigate and becomes the postmortem. "Turn this incident into an artifact — timeline, suspect commits, error spike from our monitoring — and republish as I work through it."
  • Engineering managers: A page of what actually shipped, built from the merged PRs. "Build an artifact of what merged on my team this week from the PRs, grouped by project."

Claude Code builds the page and gives you a link. Open it in your browser or the desktop app, share it from the header—updates publish to the same URL automatically.

Availability

Artifacts is available in beta to Claude Team and Enterprise orgs, from the Claude Code CLI and desktop app, with pages viewable in any browser.

Get started today with Claude Code.

Transform how your organization operates with Claude

Get the developer newsletter

Product updates, how-tos, community spotlights, and more. Delivered monthly to your inbox.

Please provide your email address if you'd like to receive our monthly developer newsletter. You can unsubscribe at any time.