Keep agents working while they wait for tools

  • Product Claude Platform, Claude Managed Agents
  • Date December 9, 2026
  • Reading time 3 min
  • Share

Today we're launching async tools, generally available in the Messages API. Async tools are also available in Claude Managed Agents, which is in public beta. With async tools, waiting for one tool no longer holds up the rest of the task, so Claude can keep working while a build or test run finishes.

How async tools work

Without async tools, Claude waits for the result of every tool call before it continues. With async tools, your application can tell Claude that a result is coming later, so Claude can move on to other work. For example, say you ask Claude to run a 20-minute test suite and write unrelated release notes. Instead of waiting for the tests to finish, Claude can write the notes while they run.

Your application tells Claude that the tests are still running, and Claude moves on to the release notes. When the tests finish, your application sends the results, and Claude can look into any failures.

Running tests, analyzing large datasets, and searching across many documents are good uses for async tools, as long as Claude has other work to do while tool calls run. You can keep your existing tool definitions and decide, call by call, which results to send later.

In Claude Managed Agents, turn on async tools when you create a session, and Claude and its subagents can keep working while their tools run. Claude can also respond to your messages in the meantime.

Getting started

Async tools are available on Claude Opus 4.8 and newer models. You can use async tools in both the Messages API and Claude Managed Agents on the Claude Platform, Claude Platform on AWS, and Claude Models on Google Cloud (Anthropic managed). On Amazon Bedrock, Claude Models on Google Cloud (Google managed), and Microsoft Foundry, async tools are available only in the Messages API.

To add async tools to your agent, read the documentation.

Transform how your organization operates with Claude

Get the developer newsletter

Product updates, how-tos, community spotlights, and more. Delivered monthly to your inbox.

Please provide your email address if you'd like to receive our monthly developer newsletter. You can unsubscribe at any time.