Auto mode for Claude Code

Auto mode provides a safer long-running alternative to --dangerously-skip-permissions.

  • Product Claude Code
  • Date March 24, 2026
  • Reading time 4 min
  • Share

Update: Auto mode is generally available in Claude Code for all users. (July 10, 2026)

Today, we're introducing auto mode, a new permissions mode in Claude Code where Claude makes permission decisions on your behalf, with safeguards monitoring actions before they run. It's available now as a research preview on the Team plan, and coming to the Enterprise plan and API users in the coming days.

How it works

Claude Code's default permissions are purposefully conservative: every file write and bash command asks for approval. It’s a safe default, but it means you can't kick off a large task and walk away, since Claude will request frequent human approvals along the way. While some developers choose to bypass permission checks with --dangerously-skip-permissions, skipping permissions can result in dangerous and destructive outcomes and should not be used outside of isolated environments.

Auto mode is a middle path that lets you run longer tasks with fewer interruptions while introducing less risk than skipping all permissions. Before each tool call runs, a classifier reviews it to check for potentially destructive actions like mass deleting files, sensitive data exfiltration, or malicious code execution.

Actions that the classifier deems as safe proceed automatically, and risky ones get blocked, redirecting Claude to take a different approach. If Claude insists on taking actions that are continually blocked, it will eventually trigger a permission prompt to the user.

What to expect

Auto mode reduces risk compared to --dangerously-skip-permissions but doesn't eliminate it entirely, and we continue to recommend using it in isolated environments. The classifier may still allow some risky actions: for example, if user intent is ambiguous, or if Claude doesn't have enough context about your environment to know an action might create additional risk. It may also occasionally block benign actions. We’ll continue to improve the experience over time.

Auto mode may have a small impact on token consumption, cost, and latency for tool calls.

Getting started

Auto mode is available in Claude Code as a research preview for Claude Team users today, and will roll out to Enterprise and API users in the coming days. It works with both Claude Sonnet 4.6 and Opus 4.6.

  • For admins: Auto mode will soon be available for all Claude Code users on Enterprise, Team, and Claude API plans. To disable it for the CLI and VS Code extension, set "disableAutoMode": "disable" in your managed settings. Auto mode is disabled by default on the Claude desktop app, and can be toggled on using Organization Settings -> Claude Code.
  • For developers: Run `claude --enable-auto-mode` to enable auto mode, then cycle to it with Shift+Tab. On Desktop and in the VS Code extension, first toggle auto mode on in Settings -> Claude Code, then select it from the permission mode drop-down in a session.

Explore the docs for more information.

Transform how your organization operates with Claude

Get the developer newsletter

Product updates, how-tos, community spotlights, and more. Delivered monthly to your inbox.

Please provide your email address if you'd like to receive our monthly developer newsletter. By submitting, you acknowledge the Anthropic Privacy Policy(opens in new tab) and can unsubscribe at any time.