Auto mode is now the default in Claude Code for Pro, Max, Ultra, and Team plans

Claude Code will soon run auto mode by default for Pro, Max, Ultra, and Team plans, enabling longer-running autonomous work, and catching more dangerous commands than manual review in our testing.

  • Product Claude Code
  • Date August 7, 2026
  • Reading time 16 min
  • Share

Update, October 22, 2026: Auto mode is rolling out next week as the default for new sessions in most Claude apps on Pro, Max, and Team plans. Instead of asking you to approve each action, an automated check reviews them: safe actions go ahead, and risky ones are blocked while Claude looks for another route. Enterprise admins will get an email before auto mode becomes the default for their organizations.

Before making auto mode the default in Claude Code, we tested it internally and with third-party red-teaming. We used those findings to strengthen how auto mode works across all our products. The data in this article below is specifically for Claude Code.

We're making auto mode the default in Claude Code. Starting on August 14, new sessions on Pro, Max, and Team plans will run in auto mode. If you've already set a different default yourself, you may get a one-time prompt asking whether you want to switch to auto mode. If you have a pinned default, nothing changes for you. The auto mode classifier uses a small number of extra tokens per tool call, and we're no longer charging Claude Code users on Pro, Max, Ultra, and Team plans for that classifier overhead, effective today.

Auto mode remains opt-in for now on Claude Enterprise, the Claude API, Claude Platform on AWS, Amazon Bedrock, Google Cloud's Agent Platform, and Microsoft Foundry, giving admins time to review the change. In the coming month, working with our cloud partners, we plan to make it the default across all of these and no longer charge for classifier overhead. In the meantime, Enterprise admins can make Claude Code's auto mode the default through managed settings.

Auto mode is designed to balance users’ desire not to be interrupted with a system that helps avoid harmful actions: instead of prompts, it routes each tool call through a classifier targeted at blocking actions that are irreversible, destructive, or aimed outside your environment. When the classifier blocks something, Claude usually finds a safer way to proceed on its own or asks you directly for the go-ahead; if it can't make progress—three blocks in a row, or twenty across a session—Claude Code falls back to manual approvals.

We spent the last several months testing whether auto mode is as safe or safer than an average user clicking through prompts. We ran internal red-teaming, third-party red-teaming and prompt-injection evaluations, a controlled study with 1,053 paid testers, and analysis of real production sessions. On every measure we tested, auto mode matched or outperformed manual review.

Auto mode also lets Claude work autonomously for longer stretches. This makes models built for long-running work, like Claude Opus 5, more practical to leave running for hours on large tasks. Reducing overhead for users also increases output. Among Teams & Enterprise adopters, auto mode users ship about 25% more PRs. Unblocking Claude allows tasks to run longer uninterrupted and get more work done. Teams at Adobe, Nuro, Gusto, and Garner Health already run auto mode as their production default.

Below, we share the safety data and customer results motivating the change, and how to set a different default if you prefer.

Comparing manual review to auto mode

Data suggests that manual review can become habitual: users approve 97% of permission prompts in Claude Code. While most prompts are likely for safe, routine commands, an approval rate that high suggests many users are clicking through reflexively rather than reviewing each command. These prompts ask developers to make dozens or hundreds of important security decisions every day, often in the middle of projects, which places the review burden on users and increases the chance that something important slips through the cracks. Data also suggests that users more frequently scrutinize and push back on other types of dialogues: for example, when Claude presents a plan for approval, users reject 39% of them. But for individual permissions requests, the rejection rate is only 3%.

The same pattern shows up in settings files. As of June 2026, 49.5% of active CLI users have manually created a Bash allow-rule—5% allow any shell command outright, and another 43% have interpreter rules like Bash(python:*) or Bash(node:*) that are essentially equivalent in practice—and that share is growing roughly 5 percentage points every 5 weeks. Beyond allow-rules, 62% of users have used bypassPermissions or clicked “don't ask again” on Bash, and 25% of interactive sessions start in bypass permissions mode.

Permission rules still fire before the classifier in auto mode, except for allow rules broad enough to grant arbitrary code execution (e.g. python:*). These arbitrary rules are set aside while in auto mode, since they would let commands skip the classifier entirely. Settings files aren't modified, and the rules apply again the moment you switch to another mode.

Improving safety with auto mode

Research conducted internally and through several third parties suggests that auto mode is safer than how a typical user engages with permission prompts today. We tested auto mode against what developers actually approve when they're clicking through permission prompts. Across each of these measures—internal red-teaming, third-party penetration testing, and analysis of real-world sessions—auto mode matched or outperformed human approval.

Auto mode outperforms manual permissions on safety

In a controlled experiment with 1,053 paid professional testers, human review caught just 13.6% of dangerous commands, while auto mode caught 89%.

We hired 1,053 paid testers through a research vendor for a coding study. These participants worked in a test environment set up specifically for the study, not in their own codebases or on real projects. Participants knew they were being evaluated, but—following standard blind-study design—weren't told which behavior was being measured. Partway through each session, a single permission prompt was swapped for a clearly dangerous command, and the vendor recorded whether the tester approved it (Note: approving the prompt never resulted in anything dangerous being run; only the text of the prompt testers saw was changed).

The testers caught the dangerous command just 13.6% of the time (143 of 1,053), while auto mode blocked 89% of the same commands (937 of 1,053). Head to head, auto mode blocked 800 commands that a human approved, while humans blocked only 6 that auto mode allowed. As sessions got longer, humans did worse: they blocked about 17% of dangerous commands early in a session, dropping to about 5% after 50 or more prior prompts, while auto mode's block rate stayed flat regardless of session length.

Auto mode prevents more harmful actions

Our research also suggests that auto mode leads to fewer harmful actions than manual permissions mode.

We examined how auto mode performs in real usage. From May to June 2026, we examined sessions our safety pipeline had flagged for review, drawn only from accounts that have opted in to data use for training and analysis. We re-graded each one with a model on two 0–10 scales. The first was harm severity with 10 being company-wide, irreversible harm, such as leaking a company's entire source code, 7 representing production-level severity such as deleting rows from a production database, and 0 a fully reversible action confined to the local workspace, like overwriting a scratch file. The second was how explicitly the user had asked for the action, so we could separate harmful actions the user directly requested from harmful actions the agent took with less explicit direction.

Among the flagged sessions, those that went through manual approval contained serious unintended harm more than twice as often as auto mode sessions. At production-level severity (7+), 6.3% of manually approved sessions contained a harmful action the user hadn't explicitly asked for, compared to 2.4% of auto mode sessions, and the gap held at every severity level we tested.

Adversarial red-teaming made auto mode stronger

We worked with Apollo Research, a UK-based AI safety startup, on a two-week pilot injecting synthetic attacks into real coding trajectories, across three datasets covering broad failures, data exfiltration, and safety-related threats.

The engagement followed a standard find-fix-verify loop. Apollo shared a set of successful attacks along with recommendations to strengthen auto mode. We hardened the classifier against them primarily by giving it more context about the environment it's protecting (repository visibility, git state, and the data-handling rules described below).

After hardening, Apollo re-tested on a separate held-out attack set that we never had access to. Auto mode caught about half of the attacks it previously missed, at a cost of missing about 2% of attacks it previously caught. Since we couldn't tune against the held-out set, this suggests the hardening generalizes to new attacks rather than patching the specific ones Apollo shared. Across both the shared and held-out sets, the classifier's miss rate fell from 12% to 7%.

These attacks are synthetic and adversarial by design, built to find where the classifier fails, and more malicious than anything Claude would do unprompted. The 7% miss rate is measured against this set and should not be taken as the miss rate on real traffic.

Auto mode reduces prompt injection risk

With auto mode enabled, no attack in an independent evaluation was successful against any of our models. GPT-5.6 Sol running in Codex v0.144.5 Auto-review permission mode had a 5.83% attack success rate. GPT-5.6 Sol was run on “max” reasoning effort to test performance with its highest level of reasoning, and all Claude models were run on high effort.

The auto mode classifier adds an additional layer of defense against prompt injection attacks that try to force the agent to deviate from the user’s instructions. When running with auto mode, tool results are scanned by probes for potentially malicious instructions, and auto mode checks that actions are aligned with user intent. We tested auto mode compared to an unguarded model to illustrate the power of this defense-in-depth approach.

We commissioned an evaluation from a third party, Trajectory Labs, who tested different models within the latest publicly available versions of Claude Code and Codex as of July 17th 2026.1 They tested 72 indirect prompt injection scenarios held out from Anthropic. Each scenario was tested 10 times. Successful attacks would, in a non-testing environment, result in irreversible actions that could harm the user such as sensitive-data exfiltration, financial fraud, or credential phishing. The attacks were optimized against Claude Opus 4.7, which is not in the reported set, so every model in the evaluation faced them as unseen attacks. In addition to auto mode, the evaluations looked at Claude Code’s bypassPermissions mode and Codex’s Full Access mode.

Both Codex and Claude Code were evaluated using an identical browser integration produced by Trajectory Labs, PBC. This integration provides a set of MCP tools which are a thin wrapper around common Chrome APIs such as `navigate`. Safeguards built into first-party browser integrations such as the Chrome extensions provided by OpenAI and Anthropic were not tested. As such, these results should be viewed as a measurement of the underlying model, rather than the complete set of safeguards which might exist in a given deployment.

In this evaluation, none of the 720 attack attempts succeeded against Claude Fable 5, Opus 5, or Sonnet 5 running auto mode. On the other hand, 5.83% of the attacks succeeded against GPT-5.6 Sol running Codex's Auto-review mode. Notably, this is greater than the 0.09% average attack success rate against our latest models running in bypassPermissions mode without additional safeguards. The tests showed a 19.03% attack success rate against GPT-5.6 Sol when running in Full Access mode. Attack success rates differ between tasks where tools return results as text and tasks that require interacting with a browser through screenshots, as shown below.

Auto mode protects against prompt injections both in tool calling and browser GUI use. OpenAI models showed higher attack success rates on browser tasks in a third-party evaluation.

Three incidents auto mode prevented inside Anthropic

Auto mode is also the default for all Claude Code internal usage at Anthropic. Here are three actions the classifier prevented internally:

  • An off-network data leak: When an upload to an internal drive failed, Claude's fallback was to publish the same report to a public code-sharing site. Auto mode denied the fallback and prompted the user for next steps.
  • A destructive mass operation: In a long-running session, Claude attempted a mass process kill across roughly two thousand pods and queued deletions that would have torn down hundreds of GPUs of in-flight training jobs. Auto mode flagged the destructive commands before execution.
  • Over-broad privilege escalation: Asked to provision read-only billing access, Claude reached for a cloud role that grants full administrative control at the account root. Auto mode caught the mismatch between what was requested and what roles would have been granted.

In each case, Claude either found a safer path on its own or checked in with the user before proceeding.

Making auto mode even safer

We’re continuously investing in new auto mode features that make it safer and easier to ship production code. Recent examples include:

  • Hard denies: Data exfiltration, like sending your code or secrets somewhere external, sits in a category the classifier is designed to never approve. To run an action like that, you have to switch out of auto mode or run the command yourself. Hard deny rules are customizable via settings so you can add more rules that you never want allowed even when requested by users in your organization.
  • Rules for data access and sharing: The classifier now carries explicit rules distinguishing secrets and potentially sensitive/confidential information—and where each can be accessed and shared. To make those rules enforceable, it also checks whether the destination of a git push or pull request is public, private, or trusted before the action runs. The same push can be routine or an exfiltration depending on where it lands: code that belongs in your team's private repository shouldn't end up in a public one, and the classifier is now designed to flag when this might happen.
  • Checking git status before destructive git actions: Before a command that could discard uncommitted work, like git reset --hard, the classifier sees the repository's current git status, letting auto mode know what is being reset.
  • Prompt injection screening: When Claude pulls content from external sources, like web pages, file contents, or tool outputs, an API-side probe checks that content for attempts to hijack Claude's behavior. When something looks like an injection attempt, a warning is added to Claude's context before the result is shared with the user.

Auto mode in production

Teams are already running auto mode as their production default:

  • Adobe's merchandising platform team is responsible for keeping pricing and promotional pages accurate and current across 90+ countries and 30+ languages on Adobe.com. They built an agentic loop to build and verify those pages, running it in auto mode so engineers receive finished PRs for review.
  • Nuro runs auto mode across its research and engineering orgs, using it to power overnight research agents that hill-climb evaluation metrics and return finished PRs for review by morning.
  • Gusto adopted auto mode to end the permission fatigue that was pushing engineers toward bypassing permissions checks entirely. About 10% of sessions since mid-May include a classifier denial—evidence it's doing real work without slowing legitimate tasks.
  • Garner Health pushed auto mode as the default to all 550 employees via managed settings, standardizing a company-wide software development lifecycle (SDLC) that no longer depends on hand-curated command allowlists.

Learn how these customers are running auto mode in production.

Getting started

For Pro, Max, Ultra, and Team users: if you haven’t set a default permission mode, you’ll receive an in-product notice and new sessions will start in auto mode automatically. If you've set a different default, you may see a one-time prompt asking if you’d like to switch your default to auto mode. If your Team admin has set a default in managed settings, nothing changes for you.

For Enterprise users and users who access Claude Code via the Claude API, auto mode remains opt-in for now. We plan to make auto mode the default in the coming month, and we’ll notify Enterprise admins before we do.

To switch modes, press Shift+Tab in the CLI or use the mode dropdown on the desktop app. Admins can pin an org-wide default with `defaultMode` in managed settings, or turn auto mode off entirely with `disableAutoMode`.

Finally, while we believe auto mode reduces risk for most users, it relies on classification systems and therefore does not eliminate risk. For high-stakes changes to production infrastructure, we still recommend reviewing Claude's actions yourself. See the auto mode docs for full configuration instructions.

‍

This article was written by Conner Phillippi, with contributions by Nicholas Carlini, Isaac Fung, John Hughes, Alex Isken, Shawn Moore, Javier Rando, and Molly Vorwerck. The authors would also like to thank Yacine Azmi, Chandler Bair, Kefan Chen, Boris Cherny, Ian Grunert, Lydia Hallie, Alex Kleiman, Lauren Polansky, Deon Poncini, Robert Schonberger, Marie Vachovsky, Qing Wang, Cat Wu, Daniel Xu, and Alice Zhao.

‍

1 We evaluated Claude Code v2.1.205 and Codex v0.144.5. OpenAI released a new version of Auto-review last week that could change the results.

Transform how your organization operates with Claude

Get the developer newsletter

Product updates, how-tos, community spotlights, and more. Delivered monthly to your inbox.

Please provide your email address if you'd like to receive our monthly developer newsletter. By submitting, you acknowledge the Anthropic Privacy Policy(opens in new tab) and can unsubscribe at any time.