Running auto mode in production

How the teams at Nuro, Gusto, and Garner Health use auto mode to balance speed and safety at production scale.

  • Product Claude Code
  • Author Molly Vorwerck
  • Date August 7, 2026
  • Reading time 10 min
  • Share

Auto mode is now the default setting in Claude Code. Instead of asking you to approve every command an agent wants to run, a classifier evaluates each action and blocks ones that look potentially harmful.

Auto mode’s design resolves a common agentic coding tradeoff: speed vs. safety. Reviewing every command keeps a human in the loop, but once sessions stretch to hours or multiply in parallel, that oversight becomes the bottleneck. Skipping permission checks entirely is faster—and it’s also how prompt injection, scope drift, and the occasional deleted production resource get through.

Auto mode closes most of that gap. In internal evaluations, the classifier caught more dangerous actions than developers did when clicking through permission prompts by hand, and its performance held up under third-party red-teaming. And because sessions pause less often, Claude works 9x longer between interruptions than under the previous default—across all Claude Code usage.

To see how auto mode holds up in production, we spoke with teams at Nuro, Gusto, and Garner Health about how and why they use auto mode as their daily driver to balance speed with safety in their production environments.

Powering longer running autonomous agents at Nuro

Nuro, the physical AI company developing universal Level 4 autonomous driving technology, adopted Claude Code in late 2025, and by March it was the most popular agentic coding tool at the company.

Before auto mode shipped, staff software engineer Kai Zhou had already started prototyping an internal stand-in: a hook that sent each pending action to a small model, auto-approved the routine 90 percent of the time, and routed anything sensitive to Slack for a human to review. The prototype answered a real tension: engineers hated babysitting approval prompts, but from a company security and legal standpoint, skipping permissions outright was too dangerous to sanction. When auto mode shipped, Kai shelved the side project.

Today, Kai runs auto mode for everything he writes.

"I don't want to sit there and click approve all the time," said Kai. "I use auto mode for 100 percent of my coding work. Most of the time, I open three or four sessions running auto mode in parallel and just check in when I need to.”

The exception is work that touches other teams. For instance, when Claude Code reviews a Pull Request on his behalf, Kai switches back to interactive mode and reviews each one before it goes out.

Auto mode doesn’t run unconstrained, either. Nuro leans heavily on skills, and engineers deny the most dangerous commands, like recursive deletes, outright in their settings. The classifier makes its judgment calls inside those guardrails.

The bigger auto mode unlock, however, has been the ability to kick off work that keeps running after engineers are done for the day. Specifically, Kai’s team uses auto mode to power long-running research agents that hill-climb the evaluation metrics behind its autonomous-driving stack: tasks with a clear, measurable signal an agent can iterate against on its own.

Overnight, an agent can study false negatives flagged by the evaluation suite, draft a proposal, run experiments, and keep iterating on the results. The approach extends to any task with a clear evaluation method—another team at Nuro uses it to shrink the memory footprint of a specific binary—because the metric itself tells the agent whether it’s improving or regressing.

"The other day, I kicked off an agent at 10 p.m. and it kept running until 5 a.m.—and it gave me three PRs in the morning," Kai said. "I think it's pretty impressive. Only auto mode enables this kind of workload."

Shipping PRs faster and safer at Gusto

At Gusto, a leading SMB technology company, the move to auto mode started as a proactive security upgrade.

Martin Emde, who works on the company's AI Dev Tools team, had watched permission fatigue slow the team down. Auto mode gave them the same velocity without sacrificing control or security, and since adoption took hold across engineering, the overall permissions burden has noticeably declined.

Martin has kicked off 2,425 Claude Code sessions since December, with auto mode as his daily driver. Cross-repo work that used to stall on folder-access approvals now runs uninterrupted, and unattended jobs, like compiling daily notes from GitHub, Slack, and Jira, run on their own. In his team’s own analysis, roughly 10% of session transcripts since mid-May 2026 included an auto mode denial, evidence the classifier is doing real work without dragging on legitimate tasks.

“Auto mode gave us a safer balance between speed and control," Martin said. "We were able to remove the repeated prompts and increase productivity without compromising safety. We can see that auto mode blocks at the right time, which gives us the confidence to move quickly."

Chad Kunsman, a member of Gusto’s AIT Cloud Engineering team, came to the same conclusion from the other direction. His work—endpoint investigations, log audits, connector management, doc ingestion across a stack of MCP servers—runs in short, twenty-minute bursts rather than overnight marathons. He wasn't looking for longer runs; he wanted the hands-off pace of bypass permissions without the exposure of a bad prompt, or a prompt injection, slipping through.

"Given the protection against prompt injection, and the way it checks that what you're doing actually lines up with what you asked for, it's the better choice than bypass permissions and far faster than permission prompts," said Chad.

On the rare occasions the classifier does step in, Chad says it's on the mark. "When it stopped me, it made sense and explained why. It was drifting from what I'd originally asked, and it checked in. It wasn't off base at all."

Chad still steps out of auto mode for his most sensitive work. When a session has its teeth into production infrastructure—Terraform, AWS, direct POST calls against live APIs—he switches to accept edits and verifies each tool call by hand. “You have to weigh the amount of time you’re saving against what it could reasonably make a mistake on, and how catastrophic that would be,” he said. “Ultimately, you’re still responsible for what happens.”

That judgment operates inside a broader defense-in-depth setup: Gusto routes its MCP traffic through a governed proxy layer with tool guards and prompt inspection, so agents work with tightly scoped permissions before auto mode ever weighs in.

Accelerating the software development lifecycle (SDLC) at Garner Health

Garner Health, the healthcare technology company, rolled out Claude Code in February to all 550 employees across every function. The tool is wired into all the core systems including Salesforce, Zendesk, and Snowflake, and employees are encouraged to spend about two hours a week automating the most repeatable parts of their job.

Before auto mode, that scale came with overhead. Evan Magnussen, Garner's platform engineering manager, describes permission management as a tedious cycle of hand-curating approved command lists and watching piped commands get rejected.

Today, Evan and most of his colleagues use auto mode in every session, from researching the codebase to managing external integrations through MCP.

“We've built out a standardized software development lifecycle for the entire engineering organization that is really only possible because of auto mode,” Evan said. “Employees view it as a weight off their shoulders. They don’t have to monitor their agents for hours on end anymore."

That lifecycle runs as a plugin of standardized skills. An agent picks up a task, explores the context it has access to, commits context files to the repository, runs what Evan calls “antagonistic research” to pressure-test its own assumptions, and then moves on to implementation—pausing for a human only when it needs context it can’t find on its own. The research-heavy stages, Evan notes, weren’t possible before auto mode.

Out of the box, the classifier has needed little tuning. Evan’s one adjustment mirrors Kai’s at Nuro: he configured auto mode not to approve actions that communicate with other people, like sending Slack messages or emails.

“I personally don’t like Claude to just act on my behalf when I’m communicating with another person,” he said. Teams working on core intellectual property—the most skeptical of skipping permissions before auto mode—learned to tune the classifier’s injected prompts to be more or less permissive for their work.

His advice for other enterprises rolling it out? Lean in and build the right controls so that you can empower engineers while ensuring safe deployment. “If we were to say, everyone go build your own workflows, and we have no telemetry, that would be very dangerous,” Evan said. “Because we have the telemetry, because we’ve built out workflows that are relatively standard, we have much more confidence.”

Get started with auto mode in Claude Code.

Transform how your organization operates with Claude

Get the developer newsletter

Product updates, how-tos, community spotlights, and more. Delivered monthly to your inbox.

Please provide your email address if you'd like to receive our monthly developer newsletter. You can unsubscribe at any time.