Introducing a model router for Claude Enterprise

  • Product Claude Enterprise, Claude apps
  • Date December 14, 2026
  • Reading time 5 min
  • Share

A model router for the unified Claude experience, which brings chat and Cowork together, is available today in beta for Claude Enterprise. Once an admin turns it on, Auto becomes the default in the model picker. Claude then reads the first message of each new chat to choose the model (Claude Haiku 5.5, Sonnet 5.5, or Opus 5.5) and effort level.

People use Claude for everything from fixing grammar to building a strategic plan, and it isn’t always clear which model to choose. To manage cost, some organizations set one default model for all users or limit access to frontier models, but that can also keep employees from using a more capable model when their work calls for one.

The model router is designed to match the model to the task, so complex work gets a more capable model and simple work doesn't use more than it needs. That helps balance cost and intelligence, and team members don't have to choose a model for every chat.

“From a rollout perspective, the new model router takes away a decision we’d otherwise have to train every user on. Staff get the right model for the job without having to think about it.”
Dan Powell Head of Platform, Tourplan

Matching the model to the task

Auto matches the model to the task: Haiku for simple tasks, Sonnet for everyday work, and Opus for complex work.

At launch, Auto picks a model based on the type of work in the first message:

  • Haiku 5.5 takes on short, simple tasks, such as summarizing an email thread, extracting data, or fixing grammar.
  • Sonnet 5.5 handles everyday work, such as drafting documents, updating records across connected apps, and completing finance and accounting tasks.
  • Opus 5.5 takes on multi-step or high-stakes work, such as data analysis, and strategy and planning.

How Auto matches models to tasks may change over time, including as new models become available.

Auto picks a model once there's a specific task, such as drafting a document or analyzing data. If a chat opens with a greeting like "Hi, Claude" or a general question, it usually starts on Sonnet 5.5 until there's a task to match. Once it picks, the rest of the conversation generally stays on that model to preserve the prompt cache. With prompt caching, Claude can reuse the earlier conversation, typically at about 5–10% of the standard input cost, instead of reprocessing it with every message. Each model has its own cache, so switching mid-chat means reprocessing the full conversation at a higher cost.

Once admins enable Auto, it becomes the default in the model picker for members who have access to it. Team members can still switch to any other model available to them.

Managing cost

Auto’s impact on cost depends on your organization’s mix of work and the models you use today. Organizations with more complex work may see more Opus usage, while those with simpler work may see more Sonnet and Haiku. In Anthropic’s testing, Auto was roughly cost neutral overall, though results varied by organization. Those that previously defaulted to smaller models, like Sonnet or Haiku, tended to pay slightly more after enabling Auto.

Organizations can use the model router in place of other model controls, such as defaulting everyone to a smaller model or restricting access to frontier models. Although Auto isn’t designed to cost less than those controls, it helps you direct frontier model spend to the work that benefits most.

There’s no additional charge for using the router, and each chat session is billed at the standard rate for the model Auto picks.

Measuring impact

Admins can see how Auto is working for their organization on a new page in Analytics, which shows how many members and chats use Auto, which models handle those chats, and how usage and spend have changed since Auto was enabled.

Managing Auto access

Auto is opt-in only. Admins can turn it on for the whole organization or for custom roles, and it becomes the default in the model picker for those team members.

Turning on Auto overrides any model and effort limits you’ve set for Haiku 5.5, Sonnet 5.5, and Opus 5.5 in the unified Claude experience, so members with Auto can use all three models. Your limits for other models, including Fable, won’t change.

Members on Efficient mode don’t have access to Auto, and it isn’t yet available for some organizations, including those that use zero data retention, a HIPAA-ready configuration, or customer-managed encryption keys.

Getting started

Visit the Help Center to learn how to turn on Auto for your organization.

Transform how your organization operates with Claude

Get the developer newsletter

Product updates, how-tos, community spotlights, and more. Delivered monthly to your inbox.

Please provide your email address if you'd like to receive our monthly developer newsletter. You can unsubscribe at any time.