Automate security reviews with Claude Code

  • ProductClaude Code
  • DateAugust 6, 2025
  • Reading time4 min
  • Share

Today we're introducing automated security reviews in Claude Code. Using our GitHub Actions integration and a new /security-review command, developers can easily ask Claude to identify security concerns—and then have it fix them.

As developers increasingly rely on AI to ship faster and build more complex systems, ensuring code security becomes even more critical. These new features let you integrate security reviews into your existing workflows, helping you catch vulnerabilities before they reach production.

Review code for vulnerabilities from your terminal

The new /security-review command lets you run ad-hoc security analyses from your terminal before committing code. Run the command in Claude Code, and Claude will search your codebase for potential vulnerabilities and provide detailed explanations of any issues found.

This command uses a specialized security-focused prompt that checks for common vulnerability patterns including:

  • SQL injection risks
  • Cross-site scripting (XSS) vulnerabilities
  • Authentication and authorization flaws
  • Insecure data handling
  • Dependency vulnerabilities

You can also ask Claude Code to implement fixes for each issue after they’re identified. This keeps security reviews in your inner development loop, catching issues early when they're easiest to fix.

Automate security reviews for new pull requests

The new GitHub action for Claude Code takes security reviews a step further by automatically analyzing every pull request when it's opened. When configured, the action:

  • Triggers automatically on new pull requests
  • Reviews code changes for security vulnerabilities
  • Applies customizable rules to filter out false-positives and known issues
  • Posts comments inline on the PR with any concerns found, including recommendations for fixes

This creates a consistent security review process across your entire team, ensuring no code reaches production without a baseline security review. The action integrates with your existing CI/CD pipeline and can be customized to match your team's security policies.

2 screenshots showing vulnerabilities that were caught by Claude Code, leaving comments in GitHub.

Improving product security at Anthropic

We're using these features ourselves to help secure the code our team ships to production, including Claude Code itself. Since setting up the GitHub action, this has already caught security vulnerabilities in our own code and prevented them from being shipped.

For example, last week, our team built a new feature for an internal tool that relied on starting a local HTTP server meant to accept local connections. The GitHub action identified a remote code execution vulnerability exploitable through DNS rebinding and it was fixed before the PR was ever merged.

A GitHub comment showing a remote code execution vulnerability

In another case, an engineer built a proxy system to enable secure management of internal credentials. The GitHub action automatically flagged that this proxy was vulnerable to SSRF attacks, and we promptly fixed this issue.

A GitHub comment showing a SSRF attack vulnerability

Getting started

Both features are available now for all Claude Code users. To start using automated security reviews:

  • For the /security-review command: Simply update Claude Code to the latest version and run /security-review in your project directory. See the documentation to customize your own version of the command
  • For the GitHub action: See the documentation for step-by-step installation and configuration instructions

Transform how your organization operates with Claude

Get the developer newsletter

Product updates, how-tos, community spotlights, and more. Delivered monthly to your inbox.

Please provide your email address if you'd like to receive our monthly developer newsletter. You can unsubscribe at any time.