Behind the model launch: What customers discovered testing Claude Opus 4.6 early

Inside the tight window between pre-production access and public launch, when customers race to test what a new Claude model can really do.

  • CategoryPerspectives
  • DateFebruary 9, 2026
  • Reading time8 min
  • Share

Before a new Claude model goes live, a small group of customers gets access days before the rest of the world. They work with pre-production research models, test them against real workloads to figure out what the model is great at, where it breaks, and whether it's ready to ship to their own users the moment Anthropic launches it publicly. Their honest assessments — what works and what doesn't — directly shape the version of the model Anthropic ultimately ships.

The review window is tight. Teams clear their calendars, spin up war rooms, and start throwing their hardest problems at the model. Behind the scenes, it's late nights, many cups of coffee, and Slack channels lighting up at odd hours. What their customers eventually see is polished—but the process of getting there is a lot messier and a lot more fun.

For this piece, we wanted to pull back the curtain on what this looks like. Harvey, bolt.new, Shopify, and Lovable all gave us a look inside their early access period with Claude Opus 4.6: the approaches they took, the breakthroughs they found, and what they learned before anyone else.

Getting ready for model testing

How teams kick things off depends a lot on what they're building.

bolt.new spun up a dedicated Slack channel and deliberately avoided sharing impressions early so they wouldn't bias each other.

Harvey's research team brought in experienced lawyers to test the model on legal tasks while running it through BigLaw Bench, their benchmark for real-world legal work.

Shopify's engineers started feeding the model into iterative planning loops they'd already built around Claude.

At Lovable, the team that manages models and evals kicked into gear immediately—running benchmarks while engineers booked time to do what they call "vibe checks," building apps with the new model to feel out where it's stronger. Alexandre Pesant, engineering lead at Lovable, said, "It's a bit like Christmas."

The approaches were different, but the instinct was the same: throw your hardest problems at the model first.

When the results start coming in

Once testing is underway, teams are watching for two things: how the model scores on their benchmarks, and how it feels in practice. Both matter, and they don't always tell you the same thing.

Harvey's BigLaw Bench results came back at 90.2%—the first Anthropic model to break 90% on that benchmark, with 40% of tasks receiving perfect scores. But it was the qualitative reaction that stuck.

One of their internal lawyers ran a single query and came back saying the output felt "smart and analytical, like it's actually thinking." When your structured evals and your subject matter experts are both saying the same thing, that's a strong signal.

bolt.new.new combined their automated eval platform—which tests build quality, bug fixing, codebase understanding, and design aesthetics—with hands-on stress testing. By the end of the first day, they had a shared doc full of deployed test apps and specific observations.

One developer had a waterfall graph bug that had failed five-plus attempts with the previous model. Opus 4.6 diagnosed it on the first try, finding eight parallel HubSpot API searches firing simultaneously and additional queries bypassing rate-limit protection by using raw fetch instead of the project's rate-limited wrapper.

At Shopify, Paulo Arruda, a Staff Engineer, described a moment that flipped the usual dynamic: "I asked Opus 4.6 to move something from one page into another menu item — that's all I said. I didn't specify any details. It not only moved it but went above and beyond, creating a lot of details I didn't even know I wanted until I saw them. It anticipated my next ask and just did it. I found myself saying 'You're absolutely right' to the AI instead of the other way around, which had been the pattern before."

Ben Lafferty, a Staff Engineer on Shopify's Assistants team, pushed in a different direction. He had Opus 4.6 port a large library from TypeScript to Ruby for an internal prototype. "It created a shim to run against the existing test cases in the repo, then ported over almost the entire spec in one shot while validating against the original test set," he said. "Instruction following is significantly improved. This was one of the first early access periods where I haven't had substantial feedback to give."

At Lovable, the testing ran on two tracks.

The team ran design benchmarks and complex task evals to get the structured picture, but they also performed what they call "vibe checks"—engineers building apps with the new model to feel where it's stronger and where it breaks.

"It's always a bit of a race to discover the new rough edges," said Alexandre Pesant.

His own stress test was a side project involving complicated subway mapping and itinerary logic, something he'd tried with previous models and hit a wall on. With Opus 4.6 and max effort turned up, the model pushed past the point where he expected it to stall.

"I kind of know when things are not going to work or if we're hitting the limits," he said. "It went further than others." He also noticed a broader shift: with the model's ability to use the browser and test on its own inside Lovable, "you can feel a difference in autonomy."

What it's like on the other side

By the time early access wraps up, teams have a clear picture of what they're working with. Every team we talked to kept coming back to the same point: the relationship with the model is changing.

“Opus 4.6 diagnosed bugs on the first try that we'd failed to fix across five-plus attempts with previous models. The jump in reasoning depth is real," said Garrett Serviss, VP of Marketing at bolt.new.

"For me, Opus 4.6 is the first model from Anthropic that feels like a true collaborator in my day-to-day work," said Ben Lafferty at Shopify. "The time horizon of tasks that I can hand off to the model continues to grow."

"Claude Opus 4.6 is an uplift in design quality," said Fabian Hedin, co-founder of Lovable. "It's more autonomous, which is core to Lovable's values. People should be creating things that matter, not micromanaging AI."

Of course not all of the feedback was glowing, and that's the point. Early testers directly inform what version of the model Anthropic ultimately ships. The whole process only works because teams are as candid about what's not working as they are about what is, and they know that candor actually goes somewhere.

"We get to shape the future of tools our engineering organization will use," said Paulo Arruda at Shopify. "We're not just passive testers — we're partners in development. When we identify issues or patterns, Anthropic listens and iterates."

‍

‍

Transform how your organization operates with Claude

Get the developer newsletter

Product updates, how-tos, community spotlights, and more. Delivered monthly to your inbox.

Please provide your email address if you'd like to receive our monthly developer newsletter. You can unsubscribe at any time.