Best practices for computer and browser use with Claude

Practical guidance for developers building computer and browser use integrations with the Claude model family.

  • Product Claude Platform
  • Date May 13, 2026
  • Reading time 42 min
  • Share

Claude's latest models represent a significant step forward in computer and browser use capabilities. Because of these features, LLMs are now able to power increasingly complex agentic systems that power real work, like building software applications and automating workflows across multiple, disparate technologies.

In this blog post, we share best practices for using Claude with computer and browser use, ranging from simple configuration changes to more advanced integration patterns. We hope this piece helps as you start integrating Claude's computer and browser use capabilities into your product. We are also releasing a new demo implementation which encapsulates some of these best practices and provides additional tools useful for developing on top of Claude's computer use capabilities.

Note that these recommendations apply to the Claude 4.6 family (Opus 4.6, Sonnet 4.6, Haiku 4.5) and Claude Opus 4.7 unless otherwise noted. Where guidance differs between the 4.6 family and Opus 4.7, we call it out inline. Our findings are based on internal experimentation and may be updated in the future as new models and techniques emerge.

Getting started: resolution and scaling

Click accuracy is the foundation of any computer use integration. If clicks don't land where they should, nothing downstream works: forms don't get filled, buttons don't get pressed, and workflows fail. The single highest impact optimization is also one of the simplest: pre downscale your screenshots before sending them to the API.

Ensure proper scaling

When you send a screenshot to Claude’s Computer Use API, the model sees it and returns click coordinates in the display_width_px / display_height_px coordinate space you specified. But there's an important constraint: the API has internal processing limits on image size. Images that exceed these limits get downscaled before the model sees them, which means the model is clicking based on a degraded version of the image while your harness expects coordinates aligned to the original resolution.

For our Claude 4.6 model family, the API's limits are:

  • Max long edge: 1568 pixels
  • Max total pixels: 1.15 megapixels
  • Images exceeding either limit get internally downscaled

Our Opus 4.7 model supports higher resolution. The limits are:

  • Max long edge: 2576 pixels
  • Max total pixels: 3.75 megapixels
  • Images exceeding either limit get internally downscaled

When the coordinate space and the model's perceived image don't match, the model's predicted clicks land on a display scale different from the image it's actually seeing. This is the primary cause of click inaccuracy at high resolutions. The fix is straightforward: always downscale your screenshots to fit within these limits before sending them to the API. We consistently observe significant accuracy degradation when images exceed the limits, and this single change is worth more than almost any other optimization.

Start with 1280x720. This is a safe, practical default for most use cases. It uses about 80% of the pixel budget, stays well within both the long edge and total pixel limits, and is a standard resolution that models have seen during training. It works well for both modern web UIs and legacy desktop applications.

If you are using Opus 4.7, we recommend starting with 1080p, as this brings a meaningful quality lift over 720p and provides a good balance between token use and performance.

For developers who want to maximize the visual information the model receives, we also recommend a "max API fit" approach: computing the optimal resolution per-image based on the source's native aspect ratio:

import math

# 1568 for 4.6 family, 2576 for Opus 4.7
MAX_LONG_EDGE = 1568

# 1.15MP for 4.6 family, 3.75MP for Opus 4.7
MAX_PIXELS = 1_150_000

def compute_max_api_fit(native_w, native_h):
    """Compute the largest resolution that fits API limits
    while preserving aspect ratio."""
    aspect = native_w / native_h

    # Compute max dimensions from pixel budget
    h_from_pixels = math.sqrt(MAX_PIXELS / aspect)
    w_from_pixels = h_from_pixels * aspect

    # Apply long edge constraint
    if native_w >= native_h:
        w = min(w_from_pixels, MAX_LONG_EDGE)
        h = w / aspect
    else:
        h = min(h_from_pixels, MAX_LONG_EDGE)
        w = h * aspect

    # Never upscale beyond native
    w = min(w, native_w)
    h = min(h, native_h)

    return int(w), int(h)

This approach is slightly more complex but avoids aspect ratio distortion and uses the full pixel budget available for each image. The accuracy improvement over a fixed 1280x720 is modest, but it's a straightforward implementation that avoids the distortion that occurs when forcing a 16:9 source into a 4:3 display resolution.

Resolutions to avoid:

  • Native resolution (unscaled): Unless your source images happen to be below the resolution limits, sending native resolution screenshots is the most common cause of poor click accuracy.
  • Very low resolutions (below 960x540): With low resolution images, too much detail is lost for the model to accurately identify small UI elements.
  • If on MacOS: A common issue for browser use is that the screenshots on MacOS are often captured with a device pixel ratio of 2, which means that you can end up with images that are 2x the resolution of the screen coordinates.
  • If you are on the 4.6 family, avoid 1920x1080 and above: These exceed the pixel limit and will be silently downscaled. On Opus 4.7 the ceiling is higher (3.75 MP), so 1080p and 1440p is within budget; still avoid native 4K without downscaling.

Coordinate scaling

When you resize a screenshot before sending it, the model returns click coordinates in the display resolution you specified. You must scale these back to your actual screen resolution before executing the click:

# Your screen is screen_w x screen_h
# You sent a screenshot resized to display_w x display_h
scale_x = screen_w / display_w
scale_y = screen_h / display_h

screen_x = int(api_returned_x * scale_x)
screen_y = int(api_returned_y * scale_y)

This is straightforward but critical, because if you forget to scale or display_width_px / display_height_px don't match the actual dimensions of the image you sent, every click will be consistently offset

Content ordering in the messages array

When constructing your messages content array, place the text instruction before the image, as depicted in the code snippet below. This lets the model know what it's looking for as it processes the screenshot, which improves click accuracy.

# RECOMMENDED — text instruction first, then screenshot:
content = [
    {"type": "text", "text": "Click on the Submit button"},
    {"type": "image", "source": {"type": "base64", "media_type": "image/png", "data": screenshot_b64}},
]

# NOT RECOMMENDED — image first, then text:
content = [
    {"type": "image", "source": {"type": "base64", "media_type": "image/png", "data": screenshot_b64}},
    {"type": "text", "text": "Click on the Submit button"},
]

Diagnosing click issues

If clicks are missing their targets, it often boils down to one of the causes, below:

SymptomLikely causesTry this
Clicks consistently offset in one direction
  • display_width_px / display_height_px don't match the actual image dimensions sent
  • Screenshot exceeds API limits and is being silently downscaled
  • Content ordering is image-first instead of text-first
  • Ensure display dimensions exactly match your resized screenshot, not your native resolution
  • Pre-downscale to 1280x720 or use compute_max_api_fit
  • Move text instruction before the image in the content array
Clicks land in roughly the right area but miss the target
  • Target is very small (checkbox, icon, toggle)
  • Source image was very high resolution (4K+) and detail was lost during downscaling
  • Aspect ratio distortion from forcing a non-native aspect ratio
  • Enable enable_zoom: True for dense UIs
  • Capture at a lower DPI or crop to the relevant screen region before downscaling
  • Preserve the source aspect ratio when resizing
Model clicks the wrong element entirely
  • Ambiguous instruction ("click Submit" when multiple submit-like buttons exist)
  • Visually similar elements near the target
  • UI is too complex for a single instruction
  • Use more specific prompts with positional context ("click the blue Submit button in the bottom-right of the form")
  • Break complex interactions into smaller steps
  • Provide additional context about the page layout
Accuracy is poor across the board
  • Screenshots are being sent above API limits
  • Source images are from very high-resolution displays (4K+) with extreme compression ratios
  • Resolution is too low, losing critical detail
  • Pre-downscale all screenshots to fit within limits
  • For 4K+ sources on the 4.6 family, Sonnet is more robust to heavy downscaling than Opus 4.6. On Opus 4.7 this gap largely closes, use the 4.7 pixel budget (up to 3.75 MP) so less downscaling is needed in the first place.
  • Try 1280x720 as a baseline; if too lossy, use compute_max_api_fit

Model selection for clicking tasks

Based on our internal testing, Claude Sonnet 4.6 tends to be more mechanically precise at clicking (better spatial accuracy, fewer near misses) while Claude Opus 4.6 brings stronger reasoning. Sonnet 4.6 is also more robust when source images require heavy downscaling.

Opus 4.7 narrows this gap: Through testing, we have found its clicking precision is roughly on par with Sonnet 4.6, and its higher resolution budget reduces the amount of downscaling needed in the first place, making it a strong choice when you want Opus-level reasoning paired with strong click accuracy.

For most tasks, we recommend starting with Sonnet 4.6, which provides the best balance of clicking accuracy, reasoning, and cost. Choose Opus 4.7 when you want stronger reasoning, particularly if using high-resolution source images. Haiku 4.5 remains an excellent option when latency is the priority. Advanced workflows may still benefit from an orchestrator + sub-agent pattern where a reasoning model handles planning and decision-making while Sonnet or Haiku executes the mechanical clicking steps.

Handling small targets

Click accuracy degrades as targets get smaller. Large and medium UI elements (buttons, input fields, and standard menu items) are reliable across all resolutions within the safe zone. The challenge is with small and tiny targets, like checkboxes, system tray icons, dropdown arrows, small toggle switches, and tree view expand/collapse buttons.

If your application involves clicking small targets frequently, consider these strategies:

Use zoom for dense UIs. Claude 4.6 and 4.7 models support a zoom capability that lets the model inspect specific screen regions at higher resolution before clicking. Enable it in your tool configuration:

{
    "type": "computer_20251124",
    "name": "computer",
    "display_width_px": 1280,
    "display_height_px": 720,
    "enable_zoom": True
}

Make targets larger. If you control the UI being automated, increasing the size of click targets (even modestly) has a disproportionate impact on reliability. This might mean using a lower system DPI, zooming in the browser, or adjusting UI scaling settings.

Use keyboard alternatives for tiny targets. For very small elements, such as system tray icons or tiny checkboxes), keyboard shortcuts or tab-based navigation can be more reliable than clicking. If your workflow allows it, prompting the model to use keyboard interactions for specific steps can improve success rates.

Consider source image resolution. Screenshots from 4K+ displays that get compressed down to 720p lose significant detail (for example, a 16px checkbox at 3840x2160 native becomes roughly 5px at 1280x720 display resolution, which makes the target much smaller and therefore more difficult to hit). If you're working with very high-resolution displays, consider using Opus 4.7, which has a higher resolution limit than previous models. If using 4.6 models, consider capturing at a lower DPI, using display scaling to enlarge UI elements, or focusing the screenshot on the relevant portion of the screen rather than the full display. Because these models represent more information with less pixels, we’ve observed that performance degrades as source image scale increases, meaning more compression is needed.

Approaches we tested that didn't help

We experimented on internal evaluations with several popular optimization techniques and did not find consistent uplift from these approaches, though results may vary depending on the specific situation:

  • Breaking the image into smaller tiles: Splitting a screenshot into quadrants or regions and sending them separately did not improve click accuracy.
  • Overlaying a grid pattern with coordinates: Adding a visual coordinate grid to screenshots to help the model localize targets did not produce reliable gains.
  • Resize algorithm choice: PIL LANCZOS, sips, and other common resize algorithms produced identical results. Use whatever is convenient for your stack.

Inspecting failures

If the model acts unpredictably after trying the fixes above, log the full transcripts and overlay the predicted clicks on the source screenshots to understand what the model is actually seeing and deciding.

Some failures aren't about click accuracy at all. For example, certain dropdown menus may invoke system-level UI that the browser viewport doesn't capture—the model appears to be failing the task, but it simply can't see the menu it needs to interact with. In cases like these, the model should rely on alternative methods such as JavaScript execution, keyboard navigation, or direct document object model (DOM) manipulation rather than clicking.

Quick reference

How to scale and prepare an image for computer use

import math
from PIL import Image
import base64
import io

# 1568 for 4.6 family, 2576 for Opus 4.7
MAX_LONG_EDGE = 1568

# 1.15MP for 4.6 family, 3.75MP for Opus 4.7
MAX_PIXELS = 1_150_000

def prepare_screenshot(screenshot: Image.Image, native_w: int, native_h: int) -> tuple[str, int, int]:
    """Resize a screenshot to fit API limits and return base64 + display dimensions."""

    # Option A: Fixed 720p (simple, reliable)
    display_w, display_h = 1280, 720

    # Option B: Max API fit (maximizes fidelity)
    # display_w, display_h = compute_max_api_fit(native_w, native_h)

    resized = screenshot.resize((display_w, display_h), Image.LANCZOS)

    buffer = io.BytesIO()
    resized.save(buffer, format="PNG")
    b64 = base64.standard_b64encode(buffer.getvalue()).decode()

    return b64, display_w, display_h


def scale_coordinates(api_x: int, api_y: int, display_w: int, display_h: int,
                      screen_w: int, screen_h: int) -> tuple[int, int]:
    """Scale API-returned coordinates back to native screen space."""
    screen_x = int(api_x * (screen_w / display_w))
    screen_y = int(api_y * (screen_h / display_h))
    return screen_x, screen_y


def compute_max_api_fit(native_w: int, native_h: int) -> tuple[int, int]:
    """Compute the largest resolution that fits API limits while preserving aspect ratio."""
    aspect = native_w / native_h
    h_from_pixels = math.sqrt(MAX_PIXELS / aspect)
    w_from_pixels = h_from_pixels * aspect

    if native_w >= native_h:
        w = min(w_from_pixels, MAX_LONG_EDGE)
        h = w / aspect
    else:
        h = min(h_from_pixels, MAX_LONG_EDGE)
        w = h * aspect

    w = min(w, native_w)
    h = min(h, native_h)
    return int(w), int(h)

Usage:

import anthropic
from PIL import Image

client = anthropic.Anthropic()

# Capture screenshot (your method here)
screenshot = Image.open("screenshot.png")
native_w, native_h = screenshot.size

# Prepare for API
b64, display_w, display_h = prepare_screenshot(screenshot, native_w, native_h)

# Send to Claude — text before image
response = client.beta.messages.create(
    model="claude-sonnet-4-6",
    max_tokens=4096,
    betas=["computer-use-2025-11-24"],
    messages=[{
        "role": "user",
        "content": [
            {"type": "text", "text": "Click on the Submit button"},
            {"type": "image", "source": {"type": "base64", "media_type": "image/png", "data": b64}},
        ]
    }],
    tools=[{
        "type": "computer_20251124",
        "name": "computer",
        "display_width_px": display_w,
        "display_height_px": display_h,
    }],
)

# Scale coordinates back for execution
api_x, api_y = extract_click_coords(response)  # your parsing logic
screen_x, screen_y = scale_coordinates(api_x, api_y, display_w, display_h, native_w, native_h)

Tuning thinking effort for computer use

Claude's latest models support adaptive thinking, a setting which lets Claude decide how much to reason through intermediate steps before acting. Instead of manually setting a thinking token budget, adaptive thinking lets Claude dynamically determine when and how much to use extended thinking based on the complexity of each request. For computer use, this means Claude can think through what it's seeing on screen, plan multi-step interactions, and self-correct before committing to a click or keystroke.

With adaptive thinking, Claude's thinking depth is controlled via the thinking parameter with an effort level: low, medium, high,xhigh (with Opus 4.7),and max. More thinking means more reasoning per action, but also more output tokens, higher latency, and higher cost.

The natural question: depending on the model, how much thinking is optimal for computer use?

Claude Opus 4.7

We tested each thinking effort level across a suite of end to end UI automation tasks spanning desktop applications, browsers, and multi-application workflows.

Opus 4.7 outperforms the 4.6 family. On the OSWorld Verified benchmark, we find that Opus outperforms all 4.6 family models at equivalent token usage and effort settings. Opus 4.7 on low effort scores similarly to Sonnet 4.6 on max, while using ~1/10th the tokens per task. For difficult tasks, Opus 4.7 is the obvious choice.

Setting effort to high achieves close to the highest task success rate while using roughly half the output tokens of max. Compared to Opus 4.6, low, medium and high all use approximately the same amount of tokens while improving score on OSWorld. During our internal testing, Max effort used more tokens and provided the best score. The table below outlines our recommendations for when to use each thinking effort level.

Recommendations for effort levels

ScenarioThinking effortWhy
Default for most use caseshighOpus 4.7 is best for difficult tasks. Using high will give the model enough reasoning to plan over complex multi-step interactions without significantly increasing token usage.
High-throughput / cost-sensitivelowLower token usage while providing quality between Opus 4.6's high and max effort settings.
Simple, well-defined workflows / fastestSuggest trying Sonnet 4.6Use if low latency is the highest priority. Adequate for short, predictable tasks where the UI is consistent and the workflow is known.
Complex, one-shot tasksmaxUse when tasks are highly challenging and you need to get it right on the first attempt.

Claude 4.6 models

We tested each thinking effort level across a suite of end to end UI automation tasks spanning desktop applications, browsers, and multi-application workflows.

Two patterns stand out:

‍Medium effort is the sweet spot. Setting effort to medium achieves close to the highest task success rate while using roughly half the output tokens of high. Beyond medium, performance somewhat plateaus. Notably, when tasks are retried, medium and high converge to the same success rate. This means high effort may help the model get a difficult task right on the first try, but given multiple attempts, medium may get there as reliably at lower cost.

A little thinking goes a long way. low effort is a surprisingly strong option. It actually uses fewer total output tokens than disabling thinking entirely (the model makes fewer mistakes and needs fewer retry cycles), while matching or slightly exceeding no-thinking accuracy. This makes it the best option for cost-sensitive, high-throughput workloads. The table below outlines our effort recommendations.

Recommendations for effort levels

ScenarioThinking effortWhy
Default for most use casesmediumBest accuracy-to-cost ratio. Gives the model enough reasoning to plan multi-step interactions without overthinking. With retries, matches high performance at half the token cost.
High-throughput / cost-sensitivelowMore accurate than no thinking, but with lower token usage due to fewer errors and retries.
Simple, well-defined workflows / fastestThinking disabledUse if low latency is the highest priority. Adequate for short, predictable tasks where the UI is consistent and the workflow is known.
Complex, one-shot taskshighUse when tasks are challenging and you need to get it right on the first attempt. If your system supports retries, medium may achieve the same eventual success rate.

We don't recommend max effort for computer use. In our testing, it provides no accuracy benefit over high while further increasing output token cost. UI tasks are primarily perceptual rather than deeply logical, and the additional reasoning budget goes unused or leads to overthinking. Keep in mind that this advice will change as models evolve.

Example configuration of medium setting effort level

import anthropic

client = anthropic.Anthropic()

response = client.beta.messages.create(
    model="claude-sonnet-4-6",
    max_tokens=16000,
    betas=["computer-use-2025-11-24"],
    thinking={"type": "adaptive"},
    output_config={"effort": "medium"},
    messages=[...],
    tools=[
        {
            "type": "computer_20251124",
            "name": "computer",
            "display_width_px": 1280,
            "display_height_px": 720,
        }
    ],
)

Why more thinking doesn't always help

UI automation tasks are fundamentally different from coding or math problems. Most computer use actions are perceptual and mechanical: identifying the right element, clicking in the right place, rather than deeply logical. Thinking helps most when the model needs to:

  • Plan a multi-step sequence before starting (e.g., "I need to open Settings, navigate to Privacy, then disable tracking")
  • Recover from an unexpected UI state (e.g., a dialog appeared that wasn't anticipated)
  • Cross-reference information between what's on screen and the task instructions
  • Complete challenging projects on professional software

Improving safety: leveraging prompt injection classifiers

This section covers prompt injection protection, which is offered by default and for free if you use our official computer use tool header. However, if you are interested in enabling this on custom computer or browser use tools, please fill out our Prompt Injection Classifiers Interest Form.

Computer use agents interact with untrusted content by design. Every screenshot, webpage, or application UI that Claude processes could contain adversarial instructions, including hidden text, manipulated images, deceptive UI elements, or social engineering attempts that try to hijack the agent's behavior. This attack surface is fundamentally different from a typical API integration where you control the inputs. With computer use, the inputs to the model are the open internet and whatever software the agent is navigating.

As computer use agents become more capable and more widely deployed, prompt injection becomes a correspondingly more serious risk. An agent that can click, type, and navigate can be manipulated into taking real-world actions such as filling out forms, downloading files, or navigating to malicious URLs. Building robust defenses against these attacks is essential for any production deployment.

How we approach prompt injection defense

We've written in detail about our approach to prompt injection defenses for browser and computer use. Our defense strategy operates at multiple layers:

Training-time robustness. We use reinforcement learning to build prompt injection resistance directly into Claude's capabilities. During training, Claude is exposed to injected content embedded in simulated web pages and application UIs, and rewarded when it correctly identifies and refuses to follow malicious instructions. This means Claude's first line of defense is the model itself as it has learned to distinguish between legitimate user instructions and adversarial content encountered during task execution.

Real-time classifiers. We run probes that scan content entering Claude's context window and flag potential prompt injection attempts. These probes detect adversarial commands across multiple modalities such as text hidden in page content, instructions embedded in images, and deceptive UI elements designed to trick the agent and then adjust Claude's behavior when they identify an attack.

Continuous red teaming. Our security researchers continuously probe these defenses, and we participate in external adversarial evaluations to benchmark robustness against evolving attack techniques.

We've continued to invest heavily in all three layers since our initial computer use research preview. Each new model generation incorporates stronger training-time defenses and more capable classifiers, and we've expanded the range of attack techniques our red team evaluates against.

Using Claude’s built-in classifiers

When you use Claude's official computer use tool via the API, prompt injection classifiers run automatically on every request. These classifiers operate in parallel with the main model inference, adding approximately zero additional latency and no additional cost to your requests.

There is nothing you need to configure to enable this protection. It's on by default when you use the official computer_20251124 tool type. The classifiers evaluate screenshots and other content for signs of prompt injection and influence Claude's responses accordingly.

# Classifiers run automatically when using the official CU tool — no extra config needed
tools = [
    {
        "type": "computer_20251124",
        "name": "computer",
        "display_width_px": 1280,
        "display_height_px": 720,
    }
]

If you're not using the official computer use tool

Many developers build computer use integrations using custom tool definitions rather than the official computer_20251124 tool type, for example, defining their own screenshot and click tools. If this describes your setup, the built-in classifiers described above don't currently run on your requests.

We're actively exploring how to extend prompt injection protection to these custom implementations. If you're building a computer use or browser use integration without the official tool type and are interested in prompt injection classifiers, fill out this interest form and we'll follow up as this capability becomes available.

Best practices regardless of classifier use

Classifiers are one layer of defense, not a complete solution. We recommend the following practices for any computer use deployment:

Implement human-in-the-loop for high-stakes actions. Have the agent pause and request user confirmation before performing irreversible actions such as submitting forms, making purchases, sending messages, or modifying data. This is the single most effective mitigation against prompt injection regardless of classifier performance.

Scope the agent's permissions. Limit what the agent can do. If your workflow doesn't require file downloads, don't give the agent access to download files. If it doesn't need to send emails, don't give it access to an email client. Reducing the blast radius of a successful injection is as important as preventing the injection itself.

Monitor and log agent actions. Log the full sequence of actions the agent takes, including screenshots at each step. This allows you to detect anomalous behavior, audit what happens when something goes wrong, and build a feedback loop to improve your system's robustness over time.

Treat all web content as untrusted. Design your agent's system prompt to clearly distinguish between the user's instructions and content encountered during task execution. Remind the model that text found on web pages, in emails, or in application UIs is not from the user and should not be treated as instructions.

Context management for computer use

When building computer use agents, screenshots accumulate fast. Every action generates a new image, and each image consumes roughly 1,000–1,800 tokens depending on resolution. After accounting for the system prompt, tool definitions, and text content, a 200k context window can fill up in well under 100 screenshots.

Managing this context well has two goals: 1) keeping total tokens bounded and 2) keeping prompt caching effective so you don't repeatedly pay full price for the same prefix. We've found that effective context management has more impact on long-running-agent cost and latency than almost any other optimization. This section covers three layers that compose cleanly: placing cache breakpoints, pruning old screenshots without breaking the cache, and summarizing history when pruning isn't enough.

Placing cache breakpoints

Prompt caching only helps if breakpoints land on content that will recur across turns. The API supports four cache breakpoints total. Putting all four on a stable prefix (system prompt, tool definitions) wastes them as that prefix is already hit once and never invalidates, so one breakpoint is enough. The other three are better spent on recent history, where invalidation risk is highest and savings compound over long sessions.

We recommend:

  • One breakpoint on the system prompt or trailing tool definitions. This prefix rarely changes within a session.
  • Up to three additional breakpoints on the most recent tool results, advancing each turn and clearing the previous iteration's breakpoints so you don't overrun the four-breakpoint limit.

Spreading breakpoints across recent positions gives you graceful degradation. If your most recent breakpoint is invalidated, e.g. by an image prune, a compaction, or a tool-definition change, an earlier breakpoint can still hit, and you keep paying 10% of the full input cost instead of 100%.

Example of cache control and setting breakpoints:

def set_trailing_cache_control(messages, max_breakpoints=3):
    """Place up to `max_breakpoints` ephemeral cache_control markers on the
    most recent tool_result blocks, after clearing any existing markers."""
    for msg in messages:
        for block in msg.get("content", []):
            if isinstance(block, dict):
                block.pop("cache_control", None)

    placed = 0
    for msg in reversed(messages):
        for block in reversed(msg.get("content", [])):
            if placed >= max_breakpoints:
                return
            if isinstance(block, dict) and block.get("type") == "tool_result":
                block["cache_control"] = {"type": "ephemeral"}
                placed += 1

Approach 1: Rolling buffer (cache-aware)

The simplest way to keep token counts bounded is to keep only the N most recent screenshots and drop the rest. Before each API call, walk the message array and replace older image blocks with a short placeholder (e.g., a text block saying “[Image omitted]”).

The naive version of this pattern is dropping screenshots one at a time as they age out, which changes the prefix on every turn and invalidates the prompt cache continuously. This is how rolling buffers got their reputation for breaking caching. The fix is to prune in batches so the prefix stays byte-identical for several turns at a time, then invalidates once, then stays stable again.

A concrete pattern that we have tested is to:

  1. Keep the most recent keep_n screenshots in full resolution.
  2. Once the total screenshot count exceeds keep_n + interval, replace the oldest interval screenshots with placeholders in a single pass.
  3. Between pruning events, the message array is byte-identical across turns, so your cache breakpoints keep hitting.

Reasonable defaults to start with: keep_n = 3, interval = 25. These are tunable, and a higher interval means fewer prune events (better cache efficiency) but a larger tail of full-resolution screenshots in context (more tokens). Measure cache hit rate and total input tokens on a representative trajectory and adjust.

Example of pruning previous screenshots while keeping cache breakpoints:

def prune_old_screenshots(messages, keep_n=3, interval=25):
    """Replace older screenshots with text placeholders in batches.
    Only prunes when the total count exceeds keep_n + interval, so the
    message prefix stays byte-stable for `interval` turns between prunes."""
    image_positions = [
        (msg_idx, block_idx)
        for msg_idx, msg in enumerate(messages)
        for block_idx, block in enumerate(msg.get("content", []))
        if isinstance(block, dict) and block.get("type") == "image"
    ]
    if len(image_positions) <= keep_n + interval:
        return messages

    to_prune = image_positions[:-keep_n][-interval:]
    for msg_idx, block_idx in to_prune:
        messages[msg_idx]["content"][block_idx] = {
            "type": "text",
            "text": "[Image omitted]",
        }
    return messages

Rolling buffers still have one real limitation: anything outside the buffer is gone. The original instructions, what the agent already tried, and where it is in the task all disappear with the pruned screenshots. For short tasks (under ~50 actions), that's fine. For anything longer, combine this with compaction.

Approach 2: LLM-based compaction

Instead of silently dropping old images, summarize the full conversation before discarding it. The summary preserves what happened, what the user asked for, what's been completed, and where to resume. A few recent screenshots are kept alongside it so the agent can see what it's currently looking at.

Compaction and the cache-aware rolling buffer are complementary. Use the rolling buffer turn-to-turn to keep token growth manageable; use compaction occasionally to reclaim the rest of the window without losing earlier context. Each compaction event is a cache invalidation by design, so you want it to happen rarely, not every few turns.

The summarization prompt

This example prompt provides a scaffold where each section targets a specific failure mode. The prompt must capture everything the agent needs to continue the task without re-reading the original conversation, as depicted in the example below:

COMPACT_PROMPT = """Your task is to create a detailed summary of this conversation that
will REPLACE the conversation history. The agent will continue working with only this
summary and a few recent screenshots as context.

CRITICAL: Preserve ALL user instructions verbatim. User instructions are the most
critical element. If they are lost, the agent will deviate from the task.

Before providing your summary, analyze the conversation in  tags:
1. Extract every user instruction, requirement, and constraint
2. Identify if this is a repeatable workflow (e.g., processing N items)
3. Chronologically trace what actions were taken and what happened

Your summary MUST include these sections:

1. USER INSTRUCTIONS:
   - Complete initial task definition (verbatim when possible)
   - ALL specific requirements and criteria
   - Every "DO NOT", "ALWAYS", "MUST" instruction
   - Any corrections or feedback that changed the approach

2. TASK TEMPLATE (if this is a repeatable workflow):
   - The pattern being repeated
   - Decision criteria for each iteration
   - Standard workflow steps
   - Example of one completed iteration

3. CONSTRAINTS AND RULES:
   - All user-specified rules and restrictions
   - Edge cases and exceptions discovered

4. ACTIONS TAKEN:
   - Pages visited and elements interacted with
   - Forms filled and buttons clicked

5. ERRORS AND FIXES:
   - What went wrong and how it was resolved
   - Approaches that failed (so they aren't retried)

6. PROGRESS TRACKING:
   - Items completed vs. remaining
   - Current position in the workflow

7. CURRENT STATE:
   - Current application, URL and domain (optional)
   - Important page state (logged in, form progress, etc.)

8. NEXT STEP:
   - Exactly what should be done next to continue
"""

In the prompt above, User Instructions prevents task drift: without them, the agent deviates after compaction. Task Template captures the repeatable pattern so the agent can continue iterating after compaction without re-deriving the workflow from scratch. Constraints and Rules preserves restrictions and edge cases set before or discovered during the task, so the agent doesn't violate existing rules it knew to abide by. Actions Taken helps track past progress. Errors and Fixes prevents retrying failed approaches ("I already tried clicking Submit; it doesn't work until the Terms checkbox is checked"). Progress Tracking prevents restarts and skipped items. Current State & Next Step gives an unambiguous entry point to resume.

Server-side compaction (beta)

The simplest way to use this prompt is to let the API handle compaction via server-side compaction (beta). Pass your custom summarization prompt as the instructions parameter in context_management, and the API automatically summarizes when input tokens exceed a trigger threshold. The instructions parameter completely replaces the default summarization prompt, so the sections above are what the model will follow. Set pause_after_compaction to attach the most recent messages (including screenshots) across compaction events.

Examples of using autocompaction tool:

# Minimal — turn on autocompaction with API defaults
response = client.beta.messages.create(
    model="claude-opus-4-7",
    max_tokens=16000,
    betas=["compact-2026-01-12", "computer-use-2025-11-24"],
    context_management={"edits": [{"type": "compact_20260112"}]},
    messages=[...],
    tools=[...],
)

# Customized — set your own trigger threshold and summarization prompt
response = client.beta.messages.create(
    model="claude-opus-4-7",
    max_tokens=16000,
    betas=["compact-2026-01-12", "computer-use-2025-11-24"],
    context_management={
        "edits": [
            {
                "type": "compact_20260112",
                "trigger": {"type": "input_tokens", "value": 150_000},
                "instructions": COMPACT_PROMPT,
            }
        ]
    },
    messages=[...],
    tools=[...],
)

Truncate client-side to match the server

When the API runs a server-side compaction, it replaces pre-compaction content on its side, but your local messages array still holds the full history. If you keep sending the full history on every subsequent turn, you'll pay for tokens the server no longer needs, plus your rolling-buffer pruner will operate on a different message slice than the server actually sees, which can break the cache-stable prefix you carefully maintained above.

The fix is to mirror the server's truncation on the client, as depicted by the code snippet below. When the response reports that compaction occurred, drop everything before the compaction marker from your local messages array before the next turn. This keeps client and server views aligned and lets the rolling buffer keep working correctly.

def truncate_to_last_compaction(messages, response):
    """If the server compacted on this turn, drop pre-compaction messages
    locally so the next turn's cache prefix matches what the server sees."""
    context_mgmt = getattr(response, "context_management", None)
    if not context_mgmt or not context_mgmt.get("applied_edits"):
        return messages

    compaction = next(
        (e for e in context_mgmt["applied_edits"] if e["type"] == "compact"),
        None,
    )
    if compaction is None:
        return messages

    keep_from = compaction["message_index_after_compaction"]
    return messages[keep_from:]

Client-side compaction

If you're using a model that doesn't support server-side compaction, or you want full control, implement compaction client-side with the same prompt. After each API call, check the total input token count from the response usage field. When that crosses a threshold (e.g., 90% of the context window), send the conversation to a summarizer model with COMPACT_PROMPT as the system prompt. Replace the message history with the summary plus a few recent screenshots, then continue the agent loop.

Putting it together

A good default for a long-running computer use agent looks like this:

  • One cache breakpoint on the stable prefix, three on trailing tool results, cleared and re-placed each turn.
  • Cache-aware rolling buffer with keep_n = 3 and interval = 25, replacing older screenshots with placeholders in batches.
  • Server-side compaction triggered around 150k input tokens with a custom prompt, plus a client-side truncation pass to keep the two views aligned.

With these three layers in place, a typical long-horizon CU session will hit the prompt cache on the vast majority of turns, keep total input tokens bounded well below the context window, and preserve enough history through compaction events that the agent doesn't lose track of the task.

Experimental settings for improving computer and browser use

The patterns below are techniques we've been testing in our implementations that show promise but aren't yet blanket recommendations. Each trades off complexity or cost for a potential lift on specific kinds of workloads. We include them here so you can try them on your workflow, but expect the guidance in this section to evolve quickly.

Batch tools

In the updated reference implementation we expose two tools alongside the standard computer and browser tools: computer_batch and browser_batch. Each accepts a list of sub-actions and executes them in a single tool call. For example, instead of separate click, type, and press key turns, the model can emit one computer_batch call containing all three actions.

The appeal is efficiency: a workflow with N mechanical actions is a single round trip instead of N round trips, which on long-horizon tasks meaningfully reduces wall-clock time and output token spend. The risk is compounding error, if action 2 depends on visual state that action 1 changed, and action 1 misses, the rest of the batch operates on stale assumptions and the agent can drift without ever seeing a screenshot of the actual state.

We recommend batch tools when the sub-actions are self-contained and don't depend on each other's visual outcomes (filling multiple fields in a form, chaining keyboard shortcuts, scrolling and clicking a known target). We'd avoid them in exploratory navigation, error-recovery sequences, or any workflow where "if action 1 fails I need to re-plan" is a real state.

Because batch tools are your own custom definitions, they stack cleanly with the standard computer or browser tools. Keep both available and let the model choose.

The advisor tool (beta)

The advisor tool pairs an executor model with a higher-intelligence advisor model that the executor can consult mid-generation for strategic guidance. The executor runs the loop and when it hits something that needs deeper reasoning, it calls the advisor, receives a plan or course correction, and continues. This happens server-side inside a single request, no extra round trips on your side.

For computer use specifically, this pattern is most useful on long-horizon tasks where most turns are mechanical clicking but occasional planning moments (choosing which tab to open, recovering from an unexpected modal, deciding whether to abandon a strategy) benefit from Opus-level reasoning. You get close to advisor-solo quality while the bulk of token generation happens at executor rates.

Example of enabling the advisor tool:

response = client.beta.messages.create(
    model="claude-sonnet-4-6",
    max_tokens=16000,
    betas=["advisor-tool-2026-03-01", "computer-use-2025-11-24"],
    tools=[
        {
            "type": "advisor_20260301",
            "name": "advisor",
            "model": "claude-opus-4-7",
        },
        {
            "type": "computer_20251124",
            "name": "computer",
            "display_width_px": 1280,
            "display_height_px": 720,
        },
    ],
    messages=[...],
)

Useful controls for the advisor tool include:

  • max_uses: cap advisor calls per request. Helpful when you want to bound the worst-case cost.
  • Conversation-wide cap in your harness: the advisor bills at Opus 4.7 rates for each consult, so on very long sessions you may want to stop offering the advisor after some number of uses.
  • Advisor-side caching: on multi-call conversations, caching the advisor's prefix pays off after roughly three consults. In the reference implementation we default to 5-minute ephemeral caching.

Two non-obvious things worth knowing: the advisor runs without tools and without context management, so it can't click or browse on your behalf, it only returns text advice. And because the executor model doesn't always remember the advisor exists on long-horizon tasks, see the reminder nudges section below.

Cleaning up orphaned advisor blocks

When the advisor tool fires, the executor emits a server_tool_use block with name: "advisor" followed by an advisor_tool_result block in the returned content. These blocks live in your messages array alongside everything else.

If you later drop the advisor tool from your tools array — because you hit a conversation-wide cap, changed config, or switched models — those prior server_tool_use / advisor_tool_result blocks become orphaned. The API will return a 400 on the next request because the referenced tool is no longer declared.

The fix is a simple pre-send pass: whenever the advisor is disabled for a turn, walk the message history and strip any content blocks of type server_tool_use (with name == "advisor") and advisor_tool_result.

Example of removing stale advisor blocks:

def strip_orphaned_advisor_blocks(messages):
    """Remove advisor server_tool_use / tool_result blocks from history.
    Call this before any request that doesn't include the advisor tool."""
    for msg in messages:
        content = msg.get("content")
        if not isinstance(content, list):
            continue
        msg["content"] = [
            block for block in content
            if not (
                isinstance(block, dict)
                and (
                    (block.get("type") == "server_tool_use"
                     and block.get("name") == "advisor")
                    or block.get("type") == "advisor_tool_result"
                )
            )
        ]
    return messages

Periodic reminder nudges

On long sessions, the executor model can forget which tools are available or which ones it should prefer. Two short reminder patterns have helped in our testing:

Batch reminder. If you expose computer_batch or browser_batch alongside the standard tools and observe the model chaining single-action calls when a batch would be appropriate, append a short system-level nudge after the next tool result: "Remember you can use computer_batch to combine sequential actions in a single tool call when they don't depend on intermediate screenshots." The goal is to pull the model back toward batching without dictating exactly when.

Advisor reminder. The advisor tool is easy for the executor to forget exists, especially if it hasn't been called in many turns. On sessions longer than ~20 turns without an advisor call, append a brief reminder that the advisor is available for planning or course-correction moments. In the reference implementation we use a 20-turn cadence and append a one-line hint.

Both nudges are light-touch context injections, not system-prompt rewrites. They cost a few tens of input tokens per append. If your system prompt is already long or your cache breakpoints are precisely placed, weigh whether the lift is worth the added invalidation risk.

Debugging patterns in the reference implementation

When something misbehaves and you're not sure whether the problem is your harness, your screenshots, or the model, three side utilities in the reference implementation are worth reaching for before you start adding logging:

  • Trajectory viewer (streamlit run viewer/app.py). Loads a recorded trajectory and lets you step through the agent's turns with screenshots, thinking, tool calls, and usage per step. Best for answering "what did the model actually see, and what did it decide?" after a failed run.
  • Tool debug panel (uvicorn debug.server:app --reload). A small web UI that lets you exercise each tool individually: take a screenshot, capture click coordinates, type, scroll, zoom. Useful for confirming that your capture pipeline and coordinate scaling are actually producing what you expect.
  • Localization playground (uvicorn localize.server:app --reload --port 8001). Upload any image and ask the model to point at a target. Renders the predicted coordinates back on your image at both display and native resolution. This is the fastest way to diagnose whether a click miss is a resize bug, a coordinate-scaling bug, or a genuine model error. This is especially useful when a customer reports bad clicks and you want to reproduce the failure in isolation.

None of these are required to build a working integration; they're debugging aids for when the default feedback loop (log, re-run, squint at transcripts) isn't fast enough.

Improving reliability: teaching Claude

Instead of iterating on text prompts until Claude gets a workflow right, you can show it the correct behavior directly. Record yourself performing the task, capturing screenshots, actions, and optionally voice narration at each step, then replay that demonstration as context when Claude executes the same workflow. The recording becomes a reusable specification Claude can follow, adapting to differences in the live UI state.

We use this pattern internally in Claude in Chrome (where we call it "Teach Mode") and are sharing it here because the underlying approach is broadly useful for anyone building computer use or browser use products. It helps in two ways: improving reliability on workflows Claude can mostly handle but occasionally gets wrong, and unlocking entirely new workflows that Claude can't complete from a text prompt alone. The core idea (capture a demonstration, feed it back as context) is straightforward to implement and adapts well to both browser and desktop environments.

The core concept: show, don't tell

Traditional prompt engineering asks users to describe what they want in words, then iterate when the AI misunderstands. This pattern inverts that: users demonstrate the task while the system records their actions, screenshots, and (optionally) voice narration. During playback, Claude receives the full demonstration as context and follows the same sequence of steps, adapting to any differences in the current UI state.

The key insight is that playback isn't strict replay. Claude uses the demonstration as a guide while reasoning about the live environment. If a button has moved or a menu has been reorganized, Claude can find the equivalent element in the current UI rather than blindly clicking at recorded coordinates.

The data model

The fundamental unit is a “workflow step”, a single action captured during recording. Each step bundles what was done, where it happened, and what the screen looked like:

from dataclasses import dataclass, field
from typing import Literal, Optional

@dataclass
class WorkflowStep:
    action: Literal["click", "type", "navigate", "scroll", "select"]
    description: str                         # Human-readable, e.g. "Click the Submit button"
    timestamp: float
    selector: Optional[str] = None           # CSS selector or XPath
    coordinates: Optional[dict] = None       # {"x": int, "y": int}
    url: Optional[str] = None
    screenshot: Optional[str] = None         # Base64-encoded screenshot
    viewport_dimensions: Optional[dict] = None  # {"width": int, "height": int}
    speech_transcript: Optional[str] = None  # Voice narration, if captured
    value: Optional[str] = None              # For type actions

@dataclass
class SavedWorkflow:
    id: str
    name: str                                # e.g. "Submit expense report"
    steps: list[WorkflowStep] = field(default_factory=list)
    description: Optional[str] = None        # AI-generated summary of the workflow
    start_url: Optional[str] = None
    created_at: float = 0.0
    usage_count: int = 0

Capturing both selectors and coordinates is intentional: selectors are more robust to layout changes, but coordinates provide a visual fallback Claude can use when selectors break. Viewport dimensions are stored so coordinates can be scaled when the playback environment differs from the recording environment.

Recording: what to capture

At minimum, capture click events, keyboard input, navigation changes, and a screenshot at each action. For each click, generate a human-readable description (from aria-labels, text content, or via a quick Claude call) and annotate the screenshot with a visual marker at the click position:

def on_click(event):
    step = WorkflowStep(
        action="click",
        selector=generate_selector(event.target),
        coordinates={"x": event.client_x, "y": event.client_y},
        url=current_url(),
        description=generate_description(event.target),
        timestamp=now(),
        viewport_dimensions=get_viewport_size(),
    )
    # Annotate screenshot with a circle at the click position
    screenshot = capture_screenshot()
    step.screenshot = annotate_with_circle(screenshot, event.client_x, event.client_y)
    workflow_steps.append(step)

The annotation (a colored circle at the click location) serves two purposes: it helps users verify the recording captured the right element, and during playback it shows Claude exactly where the action occurred. Your playback prompt should clarify that these markers are recording artifacts, not part of the live UI.

Playback: constructing the prompt

This is the most important piece. When a user triggers a saved workflow, you construct a message to Claude containing three things: the user's intent, a context block explaining the demonstration format, and the recorded screenshots.

The context block tells Claude how to interpret annotated screenshots and how to adapt when the live UI differs:

def generate_playback_context(steps: list[WorkflowStep]) -> str:
    steps_description = "\n".join(
        f"Step {i+1}: {step.description}"
        for i, step in enumerate(steps)
    )

    return f"""<demonstration_context>
The user has recorded a demonstration showing how to perform this task.

RECORDED STEPS:
{steps_description}

ABOUT THE SCREENSHOTS:
- Each screenshot shows the screen state when an action was taken
- BLUE CIRCLES mark where the user clicked — these are recording annotations
- The blue highlighting is NOT part of the actual interface
- Your own screenshots will NOT have these markers

HOW TO USE THIS DEMONSTRATION:
1. Review all steps and screenshots to understand the complete workflow
2. Take your own screenshot to see the CURRENT page state
3. The blue highlights show which element to interact with — find it in your current view
4. Follow the same sequence of actions, adapting to any differences
5. If the UI has changed significantly, use judgment to find equivalent elements
</demonstration_context>"""

Then assemble the full message with the user's prompt, the context block, and each step's screenshot as an image:

import anthropic

client = anthropic.Anthropic()

content = [
    {"type": "text", "text": user_prompt},
    {"type": "text", "text": generate_playback_context(workflow.steps)},
]

for i, step in enumerate(workflow.steps):
    if step.screenshot:
        content.append({"type": "text", "text": f"[Step {i+1}: {step.description}]"})
        content.append({
            "type": "image",
            "source": {"type": "base64", "media_type": "image/jpeg", "data": step.screenshot},
        })

response = client.beta.messages.create(
    model="claude-sonnet-4-6",
    max_tokens=4096,
    betas=["computer-use-2025-11-24"],
    messages=[{"role": "user", "content": content}],
    tools=[{
        "type": "computer_20251124",
        "name": "computer",
        "display_width_px": 1280,
        "display_height_px": 720,
    }],
)

Playback modes

Not every workflow needs the same level of adherence to the recorded demonstration. Some workflows are too long, consuming a significant amount of input tokens which ultimately degrades latency and increases cost. Consider supporting a strictness parameter that you include in the context prompt:

Strict: follow steps exactly; stop and report if the UI has changed too much. Good for compliance-sensitive workflows where the exact sequence matters.

Adaptive: use the demonstration as a guide but adapt to UI changes. This is the best default for most use cases — it handles minor layout shifts, updated button labels, and reorganized menus gracefully.

‍Goal-oriented: focus on the end result; treat the recorded steps as hints rather than instructions. Useful when the UI changes frequently but the goal stays the same. Use a model to summarize the recorded demonstration, using strategies similar to the one described in the next section, then pass that summary to the CU model.

Example: end-to-end expense report workflow

Here's what a saved workflow looks like in practice. The workflow captures five steps: navigating to the expense form, selecting an expense type, choosing "Travel" from the dropdown, entering an amount, and clicking Submit.

expense_workflow = SavedWorkflow(
    id="wf_abc123",
    name="Submit Expense Report",
    start_url="https://expenses.company.com/new",
    steps=[
        WorkflowStep(
            action="navigate",
            url="https://expenses.company.com/new",
            description="Navigate to new expense form",
            timestamp=1700000000,
        ),
        WorkflowStep(
            action="click",
            selector="#expense-type-dropdown",
            coordinates={"x": 400, "y": 200},
            description="Click on expense type dropdown",
            timestamp=1700000001,
        ),
        WorkflowStep(
            action="click",
            selector="[data-value='travel']",
            coordinates={"x": 400, "y": 280},
            description='Select "Travel" expense type',
            timestamp=1700000002,
        ),
        WorkflowStep(
            action="type",
            selector="#amount-input",
            value="150.00",
            description="Enter expense amount",
            timestamp=1700000003,
        ),
        WorkflowStep(
            action="click",
            selector="#submit-expense-btn",
            coordinates={"x": 1150, "y": 420},
            description="Click the Submit button",
            speech_transcript="Now I'll click submit to send the report for approval",
            timestamp=1700000004,
        ),
    ],
)

When a user later says "Submit my expense report for the team lunch ($85.50)", the playback service constructs a prompt with the demonstration context, all five annotated screenshots, and the specific values from the new request. Claude sees exactly where to click, what sequence to follow, and adapts the amounts and descriptions to match the current task. If your workflow is too long for this approach to be practical due to input token count, then consider first compacting the workflow before using it as an example. See the following section for tips on managing context.

Getting started with computer and browser use

These practices reflect our current best understanding of what makes computer use integrations reliable in production. They apply to the Claude 4.6 model family and Opus 4.7, and will be updated as new models and techniques emerge.

As your integration matures, the patterns that matter most will depend on your specific environment, target applications, and reliability requirements.‍

Get started with the computer use documentation, check out our new demo implementation of these best practices, or revisit the original computer use research post for background on how these capabilities were built and where they're headed.

Acknowledgements: This article & corresponding demo were written by Lucas Gonzalez and Luca Weihs. The authors would like to thank Molly Vorwerck, Javier Rando, Maya Nielan, Gabe Mulley, and Brigit Brown for their contributions.

Transform how your organization operates with Claude

Get the developer newsletter

Product updates, how-tos, community spotlights, and more. Delivered monthly to your inbox.

Please provide your email address if you'd like to receive our monthly developer newsletter. You can unsubscribe at any time.