Best practices for getting started with Claude Cowork

Austin Lau, growth marketing lead at Anthropic, explains when to use Claude Cowork, how to decide what workflows to delegate, and concrete steps to get started. On June 4, Austin will share how he uses Claude Cowork for marketing.

  • ProductClaude Cowork
  • DateJune 3, 2026
  • Reading time11 min
  • Share

In 2024, we had Claude in a chat window. You asked a question and you got an answer, but it was up to you to turn that answer into something useful. In 2025, Claude Code let engineers ship at a pace that made the rest of us a little jealous.

This year, we can all catch up with Claude Cowork.

I started using Claude Code last year for long, multi-step tasks that chat wasn’t equipped to handle. Within a week, I went from not knowing what a terminal was to building out Claude Code workflows that completed 30-minute tasks in 30 seconds. I was using Claude Code for non-technical work because Claude Cowork didn’t exist yet.

Now, 90% of my work happens in Claude Cowork. In this post, I'll show you how to tell which of your tasks belong there, walk through real examples from my own work, and get you to your first finished deliverable in about ten minutes.

Using Chat vs Claude Cowork vs Claude Code

If your job is non-technical knowledge work–emails, decks, spreadsheets, docs, meetings, and "can you pull together a summary of this”–then Claude Cowork is for you. You don't need to know how to code. You don't need to know what an "agent" is or how to build one.

If you've spent the last two years with an AI chat tab open among 100 other tabs and files, copy-pasting prompts or questions into it and copy-pasting the answers back out, you already know how to use Claude Cowork. It's that, minus the copy-pasting.

The same Claude models power chat, Claude Cowork, Claude Code, Claude Design, and every other place Claude appears. These are separate workspaces that you use for different types of work, but the same models run inside all. Here’s a framework for how to think about when to use which one:

  • Chat is often how knowledge workers get introduced to Claude. You bring what you have to Claude: upload a file, paste some text, describe what's going on, and get an answer. Chat is for answers, brainstorming, and thinking out loud.
  • Claude Cowork in the Claude desktop app flips that around. Instead of bringing your work to Claude, you bring Claude to your work. You point it at a folder on your computer, connect it to the apps you already use, and tell it what you want done. With Claude Cowork, you describe an outcome, step away, and come back to finished work.‍
  • Claude Code is made for developers building and shipping software. If your work lives in code, start there.

Many people don't know that Claude Cowork and Claude Code run on the same engine under the hood.

When should you use Claude Cowork?

Understanding when to use Claude Cowork vs chat is the spot where most people get stuck, so here's my rule of thumb:

  • Use chat if what you want fits in a few exchanges, like a question, an explanation, a brainstorm, or a gut check.
  • Use Claude Cowork if what you need is a deliverable, for example, a file someone will open, a deck someone will present, or a spreadsheet to be sorted. Use it for anything that’s multi-step or touches more than one file/file type or more than one app, or that you'd describe as a task rather than a question. With Claude Cowork, you are delegating work to Claude.

A few examples of where the line falls:

Sample question or taskUse
What should I cover in our business review meeting?Chat
Read the last three months of meeting notes in this Google Drive folder and build me a QBR deck using our template.Claude Cowork
How do I VLOOKUP something?Chat
Go through my spreadsheets and change all the VLOOKUP to INDEX MATCH.Claude Cowork
Suggest a better title tag and meta description for this page.Chat
Use the new title tags and meta descriptions for these 30 pages from this sheet and update them using the CMS connector.Claude Cowork

The most common mistake is reaching for chat for everything and never feeling the difference Claude Cowork can make. The opposite mistake is handling Claude Cowork one-off questions, then waiting around for something chat would've answered in five seconds.

The five ingredients of a Claude Cowork-shaped task

If you’re not sure what projects to delegate to Claude Cowork when you’re first getting started, run them through this checklist. You don't need all five criteria, but a good candidate hits a few:

  1. More than one thing goes in. Multiple files, a whole folder, or a file plus some connectors. If there's only one input, chat probably handles it fine for the most part (you should still experiment).
  2. A file comes out. You need a deliverable that you can attach, present, share, or repurpose: a doc, a deck, a spreadsheet, or a CSV.
  3. You'll do it again. One-offs are fine, but recurring tasks are the sweet spot. You can schedule them to run before you're even at your desk.
  4. You already know what good looks like. You're familiar with the shape of the output, so you can tell in 15 seconds whether the output is right, wrong, or 70% there.‍
  5. The middle is the boring part. The thinking lives at the start (deciding what you want) and the end (deciding if it's right). Everything in between (extract, compile, reconcile, and reformat) is what you hand off.

How I use Claude Cowork at Anthropic

I manage growth marketing at Anthropic, so my examples are marketing-flavored. Don't read these looking for a workflow to copy—that's not going to be helpful in the long run. Watch how each one hits a few items from the checklist above, because that's the pattern you'll be looking for in your own Claude Cowork workflows.

Daily briefing

The number of Slack channels and emails a marketer receives every day can be overwhelming. I have a "daily briefing" task that runs every morning at 6am. Claude Cowork is connected to my Slack and Gmail, and my prompt tells it to review my unread emails and the channels I care about, sort them into buckets, and produce a short report.

The report gives me a TLDR of what to look into, flagged emails grouped by type, channel summaries, and any overnight product-related incidents that could have impacted marketing. Anyone drowning in Slack and email can run some version of this workflow.

Budget pacing

Part of my job includes budget pacing for performance marketing. It's the kind of work nobody wants because it's boring and tedious. Many performance marketing teams track daily spend and run rate in Google Sheets to estimate pacing to goal. Either you're manually exporting daily spend from each channel and pasting it into the sheet, or you're paying for a third-party tool to extract, transform, and load data for you.

With Claude Cowork, I connect to Google Ads and Meta Ads and create a live artifact (basically an HTML dashboard) in the desktop app that automatically pulls in my daily spend and calculates pacing for me. I can also just tell Claude in plain English how to filter my campaigns and what to look out for.

Run that against the checklist above: multiple sources in (every channel's spend), a file out (in this case it's the dashboard), I rerun it constantly, and the middle is the mindless soul-sucking download-copy-paste grind I absolutely do not want to do myself. Since the ad platforms are integrated through my connectors, I can update this dashboard at any time.

Reporting

Instead of exporting a pile of CSVs and building pivot tables or combining files manually, I have Claude Cowork connected to Google Search Console. It pulls what I care about (queries, countries, pages) and reconciles it into a single sheet, instead of Google's default of one CSV per dimension when you export data manually.

I also give Claude the context on what to focus on, like looking at the last seven days vs the prior seven, filtering to only specific countries, flagging anything that moved meaningfully, and writing up the report in the template that I want. From there I can go ahead and tweak anything or ask Claude follow up questions.

With scheduling in Claude Cowork, this runs automatically every week. Reporting used to take me ~30 minutes a week; now it takes five and I spend them on the part that needs my judgement: filling in missing context and workshopping the callouts.

These are just some examples of how I use Claude Cowork, but they barely scratch the surface. Check out another article I wrote that highlights a more detailed walkthrough of another complex use case that spans plugins, skills, local MCPs, and Dispatch for more best practices.

Your first 10 minutes with Claude Cowork

First time opening the app? Here’s how to get started:

  1. Open the Claude desktop app and switch to the Claude Cowork tab.
  2. Give Claude something to work with. Drop in a few files, point it at a folder on your computer, or connect an app you frequently use (Slack, Gmail, Notion, CRM, etc). The difference between a mediocre Claude Cowork output and a great one is almost never your prompt, but whether you're providing enough rich context for Claude to work with.
  3. Tell Claude the outcome you want. Describe the deliverable you want at the end and provide any necessary context.
  4. Start with a real task you know well. You'll see immediately where it's strong, where it needs context from you, and you already know what "good" looks like for it.
  5. Make Claude ask you questions before it starts. This is the single most useful habit I’ve built. Include this as part of your prompt: Before we begin, repeat my ask back to me so we're aligned, then ask me as many clarifying questions as you have.

This surfaces things you didn't think to specify, like which time period are we looking at, what does "good" mean here, or what edge cases do you know that Claude doesn't. The trap is assuming Claude already knows what's obvious to you. Answering five questions up front costs you 30 seconds. Finding those same gaps afterwards costs you time and tokens, and it's a pain to fix.

Still not sure what to hand off? Ask Claude. Claude has memory and can search your past conversations, so you can ask it which tasks you do most often and which ones to try in Claude Cowork.

When I still reach for chat

I still use chat extensively to talk through a positioning problem, pressure-test an idea before I commit to it, or to ask random questions like why my dog keeps licking the bed.

The point isn't that chat is the "old" thing. Chat is for when the output is a thought in your head, and Claude Cowork is for when the output is something you’ll hand to someone else.

Go build something

Pick one repetitive task you do every week, try using Claude Cowork for it, and see what comes back. The first few tasks might feel a little awkward, but after a few tries you'll quickly go from "how do I use this" to "what do I hand it next."

This article was written by Austin Lau, on the growth team at Anthropic, and expresses his opinions, usage patterns, and advice on Claude Cowork.

Transform how your organization operates with Claude

Get the developer newsletter

Product updates, how-tos, community spotlights, and more. Delivered monthly to your inbox.

Please provide your email address if you'd like to receive our monthly developer newsletter. You can unsubscribe at any time.