Best practices for prompt engineering for 2026

Get better AI results with prompt engineering techniques from the team behind Claude.

  • Product Claude apps
  • Date November 10, 2025
  • Reading time 20 min
  • Share

What is prompt engineering?

Prompt engineering is the craft of structuring instructions to get better outputs from AI models. It's how you phrase queries, specify style, provide context, and guide the model's behavior to achieve your goals.

The difference between a vague instruction and a well-crafted prompt can mean the gap between generic outputs and exactly what you need. A poorly structured prompt might require multiple back-and-forth exchanges to clarify intent, while a well-engineered prompt gets you there in one shot.

It's also the essential building block of context engineering, which has emerged as an increasingly important part of working with LLMs. However, prompting is converging with context engineering for Claude 5 generation models — less scaffolding, more curation.

To help you get started, we've assembled some of our team's best practices, including practical methods designed to improve your results right away. We'll start with simple habits you can use today, then scale up to advanced methods for complex projects.

How to use prompt engineering

At its most basic level, prompt engineering is just modifying the query you pass your LLM. Often it's simply adding information to the query before you make your actual request—but knowing which information is the right information to share is the secret to engineering a great and effective prompt.

Core techniques

These prompt engineering techniques form the foundation of effective AI interactions. Use them consistently to see immediate improvements in response quality.

Be explicit and clear

Modern AI models respond exceptionally well to clear, explicit instructions. Don't assume the model will infer what you want—state it directly. Use simple language that states exactly what you want without ambiguity.

The key principle: Tell the model exactly what you want to see. If you want comprehensive output, ask for it. If you want specific features, list them. Modern models like Claude benefit especially from explicit direction.

Example: Creating an analytics dashboard

Vague: "Create an analytics dashboard"

Explicit: "Create an analytics dashboard. Include as many relevant features and interactions as possible. Go beyond the basics to create a fully-featured implementation."

The second version explicitly requests comprehensive features and signals that you want the model to go above and beyond the minimum.

Best practices:

  • Lead with direct action verbs: "Write," "Analyze," "Generate," "Create"
  • Skip preambles and get straight to the request
  • State what you want the output to include, not just what to work on
  • Be specific about quality and depth expectations

Provide context and motivation

Explaining why something matters helps AI models better understand your goals and deliver more targeted responses. This is particularly effective with newer models that can reason about your underlying objectives.

Example: Formatting preferences

Less effective: "NEVER use bullet points"

More effective: "I prefer responses in natural paragraph form rather than bullet points because I find flowing prose easier to read and more conversational. Bullet points feel too formal and list-like for my casual learning style."

The second version helps the model understand the reasoning behind the rule, which allows it to make better decisions about related formatting choices.

When to provide context:

  • Explaining the purpose or audience for the output
  • Clarifying why certain constraints exist
  • Describing how the output will be used
  • Indicating what problem you're trying to solve

Be specific

Specificity in prompt engineering means structuring your instructions with explicit guidelines and requirements. The more specific you are about what you want, the better the results.

Example: Meal planning

Vague: "Create a meal plan for a Mediterranean diet"

Specific: "Design a Mediterranean diet meal plan for pre-diabetic management. 1,800 calories daily, emphasis on low glycemic foods. List breakfast, lunch, dinner, and one snack with complete nutritional breakdowns."

What makes a prompt specific enough?

Include:

  • Clear constraints (word count, format, timeline)
  • Relevant context (who's the audience, what's the goal)
  • Desired output structure (table, list, paragraph)
  • Any requirements or restrictions (dietary needs, budget limits, technical constraints)

Use examples

Examples aren't always necessary, but they shine when explaining concepts or demonstrating specific formats. Also known as one-shot or few-shot prompting, examples show rather than tell, clarifying subtle requirements that are difficult to express through description alone.

Important note for modern models: Claude 4.x and similar advanced models pay very close attention to details in examples. Ensure your examples align with the behaviors you want to encourage and minimize any patterns you want to avoid.

Example: Article summarization

Without example: "Summarize this article"

Here's an example of the summary style I want:

Article: [link to article about AI regulation]
Summary: EU passes comprehensive AI Act targeting high-risk systems. Key provisions include transparency requirements and human oversight mandates. Takes effect 2026.

Now summarize this article in the same style: [link to your new article]

When to use examples:

  • The desired format is easier to show than describe
  • You need a specific tone or style
  • The task involves subtle patterns or conventions
  • Simple instructions haven't produced consistent results

Pro tip: Start with one example (one-shot). Only add more examples (few-shot) if the output still doesn't match your needs.

Give permission to Claude to express uncertainty

Give the AI explicit permission to express uncertainty rather than guessing. This reduces hallucinations and increases reliability.

Example: "Analyze this financial data and identify trends. If the data is insufficient to draw conclusions, say so rather than speculating."

This simple addition makes responses more trustworthy by allowing the model to acknowledge limitations.

Try these in Claude.

Advanced prompt engineering techniques

These core habits will get you pretty far, but you may still encounter situations that require more sophisticated approaches. Advanced prompt engineering techniques shine when you're building agentic solutions, working with complex data structures, or need to break down multi-stage problems.

Prefill the AI's response

Prefilling lets you start the AI's response for it, guiding format, tone, or structure. This technique is particularly powerful for enforcing output formats or skipping preambles.

When to use prefilling:

  • You need the AI to output JSON, XML, or other structured formats
  • You want to skip conversational preambles and get straight to content
  • You need to maintain a specific voice or character
  • You want to control how the AI begins its response

Example: Enforcing JSON output

Without prefill, Claude might say: "Here's the JSON you requested: {...}"

With prefill (API usage):

messages=[
    {"role": "user", "content": "Extract the name and price from this product description into JSON."},
    {"role": "assistant", "content": "{"}
]

The AI will continue from the opening brace, outputting only valid JSON.

Note: In chat interfaces, you can approximate this by being very explicit: "Output only valid JSON with no preamble. Begin your response with an opening brace."

Chain of thought prompting

Chain of thought (CoT) prompting involves requesting step-by-step reasoning before answering. This technique helps with complex analytical tasks that benefit from structured thinking.

Modern approach: Claude offers an extended thinking feature that automates structured reasoning. When available, extended thinking is generally preferable to manual chain of thought prompting. However, understanding manual CoT remains valuable for situations where extended thinking isn't available or when you need transparent reasoning you can review.

When to use chain of thought:

  • Extended thinking isn't available (i.e. the free Claude.ai plan)
  • You need transparent reasoning that you can review
  • The task requires multiple analytical steps
  • You want to ensure the AI considers specific factors

There are three common implementations of chain of thought:

Basic chain of thought

Simply add "Think step-by-step" to your instructions.

Draft personalized emails to donors asking for contributions to this year's Care for Kids program.

Program information:
<program>
{{PROGRAM_DETAILS}}
</program>

Donor information:
<donor>
{{DONOR_DETAILS}}
</donor>

Think step-by-step before you write the email.

Guided chain of thought

Structure your prompt to provide specific reasoning stages.

Think before you write the email. First, think through what messaging might appeal to this donor given their donation history. Then, consider which aspects of the Care for Kids program would resonate with them. Finally, write the personalized donor email using your analysis.

Structured chain of thought

Use tags to separate reasoning from the final answer.

Think before you write the email in <thinking> tags. First, analyze what messaging would appeal to this donor. Then, identify relevant program aspects. Finally, write the personalized donor email in <email> tags, using your analysis.

Note: Even when extended thinking is available, explicit CoT prompting can still be beneficial for complex tasks. The two approaches are complementary, not mutually exclusive.

Control the output format

For modern AI models, there are several effective ways to control response formatting:

1. Tell the AI what TO do instead of what NOT to do

Instead of: "Do not use markdown in your response" Try: "Your response should be composed of smoothly flowing prose paragraphs"

2. Match your prompt style to the desired output

The formatting style used in your prompt may influence the AI's response style. If you want minimal markdown, reduce markdown in your prompt.

3. Be explicit about formatting preferences

For detailed control over formatting:

When writing reports or analyses, write in clear, flowing prose using complete paragraphs. Use standard paragraph breaks for organization. Reserve markdown primarily for inline code, code blocks, and simple headings.

DO NOT use ordered lists or unordered lists unless you're presenting truly discrete items where a list format is the best option, or the user explicitly requests a list.

Instead of listing items with bullets, incorporate them naturally into sentences. Your goal is readable, flowing text that guides the reader naturally through ideas.

Prompt chaining

Unlike the previous techniques, prompt chaining cannot be implemented in a single prompt. Chaining breaks down complex tasks into smaller sequential steps with separate prompts. Each prompt handles one stage, and the output feeds into the next instruction.

This approach trades latency for higher accuracy by making each individual task easier. Typically this technique would be implemented using workflows or programmatically, but you could manually provide the prompts after receiving responses.

Example: Research summary

  1. First prompt: "Summarize this medical paper covering methodology, findings, and clinical implications."
  2. Second prompt: "Review the summary above for accuracy, clarity, and completeness. Provide graded feedback."
  3. Third prompt: "Improve the summary based on this feedback: [feedback from step 2]"

Each stage adds refinement through focused instruction.

When to use prompt chaining:

  • You have a complex request that needs breaking down into steps
  • You need iterative refinement
  • You're doing multi-stage analysis
  • Intermediate validation adds value
  • A single prompt produces inconsistent results

Trade-offs: Chaining increases latency (multiple API calls) but often dramatically improves accuracy and reliability for complex tasks.

Techniques you might have heard about

Some prompt engineering techniques that were popular with earlier AI models are less necessary with models like Claude. However, you may still encounter them in older documentation or find them useful in specific situations.

XML tags for structure

XML tags were once a recommended way to add structure and clarity to prompts, especially when incorporating large amounts of data. While modern models are better at understanding structure without XML tags, they can still be useful in specific situations.

Example:

<athlete_information>
- Height: 6'2"
- Weight: 180 lbs
- Goal: Build muscle
- Dietary restrictions: Vegetarian
</athlete_information>

Generate a meal plan based on the athlete information above.

When XML tags might still be helpful:

  • You're working with extremely complex prompts mixing multiple types of content
  • You need to be absolutely certain about content boundaries
  • You're working with older model versions

Modern alternative: For most use cases, clear headings, whitespace, and explicit language ("Using the athlete information below...") work just as well with less overhead.

Role prompting

Role prompting defines expert personas and perspectives in how you phrase your query. While this can be effective, modern models are sophisticated enough that heavy-handed role prompting is often unnecessary.

Example: "You are a financial advisor. Analyze this investment portfolio..."

Important caveat: Don't over-constrain the role. "You are a helpful assistant" is often better than "You are a world-renowned expert who only speaks in technical jargon and never makes mistakes." Overly specific roles can limit the AI's helpfulness.

When role prompting might help:

  • You need consistent tone across many outputs
  • You're building an application that requires a specific persona
  • You want domain expertise framing for complex topics

Modern alternative: Often, being explicit about what perspective you want is more effective: "Analyze this investment portfolio, focusing on risk tolerance and long-term growth potential" rather than assigning a role.

Try in Claude.

Putting it all together

You've now seen individual techniques in isolation, but their real power emerges when you combine them strategically. The art of prompt engineering isn't using every technique available—it's selecting the right combination for your specific need.

Example combining multiple techniques:

xtract key financial metrics from this quarterly report and present them in JSON format.

I need this data for automated processing, so it's critical that your response contains ONLY valid JSON with no preamble or explanation.

Use this structure:
{
  "revenue": "value with units",
  "profit_margin": "percentage",
  "growth_rate": "percentage"
}

If any metric is not clearly stated in the report, use null rather than guessing.

Begin your response with an opening brace: {

This prompt combines:

  • Explicit instructions (exactly what to extract)
  • Context (why format matters)
  • Example structure (showing the format)
  • Permission to express uncertainty (use null if unsure)
  • Format control (begin with opening brace)

Choosing the right techniques

Not every prompt needs every technique. Here's a decision framework:

Start here:

  1. Is your request clear and explicit? If no, work on clarity first
  2. Is the task simple? Use core techniques only (be specific, be clear, provide context)
  3. Does the task require specific formatting? Use examples or prefilling
  4. Is the task complex? Consider breaking it down (chaining)
  5. Does it need reasoning? Use extended thinking (if available) or chain of thought

‍Technique selection guide:

If you need...Use...
Specific output formatExamples, prefilling, or explicit format instructions
Step-by-step reasoningExtended thinking (Claude 4.x) or chain of thought
Complex multi-stage taskPrompt chaining
Transparent reasoningChain of thought with structured output
To prevent hallucinationsPermission to say "I don't know"

Troubleshooting common prompt issues

Even well-intentioned prompts can produce unexpected results. Here are common issues and how to fix them:

  • Problem: Response is too generic → Solution: Add specificity, examples, or explicit requests for comprehensive output. Ask the AI to "go beyond the basics."
  • Problem: Response is off-topic or misses the point → Solution: Be more explicit about your actual goal. Provide context about why you're asking.
  • Problem: Response format is inconsistent → Solution: Add examples (few-shot) or use prefilling to control the start of the response.
  • Problem: Task is too complex, results are unreliable → Solution: Break into multiple prompts (chaining). Each prompt should do one thing well.
  • Problem: AI includes unnecessary preambles → Solution: Use prefilling or explicitly request: "Skip the preamble and get straight to the answer."
  • Problem: AI makes up information → Solution: Explicitly give permission to say "I don't know" when uncertain.
  • Problem: AI suggests changes when you wanted implementation → Solution: Be explicit about action: "Change this function" rather than "Can you suggest changes?"

Pro tip: Start simple and add complexity only when needed. Test each addition to see if it actually improves results.

Common mistakes to avoid

Learn from these common pitfalls to save time and improve your prompts:

  • Don't over-engineer: Longer, more complex prompts are NOT always better.
  • Don't ignore the basics: Advanced techniques won't help if your core prompt is unclear or vague.
  • Don't assume the AI reads minds: Be specific about what you want. Leaving things ambiguous gives the AI room to misinterpret.
  • Don't use every technique at once: Select techniques that address your specific challenge.
  • Don't forget to iterate: The first prompt rarely works perfectly. Test and refine.
  • Don't rely on outdated techniques: XML tags and heavy role prompting are less necessary with modern models. Start with explicit, clear instructions.

Prompt engineering considerations

Working with long content

One of the challenges of implementing advanced prompt engineering is that it adds context overhead through additional token usage. Examples, multiple prompts, detailed instructions—they all consume tokens, and context management is a skill in its own right.

Remember to use prompt engineering techniques when they make sense and justify their usage. For comprehensive guidance on managing context effectively, check out our blog post on context engineering.

Context awareness improvements: Modern AI models, including Claude 4.x, have significantly improved context awareness capabilities that help address historical "lost-in-the-middle" issues where models struggled to attend equally to all parts of long contexts.

Why task-splitting still helps: Even with these improvements, breaking large tasks into smaller, discrete chunks remains a valuable technique—not because of context limitations, but because it helps the model focus on doing its best work within a very specific set of requirements and scope. A focused task with clear boundaries consistently produces higher quality results than trying to accomplish multiple objectives in a single prompt.

Strategy: When working with long contexts, structure your information clearly with the most critical details at the beginning or end. When working with complex tasks, consider whether breaking them into focused subtasks would improve the quality and reliability of each component.

Prompt engineering examples: what a good prompt looks like

Prompt engineering is a skill, and it's going to take a few tries before you master it. The only way to know if you're doing it right is to test it and see. The first step is to just try it yourself. You'll see right away the differences between queries with and without the prompting techniques we covered here.

To really hone your prompt engineering skills, you'll need to objectively measure the effectiveness of your prompts. The good news is that is exactly what is covered in our prompt engineering course at anthropic.skilljar.com.

Quick evaluation tips:

  • Does the output match your specific requirements?
  • Did you get the result in one attempt or need multiple iterations?
  • Is the format consistent across multiple attempts?
  • Are you avoiding the common mistakes listed above?

Final words of advice

Prompt engineering is ultimately about communication: speaking the language that helps AI most clearly understand your intent. Start with the core techniques covered early in this guide. Use them consistently until they become second nature. Only layer in advanced techniques when they solve a specific problem.

Remember: the best prompt isn't the longest or most complex. It's the one that achieves your goals reliably with the minimum necessary structure. As you practice, you'll develop an intuition for which techniques suit which situations.

For instructions you want applied to every session rather than every prompt, move them into CLAUDE.md files, skills, or other steering methods. However, the shift toward context engineering doesn't diminish prompt engineering's importance.

In fact, prompt engineering is a fundamental building block within context engineering. Every well-crafted prompt becomes part of the larger context that shapes AI behavior, working alongside conversation history, attached files, and system instructions to create better outcomes.

Start prompting in Claude today.

Additional resources

Transform how your organization operates with Claude

Get the developer newsletter

Product updates, how-tos, community spotlights, and more. Delivered monthly to your inbox.

Please provide your email address if you'd like to receive our monthly developer newsletter. By submitting, you acknowledge the Anthropic Privacy Policy(opens in new tab) and can unsubscribe at any time.