Best practices for using Claude Opus 4.7 with Claude Code

Learn how to use recalibrated effort levels, adaptive thinking, and new defaults to optimize your Claude Code setup with Opus 4.7.

  • ProductClaude Code
  • DateApril 16, 2026
  • Reading time8 min
  • Share

Opus 4.7 is our strongest generally available model to date for coding, enterprise workflows, and long-running agentic tasks. It handles ambiguity better than Opus 4.6, is much more capable at finding bugs and reviewing code, carries context across sessions more reliably, and can reason through ambiguous tasks with less direction.

In our launch announcement, we noted that two changes—an updated tokenizer and a proclivity to think more at higher effort levels, especially on later turns in longer sessions—impact token usage. As a result, when replacing Opus 4.6 with Opus 4.7, it can take some tuning to achieve the best performance. A few tweaks to prompts and harnesses can make a big difference.

This post walks through what’s changed and how to most effectively use Opus 4.7 in Claude Code.

Structuring interactive coding sessions

Opus 4.7’s token usage and behavior can differ depending on whether you’re deploying more autonomous, asynchronous coding agents with a single user turn or more interactive, synchronous coding agents with multiple user turns. In interactive settings, it reasons more after user turns: this improves its coherence, instruction following, and coding quality over long sessions, but it also tends to use more tokens.

To get the most out of Opus 4.7 in Claude Code, we’ve found it’s helpful to treat Claude more like a capable engineer you’re delegating to than a pair programmer you’re guiding line by line:

  • Specify the task up front, in the first turn. Well-specified task descriptions that incorporate intent, constraints, acceptance criteria, and relevant file locations give Opus 4.7 the context it needs to deliver stronger outputs. Ambiguous prompts conveyed progressively across many turns tend to reduce both token efficiency and, sometimes, overall quality.
  • Reduce the number of required user interactions. Every user turn adds reasoning overhead. Batch your questions and give the model the context it needs to keep moving.
  • Use auto mode when appropriate. For tasks where you trust the model to execute safely without frequent check-ins, auto mode cuts cycle time. It’s an especially good fit for long-running tasks where you’ve provided full context up front. Auto mode is now available in research preview for Claude Code Max users—you can toggle it on using Shift+Tab.
  • Set up notifications for completed tasks. Ask Claude to play a sound when it’s done with a task, and it can create its own hook-based notifications.

The default effort level for Opus 4.7 in Claude Code is now xhigh. This is a new effort level between high and max that gives users more control over the tradeoff between reasoning and latency on hard problems. We recommend xhigh for most agentic coding work, especially for intelligence-sensitive tasks like designing APIs and schemas, migrating legacy code, and reviewing large codebases.

Here’s some additional guidance for each effort level:

  • medium and low: Available for cost-sensitive, latency-sensitive, or tightly scoped work. The model will be less capable on harder tasks than it would be at higher effort levels, but it still outperforms Opus 4.6 running at the same effort level—sometimes with fewer tokens.
  • high:: Balances intelligence and cost. Choose high if you’re running concurrent sessions or want to spend less without a large quality drop.
  • xhigh (default, recommended): The best setting for most coding and agentic uses. It has strong autonomy and intelligence without the runaway token usage that max can produce on long agentic runs.
  • max: Squeezes out additional performance on genuinely hard problems, but shows diminishing returns and is more prone to overthinking. Use it deliberately for tasks like testing the model’s maximum ceiling in evals and for extremely intelligence-sensitive and non-cost-sensitive uses.

If you’re upgrading to the new model, we recommend experimenting with effort rather than just porting over an old setting. You can toggle between effort levels during the same task to more effectively manage token usage and reasoning.

We’ve set the default effort level for Opus 4.7 to xhigh because we believe it’s the best setting for most coding tasks. If you’re an existing Claude Code user but you haven’t manually set your effort level, you’ll be upgraded to xhigh automatically. You can still adjust your effort manually.

Working with adaptive thinking

Extended Thinking with a fixed thinking budget is not supported in Opus 4.7. Instead, Opus 4.7 offers adaptive thinking. This makes thinking optional at each step and allows the model to decide when to use more thinking based on context. It can respond to simple queries quickly, skip thinking when a step doesn’t benefit from it, and invest its thinking tokens where they’re most likely to be useful. Over an agentic run, this can add up to faster responses and a better user experience.

Adaptive thinking has improved meaningfully in this release—in particular, Opus 4.7 is less prone to overthinking.

If you want more control over the thinking rate, prompt for it directly:

  • If you want more thinking, try something like, “Think carefully and step-by-step before responding; this problem is harder than it looks.”
  • If you want less thinking, try something like, “Prioritize responding quickly rather than thinking deeply. When in doubt, respond directly.” You’ll save tokens but may lose some accuracy on harder steps.

Behavior changes worth knowing

A handful of default behaviors have changed between Opus 4.6 and 4.7 and are worth knowing about if you’ve carefully tuned your prompts or harnesses for the older model.

Response length is calibrated to task complexity. Opus 4.7 isn’t as default-verbose as Opus 4.6. You can expect shorter answers on simple lookups and longer ones on open-ended analysis. If your use case relies on a specific length or style, state that explicitly in your prompt. We find that positive examples of the voice you want work better than negative “Don’t do this” instructions.

The model calls tools less often and reasons more. This produces better results in many cases. If you want more tool use (say, more aggressive search or file reading during agentic work), provide guidance that explicitly describes when and why the tool should be used.

It spawns fewer subagents by default. Opus 4.7 tends to be more judicious about when to delegate work to subagents. If your use case benefits from parallel subagents (for example, fanning out across files or independent items), we recommend spelling that out. For example:

Do not spawn a subagent for work you can complete directly in a single response (e.g., refactoring a function you can already see). Spawn multiple subagents in the same turn when fanning out across items or reading multiple files.

What to try next

Opus 4.7 performs better on long-running tasks than prior models. This makes it a good fit for tasks where supervision used to be the bottleneck, like complex multi-file changes, ambiguous debugging, code review across a service, and multi-step agentic work.

We recommend keeping effort at xhigh and seeing how far your first turn takes you.

Learn more in our Opus 4.7 prompting guide and our article on context and session management in Claude Code.

Transform how your organization operates with Claude

Get the developer newsletter

Product updates, how-tos, community spotlights, and more. Delivered monthly to your inbox.

Please provide your email address if you'd like to receive our monthly developer newsletter. You can unsubscribe at any time.