Beyond permission prompts: making Claude Code more secure and autonomous

In Claude Code, Claude writes, tests, and debugs code alongside you, navigating your codebase, editing multiple files, and running commands to verify its work. Giving Claude this much access to your codebase and files can introduce risks, especially in the case of prompt injection, such as Claude deleting files you didn't intend.

  • ProductClaude Code
  • DateOctober 8, 2025
  • Reading time7 min
  • Share
Introducing Claude Code

See Claude Code in action—from concept to commit in one seamless workflow.

Read more

To help address this, we’ve introduced two new features in Claude Code built on top of sandboxing, both of which are designed to provide a more secure place for developers to work, while also allowing Claude to run more autonomously and with fewer permission prompts. ByThese features are examples of native sandboxing: defining set boundaries within which Claude can work freely, they increase security and agency..

Our current approach to keeping users secure

Claude Code runs on a permission-based model: by default, it's read-only, which means it asks for permission before making modifications or running any commands. There are some exceptions to this: we use static analysis to auto-allow safe commands like echo or cat, but most operations still need explicit approval.

But constantly clicking "approve" slows down development and can lead to ‘approval fatigue’, where users might not pay close attention to what they're approving. To make Claude Code both safer and more effective, we wanted to find a better method.

Sandboxing: a safer and more autonomous approach

Sandboxing creates pre-defined boundaries within which Claude can work more freely, instead of asking for permission for each action.

With our update to Claude Code, we’re shifting to this approach. We’re building Our approach to sandboxing is built on top of operating system-level features to enable two new features, each of which are based on the followingtwo sets of boundariesmain things:

  1. Filesystem isolation, which ensures that Claude can only access or modify specific directories. This is particularly important in preventing a prompt-injected Claude from modifying sensitive system files.
  2. Network isolation, which ensures that Claude can only connect to approved servers. This prevents a prompt-injected Claude from leaking sensitive information or downloading malware.

It is worth noting that effective sandboxing requires both filesystem and network isolation. Without network isolation, a compromised agent could exfiltrate sensitive files like SSH keys; without filesystem isolation, a compromised agent could easily escape the sandbox and gain network access. It’s by using both techniques that we can provide a safer agentic experience for Claude Code users.

Two new sandboxing features in Claude Code

Sandboxed bash tool: safe bash execution without permission prompts

Today, We're introducing a new sandbox runtime, available in research preview, that lets you define exactly which directories and network hosts your agent can access, without the overhead of spinning up and managing a container. This can be used to sandbox arbitrary processes, agents and MCP servers. It is now available as an open source research preview here: [Github link?]

In Claude Code, we use this runtime to sandbox the bash tool, which allows Claude to run commands within the defined limits you set. These commands are safer by default, they require fewer user permission prompts, so Claude can run more autonomously. If Claude tries to access something outside of the sandbox, you'll be notified immediately, and can choose whether or not to allow it.

We’ve built this on top of OS level primitives such as Linux bubblewrap and MacOS seatbelt to enforce these restrictions at the OS level. They cover not just Claude Code's direct interactions, but also any scripts, programs, or subprocesses that are spawned by the command.

As described above, this sandbox enforces both:

  1. Filesystem isolation, by allowing read and write access to the current working directory, but blocking the modification of any files outside of it.
  2. Network isolation, by only allowing internet access through a unix domain socket connected to a proxy server running outside the sandbox. This proxy server enforces restrictions on the domains that a process can connect to, and handles user confirmation for newly requested domains. IAnd if you’d like further-increased security, we alsoeven support customizing this proxy to enforce arbitrary rules on outgoing traffic.

‍

Both components are configurable: you can easily choose to allow or disallow specific file paths or domains.

Sandboxing ensures that even a successful prompt injection is fully isolated, and cannot impact overall user security. This way, a compromised Claude Code can't steal your SSH keys, or phone home to an attacker's server.

To get started with this feature, run: claude --sandbox, and read more technical details about our security model here.

To make it easier for other teams to build safer agents, we have open sourced [XXX]. We believe that other AI companies should consider adopting this technology for their own agents in order to enhance the security posture of their agents.

Claude Code on the web: running Claude Code securely in the cloud

Today, we're also releasing Claude Code on the web, enabling users to run Claude Code in an isolated sandbox in the cloud. Claude Code on the web executes each Claude Code session in an isolated sandbox where it has full access to its server in a safe and secure way. We've designed this sandbox to ensure that sensitive credentials (such as git credentials or signing keys) are never inside the sandbox with Claude Codenever enter the sandbox environment. This way, even if the code running in the sandbox is compromised, the user is kept safe from further harm.

Claude Code on the web uses a custom proxy service that transparently handles all git interactions. Inside the sandbox, the git client authenticates to this service with a custom-built scoped credential. The proxy verifies this credential and the contents of the git interaction (e.g. ensuring it is only pushing to the configured branch), then attaches the right authentication token before sending the request to GitHub.

Getting started

Our new sandboxed bash tool and Claude Code on the web offer substantial improvements in both security and productivity for developers using Claude for their engineering work.

To get started with these tools:

  1. Run `claude --sandbox` and check out our docs on how to configure this sandbox.
  2. Go to claude.com/code to try out Claude Code on the web.

‍

Or, if you're building your own agents, check out our open-sourced sandboxing code, and consider integrating it into your work. We look forward to seeing what you build.

FAQ

To start using Claude Code, you need to set up an API key and follow the documentation provided. This will guide you through the process of making requests and handling responses effectively.

From chatbots to automated content generation, Claude's versatility makes it a valuable tool for businesses and developers alike.

User feedback plays a crucial role in Claude's improvement. By analyzing user interactions, developers can identify areas for enhancement and implement necessary changes.

Transform how your organization operates with Claude

Get the developer newsletter

Product updates, how-tos, community spotlights, and more. Delivered monthly to your inbox.

Please provide your email address if you'd like to receive our monthly developer newsletter. You can unsubscribe at any time.