Bringing Claude Code and Claude Cowork to government

  • ProductClaude Code, Claude Cowork
  • DateJuly 7, 2026
  • Reading time4 min
  • Share

Claude Code and Claude Cowork are now available in public beta in Claude for Government Desktop, built on the same application our commercial customers use and delivered through a FedRAMP High authorized environment.

With Claude Code, public sector teams can build and modernize the software systems that underpin public services. Claude Cowork works directly with files on the desktop, allowing agency staff to delegate memo creation, RFP reviews, casework, and decks to Claude.

The expanded experience also comes with additional governance capabilities. Administrators can set configuration defaults as well as allocate and control spending across departments. Security teams and authorizing officials get tamper-evident audit logs and documentation that supports the agency ATO process.

Today’s launch makes it easier for agencies to acquire, authorize, and allocate AI in pursuit of their missions.

What's new

Claude Code and Claude Cowork. Agencies get new capabilities on the same cadence as our commercial users. Conversation history is stored locally on the agency-managed device. Inference runs inside a FedRAMP High authorized environment.

Billing that fits appropriations. Program offices can tie AI spend to appropriated funds with standard seats or they can define their own seat tiers with spend and model limits, and usage is purchased in fixed increments with a hard not-to-exceed cap. Administrators can track usage per user and per model in the admin console, and automatic burndown alerts warn them before the balance runs low.

Administration that matches how departments are organized. Department-level administrators can allocate seats and prepaid usage to sub-agencies while allowing each to manage its own users. Administrators can use SCIM group mappings to set rate limits, dollar caps, and allowed models for specific seat tiers. Additionally, layered configuration sets defaults for sub-agencies including what Claude can connect to, which features are available, and instructions that guide how Claude interacts with users.

Oversight by design. Every administrative action is recorded in a hash-chained audit log that organization administrators can review directly in the product. Sensitive operations on Anthropic's side require two-person approval. Usage exports are metering data only so agencies can answer ATO and IG requests without moving sensitive material.

Security and oversight

For security teams evaluating the desktop deployment, we're publishing our FedRAMP Secure Configuration Guide as a public-facing document that customers can use to configure their Claude for Government product in a secure manner.

In addition, FedRAMP requires us to provide our formal change notification, which contains details associated with this change.

Lastly, a penetration-test summary is available for the new desktop client, and subsequent follow up penetration-tests summaries will be provided once available. The change notification and pentest summary are available under NDA through Anthropic’s trust center. The application deploys through standard agency MDM platforms.

Getting started

Claude for Government is available in beta starting today. Anthropic remains the contracted and billing party—agencies don't need a separate cloud-provider relationship to get started.

New customers can request access at claude.com/solutions/government.

Security teams can download the penetration-test artifact through the following link.

Transform how your organization operates with Claude

Get the developer newsletter

Product updates, how-tos, community spotlights, and more. Delivered monthly to your inbox.

Please provide your email address if you'd like to receive our monthly developer newsletter. You can unsubscribe at any time.