Bringing the cybersecurity capabilities of Claude Mythos 5 to more defenders

  • Date August 21, 2026
  • Reading time 10 min
  • Share

We're sharing an update on our efforts to help more teams use frontier capabilities for cyber defense. Claude Mythos 5 is now available in Claude Security, and coming soon to partners' cyber defense tools. We're also launching a $35M fund to help secure open-source software and sharing plans to expand our Cyber Verification Program.

In April, we launched Project Glasswing to put our most capable frontier model, Claude Mythos Preview (and its successor, Claude Mythos 5), in the hands of a small group of organizations securing the world’s most critical software. This gave defenders a window of time to find and fix vulnerabilities ahead of models with similar capabilities becoming generally available or reaching malicious actors.

Our goal has always been to expand Mythos-level defense to as many defenders as we safely can. To do that, we've been working on safety classifiers and safeguards that let us expand access to Mythos-class models without putting their offensive cyber capabilities in the wrong hands. Claude Fable 5 was the first step: it made the model broadly available while blocking dual-use cyber work.

Today, we’re taking the next steps. The riskiest behavior occurs when a user has direct access to a model, where a malicious actor can try to steer it toward harmful uses. But if users can only receive specific outputs, such as a patch for a vulnerability or a security alert, that risk is much lower. The changes we’re announcing give users greater access to the defensive results, while maintaining appropriate guardrails around direct access to the model:

  • Claude Mythos 5 integration into the tools defenders rely on. We’re working with our cybersecurity technology and services partners to integrate Claude Mythos 5 into the products and services defenders already use to secure their software.
  • Claude Security scans can now run on Claude Mythos 5. Customers on Claude Enterprise plans can now run our most capable model in Claude Security, using it to scan their codebases for security vulnerabilities and suggest patches.
  • $35 million in credits for open-source security. Our new Defender Advantage Fund (0xDAF) will provide $35 million in credits to organizations working to patch vulnerabilities in open-source projects, automate parts of the process of scanning and patching open-source software, and experiment with new security approaches.
  • Expanding our Cyber Verification Program. The program already gives vetted defenders reduced safeguards on Opus and Sonnet models. In the coming weeks, we will expand this program to include broader dual-use capabilities on Opus and Sonnet, with Mythos-class access to follow.

Our aim remains to help organizations adapt to the pace and demands of cybersecurity as AI models become increasingly powerful. We will continue to develop safeguards, access programs, and community support to make our most capable models safely available to a wide range of people and organizations.

Integrating Mythos into existing cyberdefensive tools

The teams defending hospitals, utilities, financial systems, and the software supply chain already rely on a suite of products and services for security operations, incident response, threat intelligence, and detection engineering. The fastest way to make frontier capabilities available to those defenders is to integrate Mythos-class models into the tools they already run.

Many of our partners have already built cyber products on Claude Opus that help security teams triage alerts, identify threats, and remediate vulnerabilities faster. We’re now working with these partners and more to build Claude Mythos 5 into their products and services, so they can deliver Mythos-level defensive outcomes to their customers.

When an end user uses one of these products, they’re not interacting with Mythos directly. Instead, they work through a purpose-built interface that runs Mythos in the background for a defined task and only receive the specific artifact the product is intended to provide. For example, a tool to remediate vulnerabilities might provide a list of suggested patches as its output. This output would be generated by Mythos, but the user would not have a way to prompt the model to, say, develop an exploit for a vulnerability. We and our partners also have abuse prevention measures in place to verify the model stays within its intended scope.

We're early in this work and expect it to expand over time. If you build security products or services and want to bring Claude Mythos 5 to your customers, you can register your interest here.

Making Claude Security available with Claude Mythos 5 for Enterprise customers

Starting today, Claude Security scans now run on Claude Mythos 5. Claude Security scans codebases for vulnerabilities and suggests patches for human review; it’s currently in public beta for Claude Enterprise customers, and scans with Mythos 5 are billed as standard token usage under your existing plan, with no separate add-on.

Enterprise admins can enable Claude Security in the admin console. From claude.ai/security, users can select a repository to scan using Claude Mythos 5. Claude then scans the codebase for vulnerabilities, and returns each finding with a CWE (Common Weakness Enumeration) category, confidence and severity ratings, and a suggested fix.

Users can then open Claude Code on the web to implement the fix. Interactive patching uses the models your organization has access to in Claude Code. The Mythos scan itself does not extend Mythos access to other surfaces. Every patch must be reviewed and approved by a human before it can be implemented.

Claude Security uses Mythos 5 to scan code you own, and returns detailed findings rather than raw outputs without exposing the model itself. This means defenders can access the capabilities of Claude Mythos 5 without the model becoming accessible to those who might misuse it.

For more about Claude Security, see our guide to getting started.

Launching the Defender Advantage Fund to secure open-source software

Some of the world’s most widely used programs run on open-source software. Yet these projects are often maintained by volunteers or nonprofit foundations, who may lack the resources or personnel to comprehensively defend their projects against attack. Through Project Glasswing, we made $4M in direct donations to open-source security organizations, provided credits to the open-source security foundations in the program, helped scan and patch widely used projects, and support coordinated vulnerability-fixing efforts like Akrites and Gold Eagle.

Our new Defender Advantage Fund (0xDAF) builds on that work with $35 million in Claude credits for organizations helping open-source maintainers secure their software. Grants will focus on three areas: patching live vulnerabilities in widely used projects, automating scanning and patching in ways other projects can replicate, and helping projects pursue more ambitious security approaches that make them resistant to whole classes of attack.

We're starting with a small number of larger, pilot grants to learn what works and scales best. We will share details on initial recipients in the coming weeks.

Expanding our Cyber Verification Program

To date, our Cyber Verification Program has provided organizations with access to dual-use capabilities when using Claude Opus and Sonnet models. Organizations in the program experience reduced safeguards, minimizing interruptions for accepted teams doing legitimate cybersecurity work on systems they’re authorized to protect.

Over the coming weeks, we are evolving the program to expand safeguarded access to Claude Mythos. As part of this, access to defensive capabilities like vulnerability triaging and validation will expand to Mythos-class models, and cyber defenders will see reduced blocks on Claude Opus and Sonnet-class models. Additionally, we are continuing to expand access to Claude Mythos through Project Glasswing in collaboration with our partners in the U.S. Government, focused on protectors of critically important infrastructure that meet strict security control requirements.

We'll share more details about the Cyber Verification Program expansion in the coming weeks. In the meantime, we encourage all security teams performing legitimate cybersecurity work to apply for the program for reduced safeguards on Claude Opus and Sonnet models. If you are already enrolled and accepted, no action is needed; we’ll reach out with updates.

What’s next

These initiatives are a continuation of our efforts to make the defensive capabilities of frontier models available to more people and organizations, and to support the open-source community in hardening their projects against attack. We will continue to work with government partners, organizations, open-source maintainers, and the broader industry to build the resilient cyber infrastructure today’s highly capable AI models demand.

Transform how your organization operates with Claude

Get the developer newsletter

Product updates, how-tos, community spotlights, and more. Delivered monthly to your inbox.

Please provide your email address if you'd like to receive our monthly developer newsletter. You can unsubscribe at any time.