Bringing MCP 2026-07-28 to Claude

  • Product Claude apps, Claude Platform
  • Date July 28, 2026
  • Reading time 2 min
  • Share

The fifth spec release of the Model Context Protocol, MCP 2026-07-28, is live today. The latest spec moves MCP to a stateless core, while hardening authorization and graduating official extensions. Support is being rolled out across Claude products.

What's new in MCP‍

MCP recently surpassed 400M monthly SDK downloads, a 4x increase this year, and has become the industry standard for connecting AI agents to applications. MCP 2026-07-28 is one of the most significant spec releases to date:

Stateless core. MCP moves from a bidirectional stateful protocol to a request/response model. Servers can now deploy on serverless and edge infrastructure. This simplifies the experience of building MCP servers for Claude and scaling their usage as they grow in adoption.

Standardized extensions. MCP Apps and Tasks now ship under a versioned extensions framework, giving developers a formal path to add capabilities like interactive UIs and long-running work without changing the core protocol.

Auth hardening. Authorization now aligns with production OAuth 2.0 and OIDC deployments, so MCP servers connect to enterprise identity systems like Entra or Okta without workarounds.

Companies across the ecosystem have been building on the new spec alongside the MCP community since beta:

See the MCP 2026-07-28 release announcement for full details on the new spec.

‍Advancing MCP in Claude‍

Claude now lists over 950 MCP servers in the connectors directory, used by millions of people every day. This year we shipped support for new protocol extensions alongside features that make MCP easier to build on and deploy:

MCP Apps let servers render interactive UI directly in the conversation. Users can see what a connector is doing and work with it inline, without switching tabs.

Enterprise-managed auth lets admins provision MCP connectors for their whole organization through their identity provider. Admins authorize a connector once, users inherit access through their existing IdP groups, and it's connected on first login: zero-touch setup for the end user.

Observability for developers building connectors gives published connectors in our directory a dashboard showing how they perform across Claude product surfaces. Developers can use it to track adoption, diagnose errors and latency, and break down usage by product.

MCP tunnels (research preview) connect Claude to MCP servers inside a private network without exposing them to the public internet. Teams can bring internal tools to Claude with no inbound firewall rules, no public endpoints, and no IP allowlisting on the origin.

The stateless core, standardized extensions, and hardened auth in 2026-07-28 will help developers bring more applications to Claude, with a lower-friction, more consistent end-user experience. We'll continue investing in MCP as an open standard alongside the community, and in the Claude features that make MCP more accessible and effective in production.

‍Getting started

‍Explore the spec and SDKs to get started. Support is rolling out across Claude products soon. If you’re planning to submit your MCP server to Claude’s connectors directory, you can learn more here.

Transform how your organization operates with Claude

Get the developer newsletter

Product updates, how-tos, community spotlights, and more. Delivered monthly to your inbox.

Please provide your email address if you'd like to receive our monthly developer newsletter. You can unsubscribe at any time.