Turn ideas into interactive AI-powered apps

Turn ideas into interactive AI-powered apps through conversation—no coding required—with artifacts.

  • ProductClaude apps
  • DateJune 25, 2025
  • Reading time3 min
  • Share

Update: Artifacts now support MCP and persistent storage. (October 21, 2025)

Update: Now available on Team and Enterprise plans. (July 31, 2025)

Update: Now available on iOS and Android apps. (July 21, 2025)

‍

Today, we’re introducing a dedicated space to view artifacts in the Claude app, and the ability to embed AI capabilities directly into your creations—transforming artifacts into interactive, AI-powered apps.

Since launch, millions of users have created over half a billion artifacts—from productivity tools to educational games—and now you can create even more interactive experiences to use and share.

Build AI-powered apps with Claude

Artifacts turn anyone into an app creator—no coding needed. Just tell Claude your idea to instantly create shareable apps, tools, and games.

With our latest update, you can build even more interactive experiences. For example, rather than asking Claude to create a set of flashcards for one topic, you can ask Claude to build a flashcard app that lets users pick their own topic and generate their own cards. Instead of a single-use artifact, you now have an interactive app you can use and share more broadly.

Additionally, our new artifacts space makes creation seamless:

  • Browse curated artifacts for inspiration
  • Customize existing creations in minutes
  • Build from scratch through simple conversation
  • Organize everything in one place

When conversation becomes creation

Music producer Rick Rubin captured this shift perfectly with “The Way of Code,” exploring how conversation itself becomes a form of creative expression. His project paired 81 meditations with interactive artifacts that anyone can reshape with Claude.

An image titled

Getting started

Want to create a personalized storytelling app? A coding tutor that adjusts to different learning styles? A creative writing assistant? Just describe your idea to Claude.

Access the new artifacts space from the sidebar in the Claude app—it’s currently available to Free, Pro, Max, and Ultra users. Whether you want to browse for inspiration, customize existing creations, or build something entirely new, the tools are at your fingertips.

You can also share artifacts for anyone to view your creations. To get the full experience, viewers can sign in to a Claude account with any plan.

The ability to embed AI capabilities directly into your artifacts is available in beta. Learn more about how to build and share AI-powered apps with Claude here.

Transform how your organization operates with Claude

Get the developer newsletter

Product updates, how-tos, community spotlights, and more. Delivered monthly to your inbox.

Please provide your email address if you'd like to receive our monthly developer newsletter. You can unsubscribe at any time.