Build plugins for Claude

You can now submit plugins to the Claude directory through a new developer portal, track them through review, and see usage analytics once they’re live.

  • Product Claude apps
  • Date September 25, 2026
  • Reading time 4 min
  • Share

Every day, millions of people connect Claude to their apps, work tools, and data. Today, we're making it easier for developers to reach them.

Plugins package MCP connectors, Agent Skills, or both, and are the main way to build third-party extensions for Claude. Build a plugin, submit it through the new directory submission portal, and once approved, it's listed in the Claude directory.

‍Submit and track plugins in the directory submission portal

The directory submission portal is open to developers on paid Claude plans. There are two ways to submit and get your plugin published in the Claude directory:

  • Single MCP connector: point to your remote MCP server.
  • Plugin bundle: combine MCP servers and skills, host them on GitHub, and submit the repo. In Claude Code, plugins can also include LSPs, commands, hooks, and agents.

Whichever path you choose, the portal will guide you from submission to launch. You can:

  • Auto-validate your plugin. Each submission is checked and safety-scanned as soon as you submit, so you catch issues early.
  • Review status and feedback. See where your plugin is in the review process, results from the safety scan, and recommended changes.
  • Publish when you’re ready. Once approved, you decide when to publish your plugin in Claude.
Stylized view of review status and recommended changes for a plugin. Data is illustrative.

Monitor and improve your plugin once it's published

Once your plugin is live, usage analytics show installs by product surface and version, so you can prioritize fixes and features for your users. On the discovery side, you’ll see how often your listing is viewed and which searches lead people to it, so you can refine it to reach new users.

Stylized view of usage metrics for a published plugin. Data is illustrative.

Bring a rich experience to users with MCP 2.0 and its extensions

Claude supports the latest MCP spec, commonly referred to as MCP 2.0, which includes a stateless core. You can improve the experience of using your plugin with two MCP extensions: MCP Apps, for interactive UI inside chat, and Enterprise Managed Auth, for zero-touch OAuth for enterprise users. Support for more MCP features and extensions is coming soon.

Start building plugins for Claude

Plugins are the main way for third-party developers to create extensions for Claude. Over the coming weeks, one discovery experience will roll out across Claude and Claude Code.

Skills and MCP connectors stay as building blocks, and the Claude directory will continue to list them. In the future, developers will be able to turn their connector listing into a plugin. If you have an existing skill, connector, or plugin on the Claude directory, you do not need to make any changes.

To get started with building plugins, read our docs for how to build a plugin and submit your plugin here.

Transform how your organization operates with Claude

Get the developer newsletter

Product updates, how-tos, community spotlights, and more. Delivered monthly to your inbox.

Please provide your email address if you'd like to receive our monthly developer newsletter. By submitting, you acknowledge the Anthropic Privacy Policy(opens in new tab) and can unsubscribe at any time.