Build responsive web layouts

Generate responsive designs that work across all devices, without the trial and error.

  • ProductClaude apps, Claude Code
  • DateOctober 10, 2025
  • Reading time11 min
  • Share

Responsive layouts often behave unpredictably across viewport sizes. A three-column card grid that displays perfectly on desktop can become illegible on tablets, with text overflowing containers and navigation elements colliding. These layout failures typically surface during late-stage testing or, worse, in production.

The challenge isn't just making layouts work across different screen sizes. Predicting how flexbox, grid, and media queries interact across the full spectrum of devices requires experience that takes years to develop. Most developers handle responsive design through iteration: write base styles, add media queries for common breakpoints, test manually across devices, fix what breaks, then repeat. The process works but consumes significant time, and edge cases still slip through.

How developers typically build responsive layouts

Most responsive design workflows rely on manual media query authoring, extensive device testing, and framework utilities that provide shortcuts but don't eliminate the underlying complexity.

Write media queries manually

You typically start with base styles, then add breakpoints at common device widths: 768px for tablets, 1024px for desktop, maybe 1440px for large screens. CSS media queries override properties at each breakpoint to adjust layouts, typography, and spacing.

1.container {
2  width: 100%;
3  padding: 1rem;
4}
5
6@media (min-width: 768px) {
7  .container {
8    padding: 2rem;
9  }
10}
11
12@media (min-width: 1024px) {
13  .container {
14    max-width: 1200px;
15    margin: 0 auto;
16  }
17}

This approach gives you precise control over layout behavior at specific viewport widths. However, choosing the right breakpoints requires understanding your specific content, not just generic device categories. A navigation menu might need a breakpoint at 920px because that's where menu items wrap, not because any device specification suggests it. Manual media queries also mean maintaining duplicate or overridden styles that become difficult to track across large stylesheets.

Test across physical devices and simulators

After implementing media queries, developers open browser dev tools and cycle through preset device sizes. Chrome DevTools offers responsive design mode with common device dimensions. Many teams also maintain collections of actual phones and tablets for real device testing, checking how layouts render across iOS Safari, Android Chrome, and various screen densities.

Browser simulators provide a useful approximation but don't perfectly replicate actual device behavior. Touch targets that seem adequate in desktop dev tools often feel cramped on real phones. Viewport height variations introduced by notches, dynamic toolbars, and soft keyboards can cause layout issues that simulators miss entirely. A fixed-position footer that looks fine in Chrome's device emulator might cover important content when the iOS Safari address bar expands.

Device testing catches many real-world rendering issues, but the process is time-consuming. Testing every layout change across six or eight devices adds friction to the development cycle, and it still can't catch every edge case across the hundreds of device and browser combinations users actually have.

Use framework-specific responsive utilities

Modern CSS frameworks like Bootstrap and Tailwind provide responsive class systems that abstract away media query logic. Developers add classes like col-md-6 or lg:flex-row that automatically apply styles at predefined breakpoints.

1<div class="grid grid-cols-1 lg:grid-cols-3 gap-4">
2  <div class="card">...</div>
3  <div class="card">...</div>
4  <div class="card">...</div>
5</div>

‍

Framework utilities speed up development by providing consistent breakpoint conventions and pre-tested responsive patterns. However, they lock you into predefined breakpoint systems that may not align with specific design needs. A framework's tablet breakpoint might trigger at 768px when content actually needs adjustment at 850px. Customizing these breakpoints usually requires project-wide configuration changes that affect every responsive utility across the codebase.

Frameworks also abstract away the underlying CSS, which can make debugging layout issues more difficult. When a Tailwind layout breaks at a specific viewport width, understanding why requires translating utility classes back to their underlying CSS properties and understanding how those properties interact.

Debug in browser responsive mode

When layouts break, you open browser dev tools, switch to responsive design mode, and manually drag viewport width to find the exact pixel where things go wrong. They inspect elements, examine computed styles, and trace how parent container constraints affect child elements.

Browser dev tools are essential for responsive debugging, but finding the root cause of layout issues requires deep understanding of CSS specificity, the box model, and how flexbox or grid behaves under different constraints. A layout that overflows at 843px might not result from a single CSS rule but from the interplay of parent container widths, child element padding, and font-size calculations that only surface in combination.

This debugging process is iterative and can be tedious. Each fix requires re-testing across multiple viewport widths to ensure it doesn't introduce new issues elsewhere in the responsive range.

Generate and refine responsive layouts with Claude

You can integrate AI into your responsive design workflow for immediate layout generation and systematic refactoring. Claude works in two ways depending on your needs:

  • ‍Claude.ai: Browser-based interface where you paste layout requirements and receive complete responsive HTML/CSS with proper viewport configuration and media queries. Accessible from any browser, no installation required. Good for learning responsive patterns and generating boilerplate.‍
  • Claude Code: Command-line tool that analyzes existing stylesheets across your codebase, identifies viewport-specific issues, and implements fixes directly in your files. Requires npm installation and API access. Built for refactoring responsive layouts in large codebases.

Start with Claude.ai

Before spending hours hand-coding media queries or restructuring layouts, you can validate whether a design pattern adapts well across devices. Claude.ai provides immediate feedback that supports responsive design decisions during development rather than discovering broken layouts during testing or after release.

Generate responsive foundations quickly

The Claude.ai web interface lets you describe layout requirements and receive working code with proper viewport meta tags, mobile-first CSS, and semantic HTML structure. This initial generation provides working examples of responsive patterns before customizing for specific project needs.

Common layout generation requests:

  • "Create a three-column card layout that becomes single-column on mobile"
  • "Build a navigation that collapses to hamburger menu under 768px"
  • "Generate a dashboard with responsive sidebar that hides on tablets"

These requests provide working examples that demonstrate responsive techniques you can adapt to your projects.

Example request: "Create a product landing page with fixed header, hero section, three feature cards, and footer. Cards should display in a row on desktop and stack on mobile."

Claude.ai returns semantic HTML5 with responsive CSS that handles multiple viewport sizes. The generated code includes comments explaining breakpoint choices and layout decisions:

1<head>
2  <meta name="viewport" content="width=device-width, initial-scale=1.0">
3  <style>
4    .header {
5      position: fixed;
6      top: 0;
7      width: 100%;
8      background: #fff;
9      box-shadow: 0 2px 4px rgba(0,0,0,0.1);
10      z-index: 100;
11    }
12
13    .feature-grid {
14      display: grid;
15      grid-template-columns: 1fr;
16      gap: 2rem;
17      padding: 2rem 1rem;
18    }
19
20    /* Tablet and up: 2 columns */
21    @media (min-width: 768px) {
22      .feature-grid {
23        grid-template-columns: repeat(2, 1fr);
24        padding: 3rem 2rem;
25      }
26    }
27
28    /* Desktop: 3 columns */
29    @media (min-width: 1024px) {
30      .feature-grid {
31        grid-template-columns: repeat(3, 1fr);
32        padding: 4rem 2rem;
33      }
34    }
35  </style>
36</head>

‍

Understand responsive design decisions

Beyond code generation, you can ask Claude.ai to explain why specific approaches work for responsive layouts.

Try: "Why use flexbox with flex-wrap instead of CSS Grid for this navigation?"

Claude.ai breaks down trade-offs between different layout methods, explaining browser support considerations, layout flexibility, and when each approach makes sense for specific use cases. This builds understanding of the underlying principles rather than just copying patterns.

Scale up with Claude Code for existing codebases

When responsive issues span multiple stylesheets or affect an entire application, Claude Code acts as a systematic refactoring partner. Unlike browser-based tools, Claude Code explores project file structure, identifies viewport-specific problems across multiple files, and proposes fixes that maintain existing architecture.

Installation:

npm install -g @anthropic-ai/claude-code

Launch in your project:

claude

Refactor layouts systematically

Consider a product dashboard that breaks on tablet viewports. Navigation overlaps content, cards don't reflow properly, and the sidebar pushes main content off-screen. Here's how Claude Code handles the investigation, from audit to fixing:‍

Audit existing layouts

Claude Code scans layout.css to identify fixed-width styles and layout patterns that cause overflow on smaller screens, finding 3 specific issues with line numbers and recommendations.

Implement targeted fixes

It then updates the CSS by replacing fixed widths with responsive alternatives (max-width, flex basis, grid-template-columns with auto-fit), adding media queries for breakpoint-specific adjustments.

Verify the fixes work

The code then tests the updated styles at viewport sizes 320px and 512px to confirm there's no horizontal overflow and the layout responds correctly at each breakpoint.

Test across viewport ranges

Finally, Claude Code generates a comprehensive Playwright test suite that validates responsive behavior across real device sizes (iPhone SE, iPhone 12, iPad, iPad Pro, Desktop) to prevent future regressions.

‍Get started

Quick prototyping: Visit Claude.ai to generate responsive layouts and learn design patterns without any setup. Describe your layout requirements—like a three-column card grid that stacks on mobile—and receive complete HTML and CSS with proper viewport configuration and media queries. It's ideal for understanding responsive techniques and creating boilerplate code you can adapt to your projects.

Codebase refactoring: When responsive issues span multiple stylesheets or affect your entire application, install Claude Code to systematically analyze and fix layout problems across your project:

npm install -g @anthropic-ai/claude-code

Once installed, describe the layout issues you're facing and Claude Code scans your stylesheets, identifies viewport-specific problems, and implements targeted fixes directly in your files. It handles the systematic refactoring work while you focus on building features.

Stop guessing at breakpoints and testing layouts manually across dozens of devices. Whether you're learning responsive patterns or refactoring an existing codebase, Claude helps you build layouts that work predictably across every viewport.

FAQ

CSS Grid works better for two-dimensional layouts where you need precise control over both rows and columns. Use Grid when cards need to align in both directions or when you want items to automatically fill available space with auto-fit and minmax(). Flexbox excels at one-dimensional layouts where cards should wrap naturally based on available width. For most card grids, Grid with grid-template-columns: repeat(auto-fit, minmax(300px, 1fr)) provides the most flexible responsive behavior without media queries. Claude can analyze your specific layout requirements and recommend which approach fits your design constraints.

Layout breakpoints occur when fixed-width elements, inflexible grid configurations, or rigid container constraints can't adapt to narrower screens. Common culprits include containers with fixed pixel widths instead of max-width values, CSS Grid configurations using repeat() with fixed pixel columns, and absolute positioning that assumes specific viewport dimensions. Claude Code can analyze your stylesheets to identify these patterns and suggest fluid alternatives like max-width with percentage-based constraints or auto-fit Grid columns with minmax() functions.

Start by identifying the exact viewport width where navigation breaks using browser responsive mode. Common issues include navigation items wrapping unexpectedly, insufficient space for menu text, or dropdown menus extending beyond viewport boundaries. Ask Claude to analyze your navigation structure and it can suggest approaches like converting to hamburger menu with breakpoint, adjusting padding and font sizes to prevent wrapping, or restructuring navigation hierarchy to reduce horizontal space requirements. The solution depends on whether your navigation has too many items, items that are too wide, or container constraints that don't flex properly.

Start by auditing your breakpoints to ensure they align with your content needs rather than generic device widths. Many responsive layouts use standard breakpoints (768px, 1024px) but actually need adjustments at different widths where specific content wraps or overflows. For existing codebases with multiple stylesheets, Claude Code can systematically audit your responsive patterns and identify improvements. Ask it to "find rigid layouts and suggest flexible alternatives" and it examines grid configurations, fixed-width containers, and inflexible flexbox patterns across your project.

Transform how your organization operates with Claude

Get the developer newsletter

Product updates, how-tos, community spotlights, and more. Delivered monthly to your inbox.

Please provide your email address if you'd like to receive our monthly developer newsletter. You can unsubscribe at any time.

Build responsive web layouts | Claude by Anthropic