Building agents that reach production systems with MCP

  • ProductClaude Platform
  • DateApril 22, 2026
  • Reading time12 min
  • Share

Agents are only as useful as the systems they can reach. Teams tend to converge on three approaches for connecting them to external systems—direct API calls, CLIs, and MCP. This post lays out where each fits, why production agents tend to land on MCP, and the patterns for building those integrations effectively.

Connecting agents to external systems

We generally see three paths for connecting agents to external systems: direct API calls, CLIs, and MCP. Each makes sense somewhere, depending on what you're building. The key distinction is whether there's a common layer between agents and services, and how far that layer reaches.

Direct API calls

The agent calls your API directly—either by writing code that issues HTTP requests inside a code-execution sandbox, or through a generic function-calling tool. This is where most teams start, and it works fine for one agent talking to one service, or a small number of integrations that don't need to be reused across agent platforms.

The challenges start to hit at scale. With no common layer between agents and services, each agent–service pair becomes a bespoke integration with its own auth handling, tool descriptions, and edge cases—the M×N integration problem.

Command-line interface (CLI)

The agent runs your command-line tool in a shell. This is fast, lightweight, and leans on pre-existing tooling. It works great for local environments and sandboxed containers—anywhere there's a filesystem and a shell. This provides a common layer, but it’s thin.

CLIs hit hard limits reaching mobile, web, or cloud-hosted platforms that don't expose a container, and auth is handled by the CLI's own mechanism—usually a credential file on disk. This is best suited to quick, permissive integrations in local environments.

Model Context Protocol (MCP)

MCP provides the common layer as a protocol. The agent connects to a server that exposes your system's capabilities, with auth, discovery, and rich semantics standardized. One remote server reaches any compatible client (Claude, ChatGPT, Cursor, VS Code, and more), in any deployment environment.

It requires a little bit more upfront investment. The return is that the integration is portable, and provides the semantics needed for a feature-rich agent integration.

Production agents run in the cloud

Production agents increasingly run in the cloud, so they can scale and operate continuously. The systems they need to reach are cloud-hosted too: where your data lives, work is tracked, and your infrastructure runs. Often these systems are remote and behind auth, where MCP provides the common layer. And when those systems live inside a private network rather than on the public internet, MCP tunnels in Claude Managed Agents connect agents to them over an outbound-only connection — no exposed ports or public endpoints required.

We’re already seeing this in adoption. The MCP SDKs recently surpassed 300 million downloads a month, up from 100 million at the start of the year, with strong adoption across enterprises and popular agentic platforms. Millions of people use MCP with Claude every day, and the protocol underpins much of what we've shipped recently, including Claude Cowork, Claude Managed Agents, and channels in Claude Code.
‍
As MCP continues to support production agentic systems, we’re sharing patterns for building these integrations well: from building advanced servers to context-efficient clients, and where skills complement the protocol.

Building effective MCP servers

We have over 200 MCP servers in our directory, used by millions of people every day. From working closely with enterprises and developers building on the protocol, we’ve spotted a handful of design patterns that determine how reliably agents can use a server.

Build remote servers for maximum reach

A remote server is what gives you distribution—it's the only configuration that runs across web, mobile, and cloud-hosted agents, and it's what every major client is optimized to consume. Build remote servers so agents can use your system wherever they run.

Group tools around intent, not endpoints

Fewer, well-described tools consistently outperform exhaustive API mirrors. Don't wrap your API into an MCP server one-to-one—group tools around intent, so the agent can accomplish a task in a couple of calls instead of stitching many primitives together. A single create_issue_from_thread tool beats get_thread + parse_messages + create_issue + link_attachment. See writing effective tools for agents to learn more about the full pattern.

Design for code orchestration when your surface is large

If your service requires hundreds of distinct operations, such as Cloudflare, AWS, or Kubernetes, an intent-grouped toolset likely won't cover it. Instead, expose a thin tool surface that accepts code: the agent writes a short script, your server runs it in a sandbox against your API, and only the result returns. Cloudflare's MCP server is the reference example—two tools (search and execute) cover ~2,500 endpoints in roughly 1K tokens.

Ship rich semantics where they help

MCP Apps is the first official protocol extension and lets a tool return an interactive interface, such as a chart, form, or dashboard, all rendered inline in the chat interface. Servers that ship MCP apps tend to see meaningfully higher adoption and retention than those that return text alone. Use it to put your product's UI in front of agents or end-users at the moment it matters—the extension is supported in Claude.ai, Claude Cowork, and many other top AI tools.

‍Elicitation lets your server pause mid-tool call to ask the user for input. Form mode sends a simple schema and the client renders a native form—use it to request a missing parameter, confirm a destructive action, or disambiguate options. URL mode hands the user to a browser—use it to complete downstream OAuth, take a payment, or collect any credential that should never transit the MCP client. Both keep the user in the flow instead of sending them to a settings page. Form mode is supported broadly; URL mode is supported in Claude Code, with more clients in progress.

Lean on standardized auth

Standardized auth makes MCP practical for cloud-hosted agents. If your server requires OAuth, the latest MCP spec supports CIMD (Client ID Metadata Documents) for client registration—it gives users a fast first-time auth flow and far fewer surprise re-auth prompts. This is our recommended approach for auth, the capability is supported in MCP SDKs, Claude.ai, and Claude Code, and is being broadly adopted across the industry.

Once a user has authorized, the next question is how a cloud-hosted agent holds and reuses those tokens at runtime. Vaults in Claude Managed Agents covers this: register a user's OAuth tokens once, reference the vault by ID at session creation, and the platform injects the right credentials into each MCP connection and refreshes them on your behalf—no secret store to build, no tokens to pass around per call.

Making MCP clients more context-efficient

MCP standardizes how AI agents (clients) connect to and work with tools and data sources they need (servers). The server securely exposes a range of capabilities, while the client orchestrates them and manages context. If you’re building an MCP client, make it context-efficient with patterns for progressive disclosure.

Load tool definitions on demand with tool search

Tool search defers loading all tools into context, rather than loading them upfront. This allows the agent to search the catalog at runtime, pulling in the relevant tools when needed. In our testing, tool search tends to cut tool-definition tokens by 85%+ while maintaining high selection accuracy.

Reducing context usage with tool search. Source: advanced tool use

Process tool results in code with programmatic tool calling

Programmatic tool calling processes tool results in a code-execution sandbox, rather than returning them raw to the model. This lets the agent loop, filter, and aggregate across calls in code, with only the final output reaching context. In our testing, this reduces token usage by roughly 37% on complex multi-step workflows.

Together, these patterns compose naturally across multiple servers: leaner context, fewer round-trips, faster responses. Seeadvanced tool use for the full breakdown.

Pairing MCP servers with skills

Skills and MCP are complementary. MCP gives an agent access to tools and data from external systems, while skills teach an agent the procedural knowledge of how to use those tools to accomplish real work. The most capable agents use both, and skills make MCP servers scale beyond a handful of connections. There are two general patterns for combining them:

Bundle skills and MCP servers as a plugin

Plugins for Claude are a useful abstraction that allow developers to bundle skills, MCP servers, hooks, LSP servers, and specialized subagents in one easily-consumable distribution method. Using this approach is the best way to unify multiple context providers with minimal friction.

Combining MCP servers with skills allows Claude to act more like a domain-specialist. Grab your tools via MCP, and give Claude the skills to orchestrate workflows end-to-end. See our data plugin for Cowork as an example, which consists of 10 skills and 8 MCP servers for apps like Snowflake, Databricks, BigQuery, Hex and more.

Combining skills with MCP. Source: Extending Claude’s capabilities with skills and MCP servers

Distribute skills from an MCP server

It's increasingly common for providers to publish a skill alongside their MCP server, so the agent gets both the raw capabilities and an opinionated playbook for using them well. Canva, Notion, Sentry, and more do this today in Claude, listing the skill next to their connector in our web directory.

To make that pairing portable across every client, the MCP community is actively working on an extension for delivering skills directly from servers. This way the client inherits the relevant expertise automatically, versioned with the API it depends on. We expect this pattern to see broad adoption as the extension stabilizes.

The compounding layer

We opened with three paths for connecting agents to external systems. In practice, mature integrations will ship all three: the API as the foundation, a CLI for local-first environments, and MCP for cloud-based agents.

As production agents move to the cloud, MCP becomes the critical layer, and it’s the one that compounds. Today, a remote server reaches every compatible client across any deployment environment, with auth, interactivity, and rich semantics handled by the protocol. As more clients adopt the spec and more extensions land in it, that same server gets more capable without you shipping anything new.

When building an integration, if your goal is to have production agents in the cloud reach your system, build an MCP server and make it excellent using the patterns above. Every integration built on MCP strengthens the ecosystem: fewer edge cases to solve alone, fewer bespoke integrations to maintain.

Acknowledgements

Thanks to Den Delimarsky, David Soria Parra, Henry Shi, Felix Rieseberg, Conor Kelly, Molly Vorwerck, Andy Schumeister, Kevin Garcia, Amie Rotherham, Matt Samuels, Angela Jiang, Katelyn Lesse, AJ Rebeiro and Jess Yan for their contributions to this blog.

Transform how your organization operates with Claude

Get the developer newsletter

Product updates, how-tos, community spotlights, and more. Delivered monthly to your inbox.

Please provide your email address if you'd like to receive our monthly developer newsletter. You can unsubscribe at any time.