Building agents: When to fold subagents into your main agent loop

When building agents in Claude Platform, using fewer subagents in favor of progressively disclosed context and tools can improve quality while reducing cost and latency. Here’s when and how to migrate.

  • Product Claude Platform
  • Author Diane Sarkis
  • Date October 22, 2026
  • Reading time 18 min
  • Share

If you’ve built an agent in Claude Platform that includes multiple subagents, see which may make sense to fold into the main agent loop using our migration kit. It runs a guided workflow to identify your patterns, evaluate alternatives, and verify the best approach. It includes a demo that you can try on a mock system before running on your agent.

Subagents – agents with their own context window, tools, and instructions, orchestrated by a coordinator – are a core component of agent design. They are effective at verification, parallel work, and modular permissioning. We use them in many of our own agents that we build using Claude Platform, for example our multi-agent research system.

However, recently the Applied AI team has found a pattern of enterprise agent deployments that have benefited from folding routers, planners, and domain subagents into the main agent loop. In our comparisons across several enterprise deployments, a single agent with skills frequently outperformed both the one-prompt-for-everything design and the subagent design on quality, and often at a lower cost and latency per task.

For example, one company found the dozen specialist subagents within its customer-facing agent made a consistent on-brand experience difficult to maintain and added latency that hurt the user experience.

We also often see proposed agent designs that follow a familiar progression: an intent classifier, a fixed multi-step reasoning pipeline, user-segment buckets, separate recommendation branches, and a multi-agent orchestrator on top.

In these cases feedback is often that most of this structure was doing work the model no longer needed done for it, and that one clear system prompt, 4-5 thin data tools, and firm output guardrails would cover most of the use case.

subagent design

To be clear, subagents still have their place, including at the research frontier. Use them when:

  • A single agent loop hits measurable performance degradation from context bloat, or
  • Multiple tasks need to be tackled in parallel with fresh context windows that can be discarded once the task is done, or
  • A single agent struggles to select appropriate tools or there are conflicting instructions in the system prompt.

But too often we see enterprises give each team or problem type its own subagent, with the agent architecture becoming a copy of their org chart (Conway’s law at work).

This post explains when to consider folding subagents into your main agent loop with best practices we’ve learned from building agents in large organizations.

Agent building failure modes for large organizations

Companies often want to build an agent that unites multiple products and capabilities into a single customer interface.

Typically, each capability is owned by a separate team, so companies start by letting each individual team build their own agent, then a central platform team builds an orchestrator on top. This can take on several structures including orchestrator-subagent or a single agent with specific agents exposed as MCP tools.

This looks like the simplest solution but introduces immediate complexity around:

  • Context management: You need to decide what context is exchanged between agents and often lose details in the back and forth.
  • Subagent sprawl: Every team ships its own subagent, so companies end up with hundreds of overlapping subagents with no enforced standards and no specific owner.
  • The Frankenprompt: Every team adds a sentence to the system prompt, resulting in conflicting rules and no consistent voice.
  • Unvetted, overly localized evals: Everyone adds their own evals that are overly optimized for their subtask. No one owns or maintains the whole set, and leadership makes decisions based on watered-down, overly localized scores.
  • Latency: Multi-agent architectural complexity adds latency. One customer that evaluated their multi-agent harness against a single agent loop saw a roughly 2x faster runtime with the latter.

Using an agent loop with progressive disclosure

The orchestrator-subagent design described above is a reasonable approach to coordinating specialists built across teams, but often a more effective approach can be progressively disclosing context via skills and progressively disclosing tools via tool search. In other words, the agent sees short descriptions of the skills and tools, which are fully loaded only when needed.

There are three reasons why this approach can make sense:

  • Shared context produces better answers: for longer-running agents, we want the context from several different tasks to sit in the main context window. An agent that has seen the result of each earlier step can connect them, which leads to richer outputs and better insights than a set of summaries handed back by subagents. It also means fewer context windows and fewer lossy handoffs.
  • Progressive disclosure prevents context bloat: this technique allows teams to build single agents that can accomplish a wide variety of tasks without requiring all of the context to be immediately loaded into one long system prompt. This removes the main reason teams previously split work across subagents. In fact, we reduced Claude Code’s system prompt for more advanced models by over 80% which included cuts related to progressively disclosing skills and tools.
  • Models are more capable: starting with Opus 4.5, models became capable of managing far more in a single loop than most teams expected. You cannot turn off thinking on Opus 5.5, and Fable 5.1, and recent models increasingly narrate their progress and check their work as they go, which makes some harness elements redundant. Each new model lets you move more of the decision-making out of the harness and into the model itself. A simpler loop is also easier to move to the next model; in migrations we have helped customers with, rigid multi-agent structures were often what stopped the new model from doing more of the work.

The single agent loop design requires discipline: a carefully managed system prompt, skill and tool descriptions that trigger at the right times, and deliberate handling of context windows, memory, and note-taking. This article goes deeper into migration and design considerations in subsequent sections.

One central team should own end-to-end quality and the system prompt, vetting every new tool and eval before it ships. Keeping that central team small helps iteration move quickly and lowers coordination cost across a large org.

If you go the multi-agent route, start with the simplest pattern (generator-verifier, orchestrator-subagent, or other) that could work. Decompose boundaries effectively by dividing by context: give each subagent a piece of work that needs little from the rest of the system and have it hand back a compact result (good candidates are independent research paths, separate components with clean interfaces, or black-box verification). When agents are split by problem type, they engage in a "telephone game," passing information back and forth with each handoff degrading fidelity.

subagents split by problem

How to fold subagents into the main agent loop

Many teams already have an orchestrator and a set of specialist agents in production. The following is the single loop design we'd suggest working toward:

  • One model and one context window running an open-ended tool loop, with limits (turn and cost budgets, write gates) set in the harness.
  • Each turn, the model emits a batch of tool calls. The harness runs them in parallel and returns raw results to the same model, which decides the next step: another batch, a question to the user, or an answer.
  • The loop stops when the model answers or hits a budget. A goal or verifier check can optionally run after the answer.
  • The model writes its plan in context on the first turn and revises it as results arrive. This is the main change from the orchestrator and specialist agents setup: the model that writes the plan is also the one carrying it out, so it can change the plan mid-turn.
  • Context still gets loaded, and is managed by the agent itself:
    • A code step that rewrites the plan from a catalog of rules is no longer needed, since the model decides each step.
    • Ordering and domain procedure move into skills.
    • Hard limits (validation, approval gates) and anything else that comes up mid-conversation (e.g. memory lookup) move into the tools.
    • Code can still be used to load anything cheap and almost always relevant (e.g. an entity resolution step), and to handle any mechanical parts (payload construction, stream parsing, resuming a clarification) inside tools the loop calls.

This single loop design also helps with the end state many teams are working toward (an agent that understands a user's high-level goals and acts on their behalf), since it keeps everything the agent has learned in one context.

The suggestions below are how a team could get from a multi-agent system to a single agent loop in stages, and how several teams can keep contributing to that agent along the way.

Task-completion evals

The first step is to create an eval set that can help you determine whether you should fold a subagent into the main agent loop. The eval structure we’ve seen work is one shared end-to-end set owned by a central team with smaller eval sets shipped with each skill by the team that owns it. Even a set of 10 golden examples is enough to start.

Grading the agent's final message against a rubric is a good starting point for tracking answer quality. While you still have an orchestrator, you should also track routing accuracy (did it pick the right subagent?). Once a subagent is folded in, check instead whether the agent loaded the right skill or called the right tool. Working toward task-completion evals over time is helpful as this matters most when comparing architectures.

This can be complex in environments where internal systems are difficult to replay and user engagement is difficult to simulate. One approach that has worked for us internally is to record timestamps on important events, so they can be replayed later to run as targeted evals.

Reducing subagents over time

Evolving toward a single agent loop involves folding the subagents into tools and skills. This can be done by merging domain subagents, calling them as tools, or replacing them with skills and tools.

folding in subagents

Combining domain agents

Build a small end-to-end eval before the first merge. Then fold in by shared context starting with subagents that have the most use.

Merge specialists that chain on each other's output, touch the same data, or are often called together. For example, if a significant share of production traffic is one specialist followed by a second, that is a tightly coupled pair, which makes it a candidate to merge into one domain agent.

Subagents called as tools

When one of the three conditions above applies and you keep a subagent, it can be effective to have the main agent call subagents as tools so it can continue holding the conversation with the user.

We’d only recommend a full handoff, where the subagent takes over the conversation, when it needs to talk to the user directly. Everything else can be a skill plus tools in the main loop.

This will allow you to define a shared response schema for subagents, verify the conclusion against real data with the main agent, and trim the input to any final synthesis step. This is a good first step, as you don’t need to rewrite the subagents. It also gives you a baseline on the task-completion eval before deciding to fold any subagents into the main agent.

However, some failure modes will remain:

  • Each specialist has its own prompt, context, owner team, and evals
  • Each call still hands back a lossy summary
  • Every call is a nested model loop that adds latency

Folding subagents into the main agent via skills and tools

Fold subagents into the main agent one at a time by turning each one’s prompts into skills and API calls into MCP tools. Compare eval performance with and without the subagent. Then decide which to keep.

When you compare, don’t just examine the final score, take a look at which tasks flipped. When we tested this on a sample support agent, folding one subagent into another lowered latency, but also broke a process that had been passing. The main agent was holding the order lookup tool and answering on its own, without asking the shipping specialist for the delivery date.

Before each change, make sure your eval has a task for every chain of agents that runs together in production and for every rule the agent must not break, and run each task more than once, since a break like this one only showed up in one run out of two.

How several teams can contribute to a single agent

Domain reasoning can be retrieved from knowledge bases, skills, and MCP tools. Individual teams can shift their ownership from agents to skills and tools, with one small central team keeping ownership of the system prompt and end-to-end quality. This involves vetting new skills, tools, and evals before they ship.

MCP tools

Tools are the right fit when the agent needs to take an action, read live data from a system, or return a result in a fixed shape. You can also use tools as a way to keep calling subagents while you migrate. We recommend tools grouped by user intent (not one tool per API) because once you exceed 30-50 tool definitions in the system prompt, tool choice tends to degrade.

Use tool search with deferred loading, limit hard preconditions, and move any needed ones into the tools. For example, if Y needs X's output, Y's tool checks for it and returns an instruction the model can act on. Per-user permissions work the same way. Each tool checks what the calling user may see or do and returns a plain refusal the model can read, so one loop can serve users with different access without a separate agent per permission level.

Skills

Skills are the right fit when the agent needs to know how a team does work, like the steps, rules, and judgment calls a specialist subagent's prompt used to hold.

Our approach to growing skill libraries is to give the maintenance work back to the people writing the skills. Claude can do the heavy lifting with skills that can build, test, and prune other skills.

To prevent skill sprawl, you can have DRIs per team own their skills and make sure they are well crafted, distinct, and shipped with appropriate evals.

  • /skill-creator allows you to author new skills that start well-formed, and audit existing ones to trim, deduplicate, and restructure them.
  • /skill-doctor allows you to see what each skill in your library costs and how often it’s actually used, and delete dead weight.

Knowledge bases

Knowledge bases are the right fit for reference material the agent only needs some of the time. Facts and reference material (policies, metric definitions, product specs) can sit behind a search or lookup tool the model calls, or ship as reference files inside a skill. Avoid having code retrieve and paste this context into prompts.

Tools to accelerate this work

We recently released a set of Claude API skills that can help with most of the work mentioned above. Our migration kit chains these skills together in one guided workflow for assessing and moving multi-agent systems to a single agent loop. It includes a demo you can try before running it on the real thing:

  • /claude-api build-eval: can help create a first end-to-end set owned by the central team or small evals each team ships with its skill
  • /claude-api prompt-audit: can flag instructions written for older models in your prompts, skills, and tool descriptions and propose fixes as a diff. This can be run on your system prompts to find any rules that were added for an earlier model and are now making the agent slower or more rigid. Each team's DRI can also run it on their own skills and tool descriptions.
  • /claude-api hillclimb: can iteratively improve an app against an existing eval. This can be used for the "folded in vs kept" comparison (after folding one subagent into a skill plus tools, let it iterate on the skill and tool descriptions and see if the folded version matches or beats the subagent), as well as your system prompt.
  • /claude-api cost-optimize: profiles where your calls go and proposes savings from options such as prompt caching, trimming unneeded input and output tokens, effort, and model choice, one change at a time. This can help bring cost and latency down on a given design.

As models evolve, our understanding of how to best use them and guidance around best practice evolve as well. That makes any one architecture less important than the principle behind it: measure, change one thing at a time, and keep what holds up.

This is one of those cases. As models get more capable and agents get longer running, more of your subagents can be skills and tools. You don’t have to make that move in one step, though. Build a small end-to-end eval, fold in one subagent, and keep it as a subagent only if the folded version scores worse, then rinse and repeat.

Transform how your organization operates with Claude

Get the developer newsletter

Product updates, how-tos, community spotlights, and more. Delivered monthly to your inbox.

Please provide your email address if you'd like to receive our monthly developer newsletter. You can unsubscribe at any time.