Building agents with Agent Skills: Equipping agents for specialized work

Skills package domain expertise in files agents can access and apply—turning general-purpose agents into knowledgeable specialists for real work.

  • Product Claude Code
  • Date January 22, 2026
  • Reading time 15 min
  • Share

Agent Skills are organized folders of instructions, scripts, and resources, built around a SKILL.md file, that agents discover and load on demand to do specialized work.

A lot has changed since late 2024. MCP became the standard for agent connectivity with rapid adoption from industry leaders and the developer community. Claude Code launched as a general-purpose coding agent. And we launched the Claude Agent SDK, which now provides a production-ready agent out of the box.

But as we've built and deployed these agents, we keep running into the same gap: agents have intelligence and capabilities, but not always the expertise to effectively tackle real work. This led us to create Agent Skills. Skills are organized collections of files that package domain expertise - workflows, best practices, scripts - in a format agents can access and apply. They turn a capable generalist into a knowledgeable specialist.

In this post, we'll explain why we stopped building specialized agents and started building skills instead, and how this shift is changing how we think about extending agent capabilities.

The new paradigm: code is all you need

Code has become a general-purpose interface for agents, so instead of building a separate agent for every domain, we now build general agents that work through code.

We used to think agents in different domains would look very different. A coding agent, a research agent, one for finance, one for marketing—each seemed to need its own tools and scaffolding. The industry initially embraced this model of domain-specific agents. But as models improved in intelligence and agent capabilities progressed, we converged on a different approach.

We came to see code less as just a use case and more as an interface for agents to do almost any digital work. Claude Code is a coding agent, but also a general-purpose agent that happens to work through code.

Consider working with Claude Code to generate a financial report. It can call APIs for research, store data in the filesystem, analyze it with Python, and synthesize insights. All of that happens through code. The scaffolding becomes as simple as bash and a filesystem.

But general capability isn't the same as expertise. When we started using Claude Code for real work, a gap emerged.

The missing piece: domain expertise

General-purpose agents are missing domain expertise: they reason well through new problems, but they can lack the accumulated, organization-specific knowledge a seasoned professional brings to real work.

Ask yourself, who would you want filing your taxes: a math genius figuring it out from first principles, or an experienced tax professional who's filed thousands of returns? Most people would choose the tax professional. Not because they're smarter, but because they have the right expertise.

Agents today are like that math genius: brilliant at reasoning through novel situations, but often lacking the accumulated expertise of a seasoned professional. They can do amazing things with proper guidance. However, they're often missing important context, can't easily absorb your organization's expertise, and don't automatically learn from repeated tasks.

Skills bridge this gap by packaging domain expertise in a format that agents can progressively access and apply.

What are Agent Skills?

Agent Skills are folders that package domain expertise and procedural knowledge (instructions, scripts, and reference files) in a format any compatible agent can discover and load when a task calls for it.

brand-style-guidelines/
├── SKILL.md
├── docs.md
├── slide-decks.md
└── apply_template.py

The simplicity of skills is deliberate. Files are a universal primitive that works with what you already have. You can version them with Git, store them in Google Drive, and share them with your team. This simplicity also means skill creation isn't limited to engineers. Product managers, analysts, and domain experts are already building skills to codify their workflows.

For the full reference, see the Agent Skills documentation.

What is a SKILL.md file?

A SKILL.md file is the one required file in every skill: YAML frontmatter with a name and description, followed by Markdown instructions the agent follows.

The frontmatter has two required fields, name and description:

  • Name: Maximum 64 characters, using lowercase letters, numbers, and hyphens only. It can't contain XML tags or the reserved words "Anthropic" or "Claude."
  • Description: Non-empty, with a maximum of 1,024 characters and no XML tags. It must say what the skill does and when to use it, because the agent matches requests against it.

The next section shows a minimal frontmatter example.

Beyond SKILL.md, the open specification defines three optional folders: scripts/ for executable code, references/ for documentation the agent loads on demand, and assets/ for templates and other resources. For the complete format, see the Agent Skills specification.

How do Agent Skills work? Progressive disclosure

Skills can contain extensive information. To protect the context window and make skills composable, they use progressive disclosure: at runtime, only the metadata (name and description from the YAML frontmatter) is shown to the model.

---
name: brand-style-guidelines
description: Anthropic's official brand colors and typography…
---

If Claude determines a skill is needed, it reads the full SKILL.md file. For additional detail, skills can include a references/ directory with supporting documentation loaded only on demand.

This three-tier approach means you can equip an agent with hundreds of skills without overwhelming its context window:

LevelWhen it loadsApproximate token costWhat it contains
MetadataAt startupAbout 100 tokens per skillName and description
InstructionsWhen the skill is triggeredUnder 5k tokensThe SKILL.md body
Resources and codeAs neededNone until accessed; scripts return only their outputReference files, scripts, templates

Skills can include scripts as tools

Traditional tools have problems: some have poorly written instructions, the model can't always modify or extend them, and they often bloat the context window. Code, on the other hand, is self-documenting, modifiable, and doesn't need to be in context at all times.

Here's a real example: we kept seeing Claude write the same script to apply Anthropic styling to slides. So we asked Claude to save it as a tool for itself:

# anthropic/brand_styling/apply_template.py
import sys
from pptx import Presentation

if len(sys.argv) != 2:
    print("USAGE: apply_template.py <pptx>")
    sys.exit(1)

prs = Presentation(sys.argv[1])
for slide in prs.slides:
    ...

The corresponding documentation in slide-decks.md simply references this script:

## Anthropic Slide Decks
- Intro/outro slides
  - background color: `#141413`
  - foreground color: oat
- Section slides:
  - background color: `#da7857`
  - foreground color: `#141413`

Use the `./apply_template.py` script to update a pptx file in-place.

Agent Skills vs. MCP: what's the difference?

Agent Skills and MCP solve different problems: MCP servers connect an agent to external tools and data, while skills give it the procedural knowledge to use those connections well.

Skills and MCP servers work together naturally. A competitive analysis skill might coordinate web search, internal databases via MCP, Slack message history, and Notion pages to synthesize a comprehensive report.

OptionWhat it providesWhen it loadsContext costTrade-off
Agent SkillsProcedural knowledge and scriptsOn demandAbout 100 tokens per skill until triggeredDepends on a well-written description to trigger
MCP serversConnections to external tools and dataWhen the agent calls themVariesProvide access, not know-how
PromptsConversation-level instructions for one-off tasksEvery conversation they're included inAlways in contextThe same guidance gets repeated across conversations
Traditional toolsFixed functionsAlways availableDescriptions in contextThe model can't always modify or extend them

The skills ecosystem

The skills ecosystem has emerged quickly, and so far we've seen three major types of skills being built:

Foundational skills

These provide core capabilities everyone needs: working with documents, spreadsheets, presentations, etc. They encode best practices for document generation and manipulation. You can see what this looks like in practice by exploring the foundational skills in our public repository.

Partner skills

As skills standardize how agents interact with specialized capabilities, companies are building skills to make their services agent-accessible. K-Dense, Browserbase, Notion, and many others are creating skills that integrate their services directly, extending Claude's capabilities in specific domains while maintaining the simplicity of the skills format.

Enterprise skills

Organizations build proprietary skills encoding their internal processes and domain expertise. Skills help capture the specific workflows, compliance requirements, and institutional knowledge that make an agent useful for enterprise work.

As skills adoption grows, three trends stand out: skills are getting more complex, they work alongside MCP, and non-developers are building them. These trends shape how we think about skill design and the tooling we're building to support skill developers.

Increasing complexity

Early skills were simple documentation references. Now we're seeing sophisticated multi-step workflows that coordinate data retrieval, complex calculations, and formatted output across multiple tools.

  • Simple: "Status report writer" (~100 lines) - Templates and formatting
  • Intermediate: "Financial model builder" (~800 lines) - Data retrieval, Excel modeling with Python
  • Complex: "RNA sequencing pipeline" (2,500+ lines) - Coordinates HISAT2, StringTie, DESeq2 analysis

Non-developer adoption

Skill creation is expanding beyond engineers to product managers, analysts, and domain experts across disciplines. They can create and test their first skill in under 30 minutes using the skill-creator tool, which guides them through the process interactively. We're working to make skill creation even more accessible, with improved tooling and templates that let anyone capture and share expertise.

The complete architecture

Putting it all together, the emerging agent architecture looks like a combination of:

  1. Agent loop: The core reasoning system that decides what to do next
  2. Agent runtime: Execution environment (code, filesystem)
  3. MCP servers: Connections to external tools and data sources
  4. Skills library: Domain expertise and procedural knowledge

Each layer has a clear purpose: the loop reasons, the runtime executes, MCP connects, and skills guide. This separation makes the system comprehensible and allows each piece to evolve independently.

Consider what happens when you add a single skill to this architecture. The frontend design skill transforms Claude's frontend capabilities instantly. It provides specialized guidance on typography, color theory, and animation, activating only when building web interfaces. Progressive disclosure means it loads only when relevant. Adding new capabilities is straightforward.

Deploying skills to new verticals

This emerging pattern of general agents equipped with MCP servers and skills is already helping us deploy Claude to new verticals.

Financial Services

Just after launching skills, we enhanced Claude for the financial services sector with skills that make Claude more useful for finance professionals:

  • DCF model builder: Constructs discounted cash flow models with proper WACC calculations and sensitivity analysis
  • Comparable company analysis: Generates comps tables with relevant multiples and benchmarking
  • Earnings analysis: Processes quarterly results and creates investment update reports
  • Initiation coverage: Builds comprehensive research reports with financial models
  • Due diligence: Structures M&A analysis with standardized frameworks
  • Pitch materials: Creates client presentations following industry standards

Healthcare & Life Sciences

We've also enhanced our healthcare and life sciences offerings with skills that make Claude more useful for researchers, clinicians, and healthcare developers:

  • Bioinformatics bundles: Skills for scVI-tools and Nextflow deployments, essential for managing genomic pipelines and single-cell RNA sequencing
  • Clinical trial protocol generation: Accelerates protocol development for clinical research
  • Scientific problem selection: Helps researchers identify and frame impactful research questions
  • FHIR development: Helps developers write more accurate code for health data interoperability, connecting healthcare systems faster with fewer errors
  • Prior authorization review: Cuts administrative burden and accelerates patient access to needed care by cross-referencing coverage requirements, clinical guidelines, and patient records

Where can you use Agent Skills?

You can use Agent Skills in Claude and in any agent product that supports the open standard. More than 70 agent platforms have integrated it.

In Claude, skills are available in claude.ai, Claude Code, the Claude API, and Claude Managed Agents.

We published Agent Skills as an open standard in December 2025, and on October 22, 2026, we donated it to the Agentic AI Foundation under the Linux Foundation, where MCP also sits. Like MCP, we believe skills should be portable across tools and platforms. The same skill should work whether you're using Claude or other AI platforms. As of September 2026, 1 million skills have been published and nearly 280 million installed.

When someone starts using an AI agent for the first time, it should already know what you and your team care about because skills capture and transfer that expertise. As this ecosystem grows, a skill built by someone else in the community can make your agent more useful, reliable, and capable - regardless of which AI platform they're using.

How to create an Agent Skill

To create an Agent Skill, write a SKILL.md file with a name, a description of what the skill does and when to use it, and step-by-step instructions, then add any scripts or reference files and install the folder where your agent can find it.

  1. Identify a task you repeat.
  2. Write SKILL.md, following the field rules in "What is a SKILL.md file?" above.
  3. Add scripts and reference files that the instructions point to.
  4. Install it. In Claude Code, place the folder in ~/.claude/skills/ (personal) or .claude/skills/ (project); see Use Skills in Claude Code. In claude.ai, upload it as a zip; see how to create custom skills in claude.ai. On the API, upload it through the Skills API.
  5. Test it on real tasks, and refine the description if it doesn't trigger.

The skill-creator skill in our public repository can guide you through these steps, and Skill authoring best practices covers what makes a skill work well.

Getting started

To get started with Agent Skills, pick the surface you build on (claude.ai, the Claude API, or Claude Code) and start from the resources below.

We're converging on an architecture for general agents, and skills provide a paradigm for shipping and sharing new capabilities. The real value emerges from the collective knowledge base we build together: capturing expertise, transferring it across teams, and making every agent more capable than the last.

Resources:

Acknowledgments:

Barry Zhang, Mahesh Murag, Keith Lazuka, Ryan Whitehead

Transform how your organization operates with Claude

Get the developer newsletter

Product updates, how-tos, community spotlights, and more. Delivered monthly to your inbox.

Please provide your email address if you'd like to receive our monthly developer newsletter. By submitting, you acknowledge the Anthropic Privacy Policy(opens in new tab) and can unsubscribe at any time.