Building agents with the Claude Agent SDK

The Claude Agent SDK is a collection of tools that helps developers build powerful agents on top of Claude Code. In this article, we walk through how to get started and share our best practices.

‍

  • ProductClaude Code, Claude Platform
  • DateSeptember 29, 2025
  • Reading time14 min
  • Share

Last year, we shared lessons in building effective agents alongside our customers. Since then, we've released Claude Code, an agentic coding solution that we originally built to support developer productivity at Anthropic.

Over the past several months, Claude Code has become far more than a coding tool. At Anthropic, we’ve been using it for deep research, video creation, and note-taking, among countless other non-coding applications. In fact, it has begun to power almost all of our major agent loops.

In other words, the agent harness that powers Claude Code (the Claude Code SDK) can power many other types of agents, too. To reflect this broader vision, we're renaming the Claude Code SDK to the Claude Agent SDK.

In this post, we'll highlight why we built the Claude Agent SDK, how to build your own agents with it, and share the best practices that have emerged from our team’s own deployments.

Giving Claude a computer

The key design principle behind Claude Code is that Claude needs the same tools that programmers use every day. It needs to be able to find appropriate files in a codebase, write and edit files, lint the code, run it, debug, edit, and sometimes take these actions iteratively until the code succeeds.

We found that by giving Claude access to the user’s computer (via the terminal), it had what it needed to write code like programmers do.

But this has also made Claude in Claude Code effective at non-coding tasks. By giving it tools to run bash commands, edit files, create files and search files, Claude can read CSV files, search the web, build visualizations, interpret metrics, and do all sorts of other digital work – in short, create general-purpose agents with a computer. The key design principle behind the Claude Agent SDK is to give your agents a computer, allowing them to work like humans do.

Creating new types of agents

We believe giving Claude a computer unlocks the ability to build agents that are more effective than before. For example, with our SDK, developers can build:

  • Finance agents: Build agents that can understand your portfolio and goals, as well as help you evaluate investments by accessing external APIs, storing data and running code to make calculations.
  • Personal assistant agents. Build agents that can help you book travel and manage your calendar, as well as schedule appointments, put together briefs, and more by connecting to your internal data sources and tracking context across applications.
  • Customer support agents: Build agents that can handle high ambiguity user requests, like customer service tickets, by collecting and reviewing user data, connecting to external APIs, messaging users back and escalating to humans when needed.
  • Deep research agents: Build agents that can conduct comprehensive research across large document collections by searching through file systems, analyzing and synthesizing information from multiple sources, cross-referencing data across files, and generating detailed reports.

And much more. At its core, the SDK gives you the primitives to build agents for whatever workflow you're trying to automate.

Building your agent loop

In Claude Code, Claude often operates in a specific feedback loop: gather context -> take action -> verify work -> repeat.

Agent feedback loop
Agents often operate in a specific feedback loop: gather context -> take action -> verify work -> repeat.

This offers a useful way to think about other agents, and the capabilities they should be given. To illustrate this, we’ll walk through the example of how we might build an email agent in the Claude Agent SDK.

Gather context

When developing an agent, you want to give it more than just a prompt: it needs to be able to fetch and update its own context. Here’s how features in the SDK can help.

Agentic search and the file system

The file system represents information that could be pulled into the model's context.

When Claude encounters large files, like logs or user-uploaded files, it will decide which way to load these into its context by using bash scripts like grep and tail. In essence, the folder and file structure of an agent becomes a form of context engineering.

Our email agent might store previous conversations in a folder called ‘Conversations’. This would allow it to search these for its context when asked about them.

Semantic search

Semantic search is usually faster than agentic search, but less accurate, more difficult to maintain, and less transparent. It involves ‘chunking’ the relevant context, embedding these chunks as vectors, and then searching for concepts by querying those vectors. Given its limitations, we suggest starting with agentic search, and only adding semantic search if you need faster results or more variations.

Subagents

Claude Agent SDK supports subagents by default. Subagents are useful for two main reasons. First, they enable parallelization: you can spin up multiple subagents to work on different tasks simultaneously. Second, they help manage context: subagents use their own isolated context windows, and only send relevant information back to the orchestrator, rather than their full context. This makes them ideal for tasks that require sifting through large amounts of information where most of it won't be useful.

When designing our email agent, we might give it a 'search subagent' capability. The email agent could then spin off multiple search subagents in parallel—each running different queries against your email history—and have them return only the relevant excerpts rather than full email threads.

Compaction

When agents are running for long periods of time, context maintenance becomes critical. The Claude Agent SDK’s compact feature automatically summarizes previous messages when the context limit approaches, so your agent won’t run out of context. This is built on Claude Code’s compact slash command.

Take action

Once you’ve gathered context, you’ll want to give your agent flexible ways of taking action.

Tools

Tools are the primary building blocks of execution for your agent. Tools are prominent in Claude's context window, making them the primary actions Claude will consider when deciding how to complete a task. This means you should be conscious about how you design your tools to maximize context efficiency. You can see more best practices in our blog post, Writing effective tools for agents – with agents .

As such, your tools should be primary actions you want your agent to take. Learn how to make custom tools in the Claude Agent SDK.

For our email agent, we might define tools like “fetchInbox” or “searchEmails” as the agent’s primary, most frequent actions.

Bash & scripts

Bash is useful as a general-purpose tool to allow the agent to do flexible work using a computer.

In our email agent, the user might have important information stored in their attachments. Claude could write code to download the PDF, convert it to text, and search across it to find useful information by calling, as depicted below:

Code generation

The Claude Agent SDK excels at code generation—and for good reason. Code is precise, composable, and infinitely reusable, making it an ideal output for agents that need to perform complex operations reliably.

When building agents, consider: which tasks would benefit from being expressed as code? Often, the answer unlocks significant capabilities.

For example, our recent launch of file creation in Claude.AI relies entirely on code generation. Claude writes Python scripts to create Excel spreadsheets, PowerPoint presentations, and Word documents, ensuring consistent formatting and complex functionality that would be difficult to achieve any other way.

In our email agent, we might want to allow users to create rules for inbound emails. To achieve this, we could write code to run on that event:

MCPs

The Model Context Protocol (MCP) provides standardized integrations to external services, handling authentication and API calls automatically. This means you can connect your agent to tools like Slack, GitHub, Google Drive, or Asana without writing custom integration code or managing OAuth flows yourself.

For our email agent, we might want to search Slack messages to understand team context, or check Asana tasks to see if someone has already been assigned to handle a customer request. With MCP servers, these integrations work out of the box—your agent can simply call tools like search_slack_messages or get_asana_tasks and the MCP handles the rest.

The growing MCP ecosystem means you can quickly add new capabilities to your agents as pre-built integrations become available, letting you focus on agent behavior.

Verify your work

The Claude Agent SDK finishes the agentic loop by evaluating its work. Agents that can check and improve their own output are fundamentally more reliable—they catch mistakes before they compound, self-correct when they drift, and get better as they iterate.

The key is giving Claude concrete ways to evaluate its work. Here are three approaches we've found effective:

Defining rules

The best form of feedback is providing clearly defined rules for an output, then explaining which rules failed and why.

Code linting is an excellent form of rules-based feedback. The more in-depth in feedback the better. For instance, it is usually better to generate TypeScript and lint it than it is to generate pure JavaScript because it provides you with multiple additional layers of feedback.

When generating an email, you may want Claude to check that the email address is valid (if not, throw an error) and that the user has sent an email to them before (if so, throw a warning).

Visual feedback

When using an agent to complete visual tasks, like UI generation or testing, visual feedback (in the form of screenshots or renders) can be helpful. For example, if sending an email with HTML formatting, you could screenshot the generated email and provide it back to the model for visual verification and iterative refinement. The model would then check whether the visual output matches what was requested.

For instance:

  • Layout - Are elements positioned correctly? Is spacing appropriate?
  • Styling - Do colors, fonts, and formatting appear as intended?
  • Content hierarchy - Is information presented in the right order with proper emphasis?
  • Responsiveness - Does it look broken or cramped? (though a single screenshot has limited viewport info)

Using an MCP server like Playwright, you can automate this visual feedback loop—taking screenshots of rendered HTML, capturing different viewport sizes, and even testing interactive elements—all within your agent's workflow.

Claude provides visual feedback on the body of an email generated by an agent.
Visual feedback from a large-language model (LLM) can provide helpful guidance to your agent.

LLM as a judge

You can also have another language model “judge" the output of your agent based on fuzzy rules. This is generally not a very robust method, and can have heavy latency tradeoffs, but for applications where any boost in performance is worth the cost, it can be helpful.

Our email agent might have a separate subagent judge the tone of its drafts, to see if they fit well with the user’s previous messages.

Testing and improving your agent

After you’ve gone through the agent loop a few times, we recommend testing your agent, and ensuring that it’s well-equipped for its tasks. The best way to improve an agent is to look carefully at its output, especially the cases where it fails, and to put yourself in its shoes: does it have the right tools for the job?

Here are some other questions to ask as you’re evaluating whether or not your agent is well-equipped to do its job:

  • If your agent misunderstands the task, it might be missing key information. Can you alter the structure of your search APIs to make it easier to find what it needs to know?
  • If your agent fails at a task repeatedly, can you add a formal rule in your tool calls to identify and fix the failure?
  • If your agent can’t fix its errors, can you give it more useful or creative tools to approach the problem differently?
  • If your agent’s performance varies as you add features, build a representative test set for programmatic evaluations (or evals) based on customer usage.

Getting started

The Claude Agent SDK makes it easier to build autonomous agents by giving Claude access to a computer where it can write files, run commands, and iterate on its work.

With the agent loop in mind (gathering context, taking action, and your verifying work), you can build reliable agents that are easy to deploy and iterate on.

You can get started with the Claude Agent SDK today. For developers who are already building on the SDK, we recommend migrating to the latest version by following this guide.

Acknowledgements

Written by Thariq Shihipar with notes and editing from Molly Vorwerck, Suzanne Wang, Alex Isken, Cat Wu, Keir Bradwell, Alexander Bricken & Ashwin Bhat.

Transform how your organization operates with Claude

Get the developer newsletter

Product updates, how-tos, community spotlights, and more. Delivered monthly to your inbox.

Please provide your email address if you'd like to receive our monthly developer newsletter. You can unsubscribe at any time.