Building AI agents for financial services

Financial institutions are deploying autonomous AI systems to improve operations while navigating regulatory complexity and risk. Here's how.

‍

  • ProductClaude Platform
  • DateOctober 30, 2025
  • Reading time16 min
  • Share
Guide: Building AI agents for financial services
Guide: Building AI agents for financial services

Learn how teams at NBIM, Brex, and more build reliable AI agents with Claude on AWS Bedrock.

Read more

In financial services, AI agents are moving beyond pilot programs to deliver concrete business value.

In banking, wealth management, and insurance, autonomous AI agents are transforming how customers understand spending patterns and find savings opportunities. Among other use cases, these tools spot potential overdraft fees, suggest better savings strategies, and guide financial decisions.

For instance, McKinsey research shows that financial institutions adopting AI agent workflows in fraud detection could generate two hundred to two thousand percent productivity gains, while Norges Bank Investment Management (NBIM) employees save hundreds of cumulative hours per week on analytical and operational tasks using Claude.

For most organizations, the real challenge isn't adopting AI agents. It's building systems that navigate complex regulations, manage real-time risk, and protect customer assets while improving business outcomes.

Moving beyond analysis: how agents change the game

Agents represent a fundamental shift in enterprise AI, replacing generative AI tools that depend upon constant human input and oversight with autonomous systems that handle long-running, context-heavy tasks with minimal – if any – intervention.

This evolution is especially welcome in financial services, where data often lives in fragmented systems that don't talk to each other, making it harder to see the complete picture of a customer's financial health. Agentic systems can understand financial context, ingest information from multiple unrelated sources, process multiple kinds of data (transaction records, market data, regulatory documents), and apply all of these capabilities to taking meaningful actions within your customer’s existing financial workflows.

What does this look like in practice? Instead of an analyst manually pulling data from five different systems, reviewing it, and then updating a risk assessment, an agent can monitor transaction patterns across those systems, recognize concerning trends, draft updated risk recommendations based on current regulations, and route them to the right analyst for approval. The agent handles the coordination and analysis, while the analyst makes the final decision.

This shift from traditional AI to AI agents is particularly significant for financial services because it tackles the process completion problem. Financial workflows don't just need information, they need actions taken across multiple systems to actually complete transactions and maintain compliance. Agents can bridge those gaps.

Real-world results from AI agents in finance

AI-powered financial agents are already delivering real-world results in areas such as customer service, fraud detection, and workforce empowerment.

Transforming customer interactions

Customer service operations are a natural starting point because this area has already proven successful. Financial institutions implementing AI-powered customer service are seeing measurable improvements:

  • Multilingual virtual assistants now handle hundreds of millions of interactions annually, serving millions of users across different language groups.
  • Customer service agents automate routine tasks like balance inquiries and card replacements, reducing wait times while delivering 24/7 responses and suggesting relevant products, turning support interactions into opportunities to actually help people manage their finances.

Intuit TurboTax, for example, built an AI financial assistant powered by Claude that generates clear and accurate tax explanations for millions of customers. The agentic implementation was so successful that the AI-powered experiences achieved higher customer ratings compared to non-Claude experiences in the previous tax season.

Combating fraud and financial crime

In fraud detection and cybercrime prevention, AI agents excel at spotting patterns that may slip past human analysts due to sheer volume. When you consider that financial institutions currently catch only about 2% of global financial crime, you can see why this matters.

AI agents monitor millions of transactions in real-time, working around the clock without the fatigue or cognitive limitations that affect human teams. McKinsey found that a single team member can effectively supervise more than 20 AI agents in financial crime-detection workflows.

For Brex, a modern financial platform, Claude powers their AI anomaly detection, reviewing 100% of transactions and providing critical aircover for financial professionals by proactively grouping related expenses, flagging policy concerns, and providing explanations with recommended actions.

Amplifying team capabilities

AI agents deliver tangible benefits right where your teams need them most. When implemented thoughtfully, these tools don't replace your workforce but rather amplify what they can accomplish and let them focus on the high-value work that requires their knowledge and expertise. Here's how financial services organizations like Block and Campfire are doing this:

  • Design teams turn ideas into working prototypes without coding barriers
  • Operations teams automate case ticket closure
  • Accounting teams query financial data through natural language, perform flux analyses, and access audit support

Unique challenges in financial services

Banks and financial institutions face unique challenges that make AI agent implementation more complex than typical enterprise deployments. When every decision potentially impacts customer finances, regulatory compliance, and institutional risk, the stakes are at a different level altogether.

The combination of complex financial contexts, regulatory requirements, and direct impact on customer outcomes creates an implementation environment where thoroughness trumps speed. These are some of the challenges you can expect to encounter.

Integrating with legacy infrastructure

Financial institutions typically run on decades-old core banking systems that weren't designed for real-time AI integration. Your loan origination system, trading platforms, and compliance databases often use different protocols, data formats, and security models.

Legacy system integration often shows up in:

  • Core banking platform incompatibilities across vendors
  • Departmental data silos requiring cross-system orchestration
  • Legacy mainframe integration challenges
  • Real-time synchronization needs for time-sensitive trading decisions

When tackling these challenges, teams need to make practical decisions about integration approaches. The first consideration involves connectivity: does the AI agent have direct integration capabilities with the necessary systems? If not, teams face two practical options: building custom connectors (typically through APIs or MCP approaches) or implementing middleware systems to bridge these communication gaps.

For early agentic solutions, look to integrate with modern platforms with APIs and standard protocols. If you decide you need to connect to legacy systems, you'll need to develop middleware that can translate between these systems while maintaining transaction integrity and audit trails.

Navigating regulatory complexity

A single transaction might trigger compliance requirements from multiple regulators, including SEC, FDIC, state banking authorities, and international bodies for cross-border payments. AI agents must understand not just what actions to take, but which regulatory frameworks apply to each decision and how to document actions for different audit requirements.

Some regulatory considerations that need to be part of your agent architecture include:

  • SOC 2 and PCI DSS compliance for AI data processing workflows
  • Evidence-based validation of risk assessment accuracy
  • Documentation requirements for AI decision audit trails

Ensure you build observability and traceability into the agentic solutions from day one. You'll want it simply from a troubleshooting perspective, but you'll definitely need it from a regulatory one.

Managing real-time risk

Unlike other industries where decisions can be reviewed later, financial agents often make choices that immediately impact customer accounts, market positions, or regulatory standing. This demands fail-safe architectures where agents can act quickly but always within predefined risk parameters that protect both customers and the institution.

Implementation requires:

  • Transparent reasoning that financial professionals can validate and explain to clients
  • Clear escalation pathways for complex or ambiguous financial situations
  • Override capabilities allowing advisors to reject AI recommendations when client circumstances warrant
  • Fail-safe defaults that prioritize customer protection over operational efficiency

Identify which actions will require human-in-the-loop authorization, either from a risk or regulatory perspective. For high-risk actions, consider how the system, agentic or otherwise, can fail in a known safe state.

Practical deployment strategies

AI agents are already transforming financial operations for some companies. There are abundant examples of agents currently in production and delivering measurable impact on fraud detection, customer satisfaction, and operational efficiency. So, how do you build and deploy agents that address your specific operational challenges, while making sure they meet regulatory requirements and risk management standards?

Finding your starting point

The best agent initiatives begin by targeting the things that everyone already agrees need fixing. Clear metrics make all the difference here, because they show whether the solution actually works and help build momentum for wider adoption.

Choose high-impact, low-risk targets

Target opportunities for adding agents within your organization to areas where the stakes are manageable, but the potential impact is meaningful.

Look for processes where human oversight already exists or where consequences of imperfect automation remain minimal: these are perfect for early adoption without introducing excessive organizational risk. Customer service triage, internal knowledge retrieval, and routine data validation are natural entry points where AI agents can immediately reduce workloads while humans remain in the verification loop.

Beyond immediate productivity gains, these initial agent deployments are extremely valuable learning experiences. Each low-risk implementation helps your teams develop practical understanding of agent capabilities, limitation patterns, and integration requirements without the pressure of mission-critical deadlines. Your technical staff learns to fine-tune prompts and monitoring systems in environments where mistakes are learning opportunities rather than costly errors.

Start simple, learn fast

Start with agents that handle one straightforward task, like flagging unusual transaction patterns, monitoring compliance deadlines, or automating document classification.

You'll get tangible operational improvements while keeping human judgment firmly in the loop while building the organizational muscle memory needed for more ambitious agent applications. When you eventually tackle higher-risk use cases, you'll have technical capabilities and confidence built through experience rather than theoretical assumptions about how agents might perform in your specific environment.

Scaling across the organization

Success with initial implementations opens the door to enterprise-wide capabilities. The key is moving from point solutions to shared infrastructure that serves multiple departments.

Building reusable foundations

Your organization will get better results when you build foundational AI agent capabilities that serve multiple departments rather than deploying one-off solutions for individual problems.

For example, you might implement a document processing capability that could be used across your organization. The same AI system that automates bank reconciliations and invoice processing can help compliance teams analyze regulatory documents and support various departments with financial data extraction. Each department contributes use cases that strengthen the core capability while benefiting from improvements driven by other teams.

Earning trust with stakeholders

Agents interact with both your workforce and your customers, and each group will respond differently to AI-assisted processes. Trust-building matters as much as technical deployment.

For customers, transparency matters. Make it clear when they're interacting with an AI agent versus a human, explain what the agent can and cannot do, and provide straightforward pathways to human specialists when needed. This clarity builds confidence and encourages broader adoption of AI-assisted services.

Internal adoption follows similar principles. Your organization already has change management processes for new systems. Apply them here. Staff need to understand how agents work, when to trust their recommendations, and how to escalate concerns.

Frame the conversation around enhancement rather than replacement. For example, Block's internal AI agent reached 4,000 active users out of 10,000 employees across 15 different job profiles (sales, design, product, customer success, and operations). Adoption doubled in one month, with user engagement increasing 40-50% weekly as employees found new ways to use it.

The most successful implementations emphasize how AI enhances human capabilities rather than replacing them.

Advancing to complex use cases

At this stage, your organization has an augmented workforce, refined core capabilities, demonstrated wins, and experienced teams ready for larger challenges. The lessons learned from early implementations provide the foundation for more complex agent deployments.

The observability and human-in-the-loop mechanisms you built for simpler use cases become even more critical as complexity increases. More than ever, your implementation needs:

  • Comprehensive audit trails that track every agent decision and data source used, enabling review and regulatory compliance
  • Real-time monitoring systems that detect when agents encounter edge cases or uncertain scenarios requiring human judgment
  • Escalation protocols that automatically route complex cases to appropriate specialists based on clear criteria
  • Performance metrics that measure not just technical accuracy but business outcomes and workflow integration success

Taking action

AI agents represent a significant opportunity to address persistent challenges in financial services. Success requires thoughtful implementation that balances technological capability with industry-specific requirements. This approach delivers quick wins that build confidence while establishing the foundation for more sophisticated initiatives.

The path forward demands partnership between technology and business teams. Financial services leaders who prioritize customer protection through robust testing and escalation pathways, and build modular systems that evolve with advancing AI capabilities, will lead the way.

Learn more about how organizations like Visa, Citi, and NBIM are transforming their industries with Claude for Financial Services.

See here

Transform how your organization operates with Claude

Get the developer newsletter

Product updates, how-tos, community spotlights, and more. Delivered monthly to your inbox.

Please provide your email address if you'd like to receive our monthly developer newsletter. You can unsubscribe at any time.