Building always-on agents

Always-on agents run indefinitely, deciding how and when to act across many sessions. This guide walks through their core primitives and how they fit together.

  • Product Claude Platform
  • Author William Hu
  • Date November 13, 2026
  • Reading time 14 min
  • Share

Over the past few months, we’ve seen a resurgence of always-on agents.

Always-on agents are stateful and proactive, meaning they manage context across sessions and take actions without direct supervision. Underneath, they run on the same core loop as other agents.

The difference is the surrounding architecture, which is built from primitives that control when the agents wake up, what carries over between runs, and how their work reaches the user.

The resurgence is largely due to recent model advancements, which have made always-on agents more practical to run. First, the latest models have better judgment: they’re more reliable at understanding user intent and knowing when to check in. Second, intelligence is becoming cheaper, with long-horizon tasks benefiting the most. For example, on one long-horizon coding benchmark, Opus 5.5 cost 78% less per solved task than Opus 5, compared with 40% less on typical workloads.

Customers have started to ask us how to integrate this type of experience into their own products. Some companies want to make their existing agents more proactive, while others are looking to build them from the ground up.

This post breaks down the primitives behind always-on agents and walks through how they fit together.

The cycle behind the always-on agent

An always-on agent runs as a repeating cycle of brief runs separated by long stretches asleep. An always-on agent is not actually “always on.” This is just a description of the user experience.

Each period of work is called a run: the agent receives an event, completes its task, and then saves information about what happened. A run works inside a session, which is the transcript of messages and tool calls. Once the run is finished, the agent goes back to sleep, and the cycle repeats indefinitely.

Animated diagram of an always-on agent’s timeline: long stretches asleep with no tokens spent, broken by brief runs. Each run has four steps: an event arrives, a session starts, the agent loop runs, and the run writes back to stored state that carries over between runs.

The core primitives

The surrounding architecture of an always-on agent has five core primitives: an event inbox, timers, memory, permissions, and an outbox.

Let’s take a look at each component.

Event inbox

The event inbox is a durable list that every event source writes to, so a single worker can start runs without losing or duplicating events. Most AI agents only run when the user sends a message. In contrast, always-on agents can be triggered by many types of events, including webhooks, scheduled tasks, and background jobs.

One tempting approach is to have each event source call the agent directly, but that has a few failure modes. For example, two events arriving at the same time can start competing runs, and a crash can lose an event entirely.

This is where the event inbox comes in. Instead of calling the agent, every source sends an event to an inbox, where a worker picks it up.

The simplest version has three components:

  • A durable list of events, usually a database table;
  • A handler, usually an HTTP endpoint, that writes events to the list; and
  • A worker, usually a background service, that reads from the list.

The inbox should track the status of each event, and events can be deduplicated based on unique identifiers from the source. A relational database works well for the inbox, with every event appended as a new row. We recommend starting with one inbox per user, but you can split this further if you need more parallelism.

Diagram of the event inbox. A handler (an HTTP endpoint) writes each event to the inbox, a database table that tracks status and drops duplicates, and wakes the worker. The worker reads what’s pending, starts the run, waits for it to finish, and marks the events done.

When a new event comes in, the handler writes the event to the inbox and wakes the worker. The worker reads whatever is pending and starts a run. Events that continue earlier work, such as a reply from the user, resume an existing session, while everything else starts a new session.

From there, the worker passes the events to the agent loop, waits for the run to finish, and marks the corresponding events as done. The implementation details can get tricky, so here are a few best practices:

  • The handler should acknowledge events quickly. Some sources, such as webhook providers, treat slow responses as failures. The handler can still run lightweight checks, but any deeper verification, such as checking for prompt injection, should be done during the run.
  • The inbox should be the source of truth. When the worker is woken up, it should pull the latest events from the inbox first. That way, if the worker dies mid-run, a new one can pick up the same event and retry.
  • An inbox should only have one active worker at a time. This prevents two runs from duplicating work or overwriting each other. When a new event shows up mid-run, you can either push it to the next run, fold it into the current run, or interrupt and restart.
  • The worker should batch pending events together. For example, if the user sends several messages in a row, the worker can merge them into a single run, so the agent only needs to reply once.

Timers

Together with the event inbox, timers let always-on agents be proactive. Timers generally fall into one of two categories: follow-ups or schedules. A follow-up is a deadline that the agent sets for itself, such as checking in on a reply. A schedule, on the other hand, is a recurring task that happens on a known cadence, such as a daily newsletter.

Timers live in their own durable store, usually another database table, separate from the inbox. The inbox should only hold events that are ready to be worked on. A follow-up and a schedule can share a similar schema, but a schedule needs to track its recurrence as well.

Diagram of timers. A run sets a timer in a database table, either a follow-up set by the agent or a schedule set by the user. A scheduler finds what’s due and adds an event to the event inbox, which starts the next run.

A timer doesn’t initiate a run on its own. Instead, a scheduler, usually a background service, polls the store at a fixed interval and fires anything that’s due. On each pass, the scheduler:

  1. Scans the store and finds timers that are due.
  2. Updates each timer based on its category.
    1. A follow-up should be marked as done.
    2. A schedule should get its due time updated to the next occurrence.
  3. Adds an event to the inbox and wakes the worker.

For the scheduler, you can either build your own service or use a durable execution engine.

Memory

Always-on agents work across many disjointed runs and rely on memory to maintain continuity.

Similar to the event inbox and timers, memory should have its own store. In our products, such as Claude Code’s auto memory and the Messages API’s memory tool, this is implemented as a directory of files. For an always-on agent, the directories should map to durable storage, usually a database or an object store. This way memories outlive the worker.

As a rule of thumb, memory should only hold what the agent can’t look up again. If something already lives in another system, such as an issue tracker, you should save a pointer instead. Here is a breakdown of the types of memory an always-on agent should store:

  • User instructions: Any instructions from the user about agent behavior should be saved in their own file and loaded at the start of every run. The user won’t always be around to steer the agent, so the instructions have to carry over between runs.
  • User notes: The agent should save what it’s learned about the user, such as their role, their preferences, or any corrections they’ve given. You can start with one file and move to several small files as the notes grow. In the latter case, only an index is loaded at the start of each run, but the agent can pull the individual files into context when it needs more details.
  • Past messages: The agent should keep track of what it’s already told the user so nothing is repeated. It can either store this in a separate file that’s loaded at the start of each run, or have the worker load the agent’s last few messages with the user.
  • Task progress: For each ongoing task, the agent should keep a progress file that covers what’s been done and what’s left. Any new run can then read that file and pick up where the previous run left off. Similar to user notes, only an index is loaded at the start of each run, but the agent can pull the individual files into context when it needs more details.

The diagram below shows one example setup.

Diagram of an example memory setup as a directory of files. instructions.md, index.md, and reported.md are loaded at the start of every run, while the notes/ and progress/ folders are read when needed. The agent writes to memory during the run.

All of the above describes memory that’s saved during a run. You can also add dreaming, which reviews past sessions to curate memories. Dreaming can replace outdated entries and find patterns that only show up across many runs. If you’re interested in learning more, our post on agent memory covers this in more detail.

Inside the context window

Before doing any work, the agent loads the system prompt, tool definitions, and memory files. This initial context “overhead” is included in every run, so we recommend keeping it lean and using prompt caching to lower costs.

A new session starts only with this context overhead and the events that triggered the run. An existing session, on the other hand, brings back the messages and tool calls from its earlier runs.

If a session becomes too long, you can either compact the older messages or start a new session. Both approaches lose detail, so anything that needs to persist should be saved to memory along the way.

Animated chart of context used over time. A fixed band for the system prompt, tools, and memory is present on every run. An existing session brings back its whole transcript and grows until compaction turns the older transcript into a summary.

Permissions

Permissions are where always-on agents carry the most risk. A run holds the user’s access and, by design, operates unattended. For each tool call, the agent needs to decide whether to proceed on its own, block it, or wait for approval.

The components for permissions are the same ones other agents use:

  • Credential store: Always-on agents often need sensitive user credentials like passwords or access tokens to be useful. The recommended pattern is a proxy outside the agent’s environment that adds credentials to outgoing requests. The agent sends requests without credentials, and the proxy injects the real credentials before forwarding.
  • Auto mode: An always-on agent should be able to work without constant user input. We’ve already tackled a version of this problem with auto mode in Claude Code. Auto mode uses classifiers to review higher-risk actions and block the ones they identify as dangerous so Claude can find a safer approach. User review, however, is still necessary for the most important decisions.
  • Deferred tool calls: In Claude Code, a hook can defer a tool call and wait for additional input from the user. The same pattern applies to always-on agents, which may need clarification or approval before taking certain actions. When a call is deferred, the run ends and the session is saved mid-call. The request is shown to the user (e.g., through an interactive card built with MCP Apps), and their answer comes back as an event in the inbox. That event starts a new run, which resumes the saved session with the user’s input. While the deferred call waits for a response, the worker can pick up other events, so the agent isn’t blocked.

Outbox

The outbox is where an always-on agent’s finished work waits to be delivered, so the user gets the outcome rather than a live stream of every step. With most AI agents, the response is streamed to the user as it’s generated, so they can follow along as Claude reasons through the problem, calls tools, and writes its answer.

Always-on agents, on the other hand, do most of their work in the background. The user gets the outcome and a few details, rather than the entire step-by-step breakdown.

Diagram of the outbox. A run ends with nothing to say, a send tool call, or a deferred tool call that asks the user. Messages go to the outbox, a database table, and a dispatcher delivers them to the user. A deferred request can go through the outbox or be shown in your own interface.

A run can end in one of three ways:

  • The agent sends a message to the outbox,
  • The agent decides that nothing needs to be sent, or
  • The agent uses a deferred tool call to request permission or additional input.

Most always-on agents can get by with a “send” tool that delivers the message directly to the user. You only need a formal outbox when you want to pace your agent’s messages or allow your agent to recover from errors.

The outbox is a separate table of outgoing messages, analogous to the event inbox. There’s also a dispatcher, usually a background service, that’s analogous to the worker. The dispatcher reads the pending messages, decides what to deliver, and sends those to the user. A request from a deferred tool call can either go through the outbox or be shown directly in the interface.

Beyond delivery, it’s important to tune how many messages the agent sends. An agent that sends too many becomes noisy, while an agent that doesn’t send enough misses things that the user needs to know. We recommend building evals to find the right balance. In practice, it’s better for the agent to start quiet and then earn more of the user’s attention over time.

PrimitiveWhat it doesWhere it livesWhat runs it
Event inboxHolds events that are ready to start a run.A durable list, usually a database table.Read by a worker.
TimersHold follow-ups and schedules until they are due.Stored separately from the inbox.Polled by a scheduler.
MemoryCarries what the agent can’t look up again across runs.A directory of files on durable storage, usually a database or object store.Used by the agent during each run.
PermissionsDecide whether each tool call proceeds, is blocked or waits for approval.A credential proxy, auto mode classifiers and deferred tool calls.Applied during the run.
OutboxHolds outgoing messages until they are delivered.A database table.Delivered by a dispatcher.

How everything fits together

Here is how the five primitives fit together for a custom build:

Animated diagram of how the five primitives fit together. Timers and the event inbox start a run, the run works with memory and permissions inside a session, and the outbox delivers messages to the user, whose answer comes back as an event.

Every run starts with an event from the inbox, whether it’s a user message, a webhook, or a timer. When the worker picks up an event, it kicks off a run and wakes the agent in a new or existing session. The agent reads its memory to get a baseline, works within its permissions to take actions, and then updates its memory with anything it has learned. Once the run is finished, the agent pushes a row to the outbox, and the dispatcher delivers the message to the user.

Together, these form a cycle. A run can set a timer that wakes the agent again later, and when the user replies to a message, their answer comes back as an event in the inbox. Each run is brief, but the cycle keeps going indefinitely, and that’s what makes the agent feel like it’s always on.

Animated diagram of an always-on agent built with Claude Managed Agents. Schedules, memory, permissions, and the session and run are built in; follow-up timers, the event inbox, and the outbox are parts you build. A scheduled deployment starts a session directly, without going through the inbox.

Acknowledgements

Written by William Hu. Special thanks to Rodrigo Olivares and Michael Segner for their contributions.

Transform how your organization operates with Claude

Get the developer newsletter

Product updates, how-tos, community spotlights, and more. Delivered monthly to your inbox.

Please provide your email address if you'd like to receive our monthly developer newsletter. By submitting, you acknowledge the Anthropic Privacy Policy(opens in new tab) and can unsubscribe at any time.