How three YC startups built their companies with Claude Code

From non-technical founders winning government contracts to solo devs building at scale, here’s how agentic coding is re-writing the startup playbook.

  • ProductClaude Code
  • DateNovember 17, 2025
  • Reading time16 min
  • Share
Introducing Claude Code

See Claude Code in action—from concept to commit in one seamless workflow.

Read more

Y Combinator, a startup accelerator, has launched over 5,000 companies that have a combined valuation of over $800B since 2005, including household names like Airbnb, Stripe, and DoorDash.

Today, agentic coding tools like Claude Code are fundamentally changing how YC startups build and scale. Founders can now ship products directly from the terminal, compressing development cycles from weeks to hours and enabling even non-technical founders to compete with established players from day one.

We spoke with three YC startups who demonstrate this transformation in action:

  • HumanLayer (F24) built their entire platform and pioneered context engineering practices with Claude Code
  • Ambral (W25) is scaling AI-powered account management with sophisticated sub-agent powered workflows built with Claude Code and Claude Agents SDK
  • Vulcan Technologies (S25) is using Claude Code to tackle regulatory complexity for the government and industry

Let’s dive in.

HumanLayer: From SQL agents to scaling AI-first engineering teams

Dexter Horthy was building autonomous AI agents to manage SQL warehouses when he noticed a fundamental (but understandable) challenge to agentic adoption: companies weren’t comfortable giving AI applications unsupervised access to sensitive operations like dropping database tables.

The product pivot that started it all

That realization became HumanLayer's core insight: often the most useful functions in any software are also the most risky, especially for non-deterministic LLM-powered systems.

"Our MVP was an agent that would coordinate with humans in Slack and could do basic cleanup, like dropping any table that hadn't been queried in 90+ days," Horthy explained. "We weren't comfortable with an AI application running raw SQL unsupervised, so we wired in some basic human approval steps."

In August 2024, Horthy built an MVP, demoed it to different startups across SF, and had his first paying customers.

This progress landed HumanLayer in the YC F24 batch, and the team went all in on providing an API and SDK that lets AI agents contact humans for feedback, input, and approvals across Slack, email, SMS, and other channels.

Through Q1 2025, the HumanLayer team conducted extensive customer discovery, talking to dozens of engineering teams building AI agents and realized there was a gap in the agentic development loop they hadn’t accounted for.

"Every team had rolled their own agent architecture," Horthy explained. "We realized we couldn't just build a better API–we needed to help establish the patterns and principles that would let the ecosystem mature."

This led Horthy to document their learnings in "12-Factor Agents: Patterns of reliable LLM applications." Published in April 2025, the guide went viral and synthesized their experience building production agent systems and highlighted best practices for the emergent discipline of context engineering.

Building everything with Claude Code

With these learnings in hand, the HumanLayer team started exploring alternative product ideas and pivot angles.

When Anthropic launched Claude Code, Horthy and his team were already strong proponents of Claude models for coding. They immediately began using it to build these experiments.

"We just wrote everything with Claude Code," Horthy said. "When the Claude Agent SDK launched with Opus 4 and Sonnet 4, enabling headless agent execution, we knew this was going to be a big deal."

After months of refining their Claude Code workflows internally, Horthy began sharing them with close founder friends.

"The moment that told me we needed to go all in on this was an all-day pairing session with Vaibhav from BoundaryML (YC W23)," Horthy recalled. "Vaibhav was skeptical at first, but after we spent 7 hours shipping what would normally be 1-2 weeks of work, he was sold. I realized this workflow could work for other teams and other codebases."

Building CodeLayer: Scaling AI-first engineering

Today, HumanLayer's product CodeLayer helps teams run multiple Claude agent sessions in parallel using worktrees and remote cloud workers. They've discovered a critical pattern: once an engineer masters Claude Code, their productivity gains are so substantial that the real challenge becomes organizational—scaling these workflows across entire teams.

"Once you have multiple people on your team shipping AI-written code, you have a completely different type of problem," Horthy explained. "It's a communication, collaboration, tooling, and management problem. You have to rewire everything about how your team builds software."

Since the start of Q4 2025, HumanLayer has closed several large pilots across engineering teams of all sizes to deploy these tools and workflows, all built with Claude Code.

Ambral: Building production systems with subagents

Jack Stettner and Sam Brickman founded Ambral to solve a problem familiar to every B2B startup founder and CRO: as companies scale, the founder-level customer intimacy that drives early growth becomes impossible to maintain.

Transforming account management with the Claude Agent SDK

Whether at early companies experiencing hyper growth or at established enterprise companies, account managers routinely juggle 50 to 100 accounts simultaneously. "You can't give an effective account management experience with 1/50th of someone's attention," Stettner explained. Customer context that once fit in a founder's head scatters across systems, logs, Slack messages, meeting transcripts, and product usage data.

Ambral synthesizes signals from customer activity and interactions into AI-powered models of every account. The system pinpoints who needs attention and why, autonomously driving or recommending expansions while catching early signs of dissatisfaction to prevent churn.

"We're trying to provide the experience of every customer having a one-to-one account manager," Stettner said.

As CTO and sole engineer at this young startup, Stettner relies heavily on Claude Code for development and Claude's Agent SDK to power the product itself. The technical architecture reflects sophisticated understanding of how to extract maximum value from different Claude models.

Delegated workflow: Opus for thinking, Sonnet for building, and subagents all around

Stettner has adopted a precise workflow that leverages the strengths of different Claude models in conjunction with subagents:

"I use Opus 4.1 to do research and planning. Sonnet 4.5 has been absolutely killer in terms of being able to then go and implement these plans that I create in Markdown," Stettner explained.

His development process follows three discrete phases:

  1. Research phase (Opus 4.1): Perform deep research on whatever background is needed for a feature implementation. "I think the most important thing is doing research before you plan," Stettner emphasized. "Have Claude do research for you and create a large, long research document." He uses a series of subagents to research multiple areas of the codebase in parallel.
  2. Planning phase (Opus 4.1): Create a plan with discrete phases on how to implement the feature. "I'll have Opus create a plan with phases, discrete phases on how to actually go about implementing it, and I'll go revise that plan. Maybe I'll chat with Opus about questions about certain details, or I'll manually update this markdown file."
  3. Implementation phase (Sonnet 4.5): Execute each phase of the plan systematically. "Then I'll use Sonnet 4.5 to go and implement each phase."

This approach prevailed over the other workflows Stettner tried and was influenced by some of the work Horthy is doing at Humanlayer: "I tried every coding tool, and I experimented with basically every model. I just think Anthropic's models are the best at tool use right now, and that translates to code."

Building a robust research engine

The product itself mirrors this multi-agent approach. Stettner built Ambral's core research engine using the Claude Agent SDK with dedicated sub-agents for each data type.

"I spent a lot of time using the Claude Agent SDK to basically build a very robust research engine that can operate across all of this data," Stettner explained. "It's based around Claude sub-agents, and for every type of data we have a dedicated sub-agent which is an expert in understanding that data."

Whether users chat with the system or Ambral builds automations for customers, everything is backed by the Claude Agent SDK and a series of sub-agents retrieving and reasoning across usage data, Slack messages, meeting transcripts, and product interactions.

The architectural inspiration came directly from Stettner's development experience: "I think how well Claude Code subagents were doing and helping me do development is what inspired me to basically want to take those same sub-agents and use it for the research engine in the product itself."

Vulcan Technologies: Empowering non-technical founders to launch products

For Tanner Jones, CEO and co-founder of Vulcan, Claude Code's impact extends far beyond productivity—it constitutes the democratization of company building. Founding their startup, the Vulcan team believed there had to be a product that could make government work better for citizens. That vision would have remained impossible without Claude Code because neither founder had an engineering background.

Shipping a product without dedicated engineers

Vulcan tackles a problem that's been accumulating for centuries: regulatory code complexity. Virginia's House of Burgesses, the oldest continuous democratic institution in the world, exemplifies this challenge. Regulatory buildup over 400+ years has created one of the most nuanced and complex codes in the U.S.

When Aleksander Mekhanik and Tanner Jones co-founded Vulcan in April 2025, neither had a traditional engineering background. Mekhanik studied ML and mathematics in college, and Jones' last programming experience was an AP JavaScript class in high school where they wrote code with pen and paper. Yet the duo built a prototype of their first product for Virginia's governor's office by May 1st—and won the contract over established consulting firms.

"The entire prototype was made using Claude," Jones explained. "This was pre-Claude Code. It was literally copy-pasting scripts into the web app, swapping out methods." After building the prototype, they hired their CTO, Christopher Minge, who had experience working at Google on Gemini and Waymo. Then, when Claude Code launched in June, the trio’s velocity multiplied again.

Vulcan's AI-powered regulatory analysis helped reduce the average price of a new home in Virginia by $24,000, saving Virginians over a billion dollars annually by identifying redundant and duplicative regulatory requirements. Virginia’s governor loved Vulcan’s work so much that he signed Executive Order 51, mandating that all state agencies use “agentic AI regulatory review.”

Democratizing company building

For Jones, Claude Code's impact goes beyond productivity metrics.

"If you understand language and you understand critical thinking, you can use Claude Code well," he said. "I actually think there might be some marginal benefit for people who studied humanities, because the medium by which we're communicating with AI is language. If you have a great command of language and are good at constructing well-organized ordinal lists, nested bullet points and well-thought-out processes, your prompts may execute better."

Jones commends Claude Code as a major component of Vulcan’s success: “In four months, with three founders, only one of whom was properly technical, we secured state and federal government contracts and raised an $11m seed round from some of the top VCs. None of this would have been possible without Anthropic’s unbelievable tools.”

Christopher Minge, Vulcan’s CTO with “properly technical” training, experienced his own shift in how he thinks about engineering.

"It feels a little bit like I have a co-worker at Google who I'm giving all of my ideas and tasks to, and they make mistakes frequently, but my role is delegating to several Claude Code instances and getting good at checking for common mistakes and communicating ideas effectively," Minge explained.

Best practices from YC founders

These three startups have developed battle-tested approaches to maximizing Claude Code's impact, including:

1. Separate research, planning, and implementation into discrete sessions

"Don't make Claude do research while it's trying to plan, while it's trying to implement," Stettner advised. "Use discrete prompts and make those into discrete steps."

This pattern prevents context contamination and allows each phase to focus on its core objective. Start a new Claude Code session for each major phase, passing only the distilled conclusions forward rather than dragging the entire context history.

2. Be deliberate about context management

Stettner's advice for other founders centers on deliberate context management:

"Context is critical. When I've seen output that was unexpected or low quality, it's generally due to a contradiction that I have in a prompt somewhere," he explained. "Be very deliberate in terms of what information you're putting into a system prompt or when you choose to start a new conversation, because you don't want to cloud your context. If there's any contradictions in your prompt, you're going to receive lower quality output."

3. Monitor and interrupt the chain of thought

"Try to scrutinize the chain of thought and watch what it's doing," Jones suggested. "Have your finger on the trigger to escape and interrupt any bad behavior."

This becomes especially important when running multiple instances. Catching a wrong direction early—within the first few tool calls—saves significantly more time than letting Claude Code complete an entire misguided approach.

The new builder advantage

These three startups demonstrate a fundamental shift in how companies are built with tools like Claude Code. HumanLayer pivoted and scaled while codifying context engineering practices that are now used across the YC ecosystem. Ambral is tackling customer success at massive scale with a lean founding team. Vulcan won government contracts as non-engineers.

Traditional barriers to building software—technical expertise, team size, development time—are giving way to new competitive advantages: clear thinking, structured problem decomposition, and the ability to effectively collaborate with AI.

Ready to build with Claude Code? Get started.

Transform how your organization operates with Claude

Get the developer newsletter

Product updates, how-tos, community spotlights, and more. Delivered monthly to your inbox.

Please provide your email address if you'd like to receive our monthly developer newsletter. You can unsubscribe at any time.