Building effective human-agent teams

The way we work with AI is evolving from a single-player to a multiplayer experience, where humans and agents work together as a team to achieve shared goals. We share examples of this new way of working in action.

  • CategoryPerspectives
  • ProductClaude Tag
  • DateJune 24, 2026
  • Reading time16 min
  • Share

Working with AI used to mean one person interfacing with a single chat window. Over time, AI has become increasingly capable at handling complex, long-running work, like coding, research, and financial analysis. With this, we’ve seen many new ways to use AI—from the terminal and IDE to spreadsheets and decks—but the work has still very much been a “single-player” experience: one human worked with one agent to accomplish individual tasks.

This is changing with the release of tools like Claude Tag. Now, humans and agents can work together in the same workspace, collaborating in service of goals shared by a team. Work now looks a lot more like a multiplayer game, with teams of humans setting the strategy, and Claude executing the work.

This involves some new ways of working. At Anthropic, we’ve been testing the technology required to make human-agent teams successful for the last several months. In this article, we explain what multiplayer agents are, and the lessons we’ve learned for building with them.

What are multiplayer agents?

“Multiplayer agents” is how we refer here to AI models that work with many different humans at the same time. Much like regular agents, they have their own memory and skills. But in other respects they're quite different. They have their own credentials and they live in places where work happens. At Anthropic, that's inside team collaboration tools like Slack.

Here’s an example of a human-agent team analyzing a dataset together in Slack:

For agents to productively participate in a team channel, they need specific capabilities:

These capabilities amount to the technical foundation required for an agent to participate productively across a team of many humans. However, making human-agent teams successful requires more than this: teams need specific ways of working and shared norms, too.

Lesson 1: Work in public and give agents broad context

Teams at Anthropic share information proactively and openly. This is especially true when agents are on the team, because agents build their understanding entirely from the text a team makes searchable: Slack, code, docs, and meeting notes. Private messages, hallway conversations, and restricted documents can’t provide agents with context. For an agent, if it’s not written down and accessible, it doesn’t exist.

Instead of deciding what information should be available to agents one doc or Slack channel at a time, we use clearly defined security boundaries that apply to entire Slack workspaces, as well as to meeting transcripts and doc libraries. Within the security boundary, context flows to every teammate—whether human or AI. Not only does this increase what agents and humans get access to, it also reduces confusion about what can be shared and with whom. Humans and agents alike find it difficult to navigate the soft boundaries of per-item sharing: should this channel be public or private? Can I share this doc with that person? Is this agent allowed to see that thread? A small number of clear, workspace-level boundaries removes decision fatigue from day-to-day work.

A high degree of transparency has a reward. For instance, agents that can read decisions from team meetings won't suggest tasks or projects that were deprioritized. Agents with access to product specs beyond their own team can recommend patterns that have succeeded for others. And because agents can read enormous volumes of text far faster than humans do, they routinely surface relevant work that humans would otherwise have missed. We lean on our agents heavily to stay informed and coordinated in a busy, fast-moving industry.

At Anthropic, working in public looks like:

  • Choosing a handful of security boundaries at the company and creating workspaces and document sharing settings that match each security boundary
  • Defaulting new communication channels to public within the organization, and ensuring decisions land in channels, docs, and meeting notes every time
  • Writing artifacts and meeting notes so that agents can find them, since agents are now a primary consumer of team documentation
  • Making sure AI has access to the right tools and information needed to get their job done

Defaulting information to be internally public can require cultural shifts. However, the difference between human-agent teams with context and those without is too stark to ignore.

Of course, some interactions are sensitive and will need to be private between a single human and AI. For those, with Claude Tag you can send @Claude a direct message, or you can use the existing Claude.ai and Claude Cowork applications. These tools give Claude access to private information via your personal MCP connectors, with the knowledge that your conversation and what you share with the agent will remain private.

Lesson 2: Every human and agent get a defined role with the right tools for the job

Human-agent teams share one roster, one set of artifacts, and one working space. Agents have their own credentials, skills, and tool access. Different agents also hold different roles: for instance, while one might own the data analysis for a project, another will hold and enforce the design standard, and a third will run research synthesis.

When a project kicks off, humans chat with the agents to figure out which roles to assign, and how the humans and agents will work together.

Once the jobs for humans and agents are clear, an agent might spin up other agents to make sure that specific tasks are handled by the agents with the right memory and appropriate access. Importantly, they need access to all the tools required to accomplish the job: one that handles data analysis might need access to BigQuery, and one that performs QA might need access to the Playwright MCP.

Clearly defined roles and responsibilities set human-agent teams up for success. Humans often work in the same threads the agents do, but they hold the roles only humans can hold. This ensures everything works together and human judgment is applied to the most important decisions. Without clear roles, people end up running fleets of personal AIs on the side, duplicating work and fracturing the team's context. Metrics tracking is a common case: a multiplayer agent can do the job once and let everyone see the same numbers.

At Anthropic, having clearly defined roles on human-agent teams looks like:

  • An agreed-upon task set: the team's humans and its agents agree on who does what
  • Humans and agents working in the same shared threads, so anyone can pick up where anyone left off
  • Humans and agents that have access to the right tools to accomplish their respective jobs
  • Descriptions of agents’ roles and scopes
Claude agents share the day-to-day maintenance of a codebase, triaging feedback, planning, writing code, reviewing changes, and reporting status. Each owns a clear task and works on its own schedule; people set the goals and review output.

An engineering team at Anthropic started creating rosters to help codify human and agent roles because it made driving their work much easier and more concrete. Some things that clicked for them early on:

  • Specific roles also help humans easily track where responsibility for a task lies, whether that’s in individual tasks or an entire team’s set of responsibilities
  • Writing skill files to define specific agents’ roles helps to make specialization easy, and allows people across the company to quickly stand up other agents of the same type
  • The team adds new agents to focus on new areas when projects get more complex. For example, they added a release manager agent to deal with new software releases.

These methods let humans' mental model of a human-agent team scale as the number of agents grows.

Lesson 3: Set a north star to make agents more proactive

Although some agents at Anthropic simply complete assigned tasks, the most important ones proactively suggest new projects and workstreams. This often happens when a team that has already given its agents rich context and clear roles adds another guide: a north star.

North stars are ambitious, wide-reaching goals that help teams decide which tasks and workstreams are the right ones. At Anthropic, humans always set the north star, grounding it in the mission and goals of the business.

Once a north star is clearly articulated in writing, humans share it with the agents on their team. Then, importantly, humans choose which agents should proactively suggest new workstreams to help achieve this long-term goal. (It’s unlikely that every agent on the team will have the prerequisite skills and trust to proactively suggest work successfully.)

For example, an internal tools team with a north star to “make product onboarding more helpful” saw an agent proactively recommended copy revisions to the onboarding flow error messages. These changes measurably increased onboarding success the following week.

At Anthropic, setting a north star looks like:

  • Having humans discuss, debate, and document an ambitious north star goal for their human-agent team—one that’s rooted in the company’s mission and business goals
  • Sharing the north star with agents on the team and explicitly naming which agents can proactively recommend new workstreams
  • Keeping high-fidelity human time protected on the calendar, with meetings now focused on the most important work

A clear north star gives agents a consistent direction to work toward and meaningful opportunities to proactively support a team’s work.

Lesson 4: Build trust over time

Teams at Anthropic grant agents autonomy in proportion to demonstrated reliability, then expand it deliberately. Engineers have successfully dispatched agents on their team to handle 500 bug fixes independently, but things certainly didn’t start off that way.

When a new human colleague joins the team, it takes time to assess their capabilities and develop strong working routines. It usually takes multiple feedback cycles to externalize all the tacit information about how tasks are best completed. The same is true for agents. Users have to experiment with giving agents many different tasks so they can learn what the agent is capable of, how to clearly describe the goal, what skill files it needs, and what prompts work best to elicit a desired behavior. It’s also important to retest tasks as models change and improve. Prompts may need re-wording and guardrails that used to be helpful may constrain a smarter model from pursuing more creative solutions.

Notably, we’ve found that the best long-running agents have many different ways to verify their work before a human looks at it. Code has tests, of course, but most other work can be verified as well. For example, technical docs can have rubrics and style guides applied to them. When humans set the bar and ensure all work assigned to an agent can be vetted, quality stays high and doesn’t drift from the original intention. Separately, as with humans, it often helps to give one agent the job of doing the task and another agent the job of checking the first agent’s work. This is often called the “Doer-Verifier” agent harness.

At Anthropic, building trust with agents over time looks like:

  • Reviewing agent work manually in the beginning to vet quality, provide feedback, and design task verification checklists
  • Telling the agent to use a “verifier” agent to check its work as part of the task
  • Building reflection into the cycle and asking agents to review their own misses so work improves over time
  • Tracking which kinds of tasks each agent has earned autonomy on and expanding scope per task type after repeated successes

One engineering leader at Anthropic took on a new team with a big backlog. To get a handle on it, he invited a few humans and a few agents to help him sort through the backlog and prioritize what was most important. One set of agents on the team read through all of the items in the backlog, figured out if anyone was working on the items, and assigned a complexity score to anything that was unowned. The other set read from the list, filtered to the medium and low complexity items, and created code changes. At the beginning, humans reviewed every decision made by an agent and marked any that required human input. Then the humans taught the agents to surface those decisions to humans directly, ensuring that decisions with hard tradeoffs always had a human in the loop.

Every week, the leader and his team asked the agents to compile a weekly report that included “lessons & missteps” so the agents would keep track of mistakes and avoid making them again in the future. Over time, the leader was able to give more and more complex code changes to his agents and spend less time guiding the agents’ day to day tasks.

And once the agents were more independent, the leader coached them to treat human attention as the scarce resource it is: to batch questions to be answered in a single pass, repeat key context to get a human up to speed quickly, and limit how many things each human sees at once.

Helping agents communicate well ensures that they remain helpful and effective. Some people have agents in their team with the sole role of deciding how to batch and elevate only the most important communication for human team members. Others set guardrails around how much work agents should do per day, so that humans are able to meaningfully engage with the work. Such guardrails ensure that humans maintain skills that are important to them, and that the number of items requiring human review stays sustainable.

Questions to ask

As you’re laying the foundation for your human-agent teams, consider the following questions:

  1. Is all the information and access that agents and humans need both public and broadly searchable?
  2. Can you write down your team's roster (humans and agents), and say what each member owns?
  3. Does every human and agent on the team have access to the right tools to perform their job?
  4. Do you have rubrics or tests for humans and agents to verify key work products?
  5. Does your team have a clear north star that everyone can reference?

Moving forward

None of these patterns are new—at least not for humans. A strong north star, clear roles, strong documentation, a shared bar for quality, and room to learn from mistakes are the healthy team habits we’ve known for decades. Agents just make it even more important not to skip them.

The teams getting the most from their agents are the ones who are most intentional about applying these fundamentals.

Acknowledgements

This article was written by Kristen Swanson, a member of the Education team at Anthropic. She’d like to thank Matt Bell, Erik Olesund, Hasnain Lakhani, Shale Craig, Nolan Caudill, Mike Schiraldi, Aleks Todorova, and Molly Vorwerck for their contributions to this piece.

Start building multiplayer agents using agent teams in Claude Code or by using Claude Tag.

Transform how your organization operates with Claude

Get the developer newsletter

Product updates, how-tos, community spotlights, and more. Delivered monthly to your inbox.

Please provide your email address if you'd like to receive our monthly developer newsletter. You can unsubscribe at any time.