Building multi-agent systems: When and how to use them

While single-agent systems handle most enterprise workflows effectively, multi-agent architectures can unlock additional value for your organization. Learn when and how to use them.

  • Product Claude Platform, Claude Code
  • Date January 23, 2026
  • Reading time 18 min
  • Share

What is a multi-agent system?

A multi-agent system is an architecture where multiple LLM instances run with separate conversation contexts, coordinated through code. Each agent handles a distinct slice of a task — a subagent researches while an orchestrator plans, for example — which protects context, enables parallel work, and allows specialization a single agent can't sustain.

Multiple coordination patterns exist (agent swarms, capability-based systems, and message bus architectures), but this article focuses on the orchestrator-subagent pattern: a hierarchical model where a lead agent spawns and manages specialized subagents for specific subtasks. This pattern offers a straightforward coordination model and is a good starting point for teams new to multi-agent systems. We cover all five patterns in Multi-agent coordination patterns: Five approaches and when to use them, and summarize them below.

Today, multi-agent systems are often applied in situations where a single agent would perform better, though this calculus continues to evolve as models improve. At Anthropic, we’ve seen teams invest months building elaborate multi-agent architectures only to discover that improved prompting on a single agent achieved equivalent results.

After building multi-agent systems and working with teams deploying them in production, we've identified three situations where multiple agents consistently outperform a single agent: when context pollution degrades performance, when tasks can run in parallel, and when specialization improves tool selection or task focus. Outside these situations, the coordination costs typically exceed the benefits. See when to fold subagents back into the main agent loop.

In this article, we share how to recognize single-agent limits, identify the three scenarios where multi-agent systems excel, and avoid common implementation mistakes.

The case for starting with a single agent

A single-agent system runs one LLM in one context window with all the tools; a multi-agent system splits the work across several agents with separate contexts, which adds capacity but costs more tokens and coordination. A well-designed single agent with appropriate tools can accomplish far more than many developers expect.

Multi-agent systems introduce overhead. Every additional agent represents another potential point of failure, another set of prompts to maintain, and another source of unexpected behavior.

We've observed teams build elaborate multi-agent systems with separate agents for planning, execution, review, and iteration, only to discover that they suffered from lost context at each handoff and spent more tokens coordinating than executing. In our testing, multi-agent implementations typically use 3-10x more tokens than single-agent approaches for equivalent tasks. This overhead stems from duplicating context across agents, coordination messages between agents, and summarizing results for handoffs.

When should you use a multi-agent system?

Use a multi-agent system when one of three constraints holds: context from one subtask pollutes another, independent subtasks can run in parallel, or specialized tools and prompts would conflict inside one agent. This means multi-agent architectures should be reserved for cases where they provide clear benefits that justify the additional cost. Managed infrastructure can also handle this for you (see multiagent orchestration in Claude Managed Agents).

The patterns below represent cases where we consistently observe positive returns on this investment.

Context protection

Large language models have finite context windows, and response quality can degrade as context grows. When an agent's context accumulates information from one subtask that is irrelevant to subsequent subtasks, context pollution occurs. Subagents provide isolation, with each operating in its own clean context focused on its specific task.

Consider a customer support agent that needs to retrieve order history while diagnosing technical issues. If every order lookup adds thousands of tokens to the context, the agent's ability to reason about the technical problem degrades.

‍

The single-agent approach:

# Single agent accumulates everything in context
conversation_history = [
    {"role": "user", "content": "My order #12345 isn't working"},
    {"role": "assistant", "content": "Let me check your order..."},
    # Tool result adds 2000+ tokens of order history
    {"role": "user", "content": "... (order details, past purchases, shipping info) ..."},
    {"role": "assistant", "content": "Now let me diagnose the technical issue..."},
    # Context is now polluted with order details the agent doesn't need
]

The agent must reason about the technical issue while maintaining 2000+ tokens of irrelevant order history in context, diluting attention and reducing response quality.

‍

The multi-agent approach:

from anthropic import Anthropic

client = Anthropic()

class OrderLookupAgent:
    def lookup_order(self, order_id: str) -> dict:
        # Separate agent with its own context
        messages = [
            {"role": "user", "content": f"Get essential details for order {order_id}"}
        ]
        response = client.messages.create(
            model="claude-sonnet-5-5",
            max_tokens=1024,
            messages=messages,
            tools=[get_order_details_tool]
        )
        # Returns only essential information
        return extract_summary(response)

class SupportAgent:
    def handle_issue(self, user_message: str):
        if needs_order_info(user_message):
            order_id = extract_order_id(user_message)
            # Get only what's needed, not full history
            order_summary = OrderLookupAgent().lookup_order(order_id)
            # Inject compact summary, not full context
            context = f"Order {order_id}: {order_summary['status']}, purchased {order_summary['date']}"
        
        # Main agent context stays clean
        messages = [
            {"role": "user", "content": f"{context}\n\nUser issue: {user_message}"}
        ]
        response = client.messages.create(
            model="claude-sonnet-5-5",
            max_tokens=2048,
            messages=messages
        )
        return response

The order lookup agent processes the full order history and extracts a summary. The main agent receives only the 50-100 tokens it actually needs, keeping context focused.

Context isolation is most effective when subtasks generate high context volume (more than 1000 tokens) but most of that information is irrelevant to the main task, when the subtask is well-defined with clear criteria for what information to extract, and for lookup or retrieval operations that require filtering before use.

Parallelization

Running multiple agents in parallel allows you to explore a larger search space than a single agent can cover. This pattern has proven particularly valuable for search and research tasks.

Anthropic's research team documented this in how we built our multi-agent research system. A lead agent analyzes a query and spawns multiple subagents to investigate different facets in parallel. Each subagent searches independently, then returns distilled findings. Multi-agent search has shown substantial accuracy improvements over single-agent approaches by allowing exploration across larger information spaces.

The core implementation decomposes a question into independent facets, runs subagents concurrently, then synthesizes the results.

import asyncio
from anthropic import AsyncAnthropic

client = AsyncAnthropic()

async def research_topic(query: str) -> dict:
    # Lead agent breaks query into research facets
    facets = await lead_agent.decompose_query(query)
    
    # Spawn subagents to research each facet in parallel
    tasks = [
        research_subagent(facet) 
        for facet in facets
    ]
    results = await asyncio.gather(*tasks)
    
    # Lead agent synthesizes findings
    return await lead_agent.synthesize(results)

async def research_subagent(facet: str) -> dict:
    """Each subagent has its own context window"""
    messages = [
        {"role": "user", "content": f"Research: {facet}"}
    ]
    response = await client.messages.create(
        model="claude-sonnet-5-5",
        max_tokens=4096,
        messages=messages,
        tools=[web_search, read_document]
    )
    return extract_findings(response)

This improved coverage comes at a cost. Multi-agent systems typically consume 3 to 10 times more tokens than single-agent approaches for equivalent tasks. This happens because each agent needs its own context, agents must exchange messages to coordinate, and results must be summarized when passed between agents. While parallelism helps reduce total execution time compared to running all that work sequentially, multi-agent systems often take longer overall than single-agent systems because of the sheer increase in total computation.

The primary benefit of parallelization is thoroughness, not speed. When you need to search across a large information space or investigate many angles of a complex question, parallel agents can cover more ground than a single agent working within its context limits. The tradeoff is higher token usage and often longer total execution time in exchange for more comprehensive results.

Specialization

Different tasks sometimes benefit from different tool sets, system prompts, or domains of expertise. Rather than providing a single agent with access to dozens of tools, specialized agents with focused toolsets matched to their responsibilities can improve reliability.

Tool set specialization

When an agent has access to too many tools, performance suffers. Three signals indicate tool specialization would help:

  1. Quantity. An agent with too many tools (often 20+) struggles to select the appropriate one.
  2. Domain confusion. When tools span multiple unrelated domains (database operations, API calls, file system operations), the agent confuses which domain applies to a given task.
  3. Degraded performance. Adding new tools degrades performance on existing tasks, suggesting the agent has reached its capacity for tool management.

System prompt specialization

Different tasks sometimes require different personas, constraints, or instructions that conflict when combined. A customer support agent needs to be empathetic and patient; a code review agent needs to be precise and critical. A compliance-checking agent needs rigid rule-following; a brainstorming agent needs creative flexibility. When a single agent must switch between conflicting behavioral modes, separating into specialized agents with tailored system prompts produces more consistent results.

Each specialized agent is only as good as its instructions — the same prompt engineering best practices that improve a single agent's outputs apply to every subagent's system prompt.

Domain expertise specialization

Some tasks benefit from deep domain context that would overwhelm a generalist agent. A legal analysis agent might need extensive context about case law and regulatory frameworks. A medical research agent might need specialized knowledge about clinical trial methodology. Rather than loading all domain context into a single agent, specialized agents can carry focused expertise relevant to their specific responsibilities.

Example: Multi-platform integration. Consider an integration system where agents need to work across CRM, marketing automation, and messaging platforms. Each platform has 10-15 relevant API endpoints. A single agent with 40+ tools often struggles to select correctly, confusing similar operations across platforms. Splitting into specialized agents with focused toolsets and tailored prompts resolves selection errors.

from anthropic import Anthropic

client = Anthropic()

# Specialized agents with focused toolsets and tailored prompts
class CRMAgent:
    """Handles customer relationship management operations"""
    system_prompt = """You are a CRM specialist. You manage contacts, 
    opportunities, and account records. Always verify record ownership 
    before updates and maintain data integrity across related records."""
    tools = [
        crm_get_contacts,
        crm_create_opportunity,
        # 8-10 CRM-specific tools
    ]

class MarketingAgent:
    """Handles marketing automation operations"""
    system_prompt = """You are a marketing automation specialist. You 
    manage campaigns, lead scoring, and email sequences. Prioritize 
    data hygiene and respect contact preferences."""
    tools = [
        marketing_get_campaigns,
        marketing_create_lead,
        # 8-10 marketing-specific tools
    ]

class OrchestratorAgent:
    """Routes requests to specialized agents"""
    def execute(self, user_request: str):
        response = client.messages.create(
            model="claude-sonnet-5-5",
            max_tokens=1024,
            system="""You coordinate platform integrations. Route requests to the appropriate specialist:
- CRM: Contact records, opportunities, accounts, sales pipeline
- Marketing: Campaigns, lead nurturing, email sequences, scoring
- Messaging: Notifications, alerts, team communication""",
            messages=[
                {"role": "user", "content": user_request}
            ],
            tools=[delegate_to_crm, delegate_to_marketing, delegate_to_messaging]
        )
        return response

This pattern mirrors effective professional collaboration, where specialists with tools matched to their roles collaborate more effectively than generalists attempting to maintain expertise across all domains. However, specialization introduces routing complexity. The orchestrator must correctly classify requests and delegate to the right agent, and misrouting leads to poor results. Maintaining multiple specialized agents also increases prompt maintenance overhead. Specialization works best when domains are clearly separable and routing decisions are unambiguous.

Outgrowing single-agent architectures

Three signals show a single agent has been outgrown: it approaches its context limits, it manages too many tools, or its work splits into parallelizable subtasks.

Approaching context limits. If an agent routinely uses large amounts of context and performance is degrading, context pressure may be the bottleneck. Note that recent advances in context management (such as compaction) are reducing this limitation, allowing single agents to maintain effective memory across much longer horizons.

Managing many tools. When an agent has 15-20+ tools, the model spends significant context and attention understanding its options. Before adopting a multi-agent architecture, consider using the Tool Search Tool, which lets Claude dynamically discover tools on-demand rather than loading all definitions upfront. This can reduce token usage by up to 85% while improving tool selection accuracy.

Parallelizable subtasks. When tasks naturally decompose into independent pieces (research across multiple sources, tests for multiple components), parallel subagents can provide substantial speedups.

These thresholds will shift as models improve. Current limits represent practical guidelines, not fundamental constraints.

Context-centric decomposition

Context-centric decomposition means dividing work between agents by the context each piece needs, not by the type of work. When adopting a multi-agent architecture, the most important design decision is how to divide work between agents. We've observed that teams frequently make this choice incorrectly, leading to coordination overhead that negates the benefits of multi-agent design.

The key insight is to adopt a context-centric view rather than a problem-centric view when decomposing work.

Problem-centric decomposition (often counterproductive). Dividing by type of work (one agent writes features, another writes tests, a third reviews code) creates constant coordination overhead. Each handoff loses context. The test-writing agent lacks knowledge of why certain implementation decisions were made and the code reviewer lacks the context of exploration and iteration.

Context-centric decomposition (usually effective). Dividing by context boundaries means an agent handling a feature should also handle its tests, because it already possesses the necessary context. Work should only be split when context can be truly isolated.

This principle emerges from observing failure modes in multi-agent systems. When agents are split by problem type, they engage in a "telephone game," passing information back and forth with each handoff degrading fidelity. In one experiment with agents specialized by software development role (planner, implementer, tester, reviewer), the subagents spent more tokens on coordination than on actual work.

Effective decomposition boundaries include:

  • Independent research paths. Investigating "market trends in Asia" versus "market trends in Europe" can proceed in parallel with no shared context.
  • Separate components with clean interfaces. With a well-defined API contract, frontend and backend work can proceed in parallel.
  • Blackbox verification. A verifier that only needs to run tests and report results does not require implementation context.

Problematic decomposition boundaries include:

  • Sequential phases of the same work. Planning, implementation, and testing of the same feature share too much context.
  • Tightly coupled components. Components requiring constant back-and-forth belong in the same agent.
  • Work requiring shared state. Agents that would need to frequently synchronize understanding should remain together.

What are the main multi-agent architecture patterns?

Most multi-agent architectures follow one of five coordination patterns: generator-verifier, orchestrator-subagent, agent teams, message bus, and shared state.

PatternHow it coordinatesUse when
Generator-verifierA generator and a verifier loop until the output is accepted.Quality-critical output with explicit evaluation criteria.
Orchestrator-subagentA lead agent plans and delegates, and each subagent ends after one bounded task.The task breaks down clearly.
Agent teamsA coordinator assigns work to teammates that persist across assignments.Parallel, independent, long-running subtasks.
Message busAgents publish and subscribe through a router.Event-driven pipelines with a growing set of agents.
Shared stateAgents read and write a shared store directly, with no central coordinator.Collaborative work where agents build on each other's findings.

The verification subagent pattern

One multi-agent pattern that consistently works well across domains is the verification subagent. This is a dedicated agent whose sole responsibility is testing or validating the main agent's work.

It's worth noting that more capable orchestrator models (like Claude Opus 4.5) are increasingly able to evaluate subagent work directly without a separate verification step. However, verification subagents remain valuable when using less capable orchestrators, when verification requires specialized tools, or when you want to enforce explicit verification checkpoints in your workflow.

Verification subagents succeed because they sidestep the telephone game problem. Verification requires minimal context transfer by nature, so a verifier can blackbox-test a system without needing the full history of how it was built.

Implementing a verification subagent

The main agent completes a unit of work. Before proceeding, it spawns a verification subagent with the artifact to verify, clear success criteria, and tools to perform verification.

The verifier does not need to understand why the artifact was built as it was. It only needs to determine whether the artifact meets the specified criteria.

from anthropic import Anthropic

client = Anthropic()

class CodingAgent:
    def implement_feature(self, requirements: str) -> dict:
        """Main agent implements the feature"""
        messages = [
            {"role": "user", "content": f"Implement: {requirements}"}
        ]
        response = client.messages.create(
            model="claude-sonnet-5-5",
            max_tokens=4096,
            messages=messages,
            tools=[read_file, write_file, list_directory]
        )
        return {
            "code": response.content,
            "files_changed": extract_files(response)
        }

class VerificationAgent:
    def verify_implementation(self, requirements: str, files_changed: list) -> dict:
        """Separate agent verifies the work"""
        messages = [
            {"role": "user", "content": f"""
Requirements: {requirements}
Files changed: {files_changed}

Run the test suite and verify:
1. All existing tests pass
2. New functionality works as specified
3. No obvious errors or security issues

You MUST run the complete test suite before marking as passed.
Do not mark as passing after only running a few tests.
Run: pytest --verbose
Only mark as PASSED if ALL tests pass with no failures.
"""}
        ]
        response = client.messages.create(
            model="claude-sonnet-5-5",
            max_tokens=4096,
            messages=messages,
            tools=[run_tests, execute_code, read_file]
        )
        return {
            "passed": extract_pass_fail(response),
            "issues": extract_issues(response)
        }

def implement_with_verification(requirements: str, max_attempts: int = 3):
    for attempt in range(max_attempts):
        result = CodingAgent().implement_feature(requirements)
        verification = VerificationAgent().verify_implementation(
            requirements,
            result['files_changed']
        )
        
        if verification['passed']:
            return result
        
        requirements += f"\n\nPrevious attempt failed: {verification['issues']}"
    
    raise Exception(f"Failed verification after {max_attempts} attempts")

Where verification subagents work

Verification subagents are effective for:

  • Quality assurance. Running test suites, linting code, validating outputs against schemas.
  • Compliance checking. Verifying documents meet policy requirements, checking outputs against rules.
  • Output validation. Confirming generated content meets specifications before delivery.
  • Factual verification. Having a separate agent verify claims or citations in generated content.

The early victory problem

The most significant failure mode for verification subagents is marking outputs as passing without thorough testing. The verifier runs one or two tests, observes them pass, and declares success.

Mitigation strategies include:

  • Concrete criteria. Specify "Run the full test suite and report all failures" rather than "make sure it works."
  • Comprehensive checks. Require the verifier to test multiple scenarios and edge cases.
  • Negative tests. Direct the verifier to attempt inputs that should fail and confirm they do.
  • Explicit instructions. The instruction "You MUST run the complete test suite before marking as passed" is essential. Without explicit requirements for comprehensive validation, verification agents take shortcuts.

Choosing between single-agent and multi-agent systems

Multi-agent systems are powerful, but not universally appropriate. Before adding the complexity of multiple coordinated agents, confirm that:

  1. Genuine constraints exist that multi-agent solves, such as context limits, parallelization opportunities, or need for specialization.
  2. Decomposition follows context, not problem type. Group work by what context it requires, not by what kind of work it is.
  3. Clear verification points exist where subagents can validate work without requiring full context.

Our advice? Start with the simplest approach that works, and add complexity only when evidence supports it.

This is the first in a series of posts on multi-agent systems. For more on single-agent patterns, see Building effective agents. For context management strategies, see Effective context engineering for AI agents. For a deep dive into how we built our multi-agent research system, see How we built our multi-agent research system.

Acknowledgements

Written by Cara Phillips, with contributions from Paul Chen, Andy Schumeister, Brad Abrams, and Theo Chu.

Transform how your organization operates with Claude

Get the developer newsletter

Product updates, how-tos, community spotlights, and more. Delivered monthly to your inbox.

Please provide your email address if you'd like to receive our monthly developer newsletter. By submitting, you acknowledge the Anthropic Privacy Policy(opens in new tab) and can unsubscribe at any time.