Building verification loops in Claude Code with skills

How to turn your manual checks into skills, so Claude closes its own feedback loop.

  • ProductClaude Code
  • AuthorDelba de Oliveira
  • DateJuly 22, 2026
  • Reading time5 min
  • Share

Most agentic coding sessions follow a loop: you ask for a change, Claude gathers context, takes action, verifies the results, and if needed, loops back to gather additional context.

Verification is how agents check their work before responding. Claude already does some of this from observing the deterministic signals in your codebase, including type checkers, linters, tests, and runtime errors. Whatever Claude can't infer becomes the steps you take to manually check a feature.

These manual steps, however, can be transformed into verification loops. In Claude Code, a verification loop is an iterative process where Claude checks and attempts to fix the work.

diagram of the agentic loop: 1. gathering context, 2. taking action, 3. verifying results.
The agentic loop: 1. gathering context, 2. taking action, 3. verifying results.

In this article, we cover the most common types of verification loops and show you what we use inside Anthropic. Then we’ll show how to encode the manual checks you already do as skills, so Claude can close its own feedback loop and you can work on something else while it iterates.

New to agent loops? Start with getting started with loops.

What is a verification loop?

A verification loop is a repeating cycle where an AI agent checks its own work — running tests, linters, or custom checks — and fixes what fails before moving on. In Claude Code, verification loops can be packaged as skills, so every session applies the same checks automatically instead of relying on a human to remember them.

Built-in verification loops

Before diving into designing custom verification loops, it can be helpful to understand the built-in support Claude has for a number of different verification loops. Common features and approaches include:

  • /verify skill: builds, runs, and observes the changes in your application.
  • Toolchain: Claude aims to catch and act on error codes and warnings from any tool you provide such as a linter. A good practice is to list your exact build and test commands in CLAUDE.md so Claude doesn't have to infer them.
  • Code Review (research preview): A managed multi-agent service that runs an automated review pass on PRs in the repos you enable. You can manually fix the finding and push, or close the loop by commenting @claude on the finding (if you’ve already set up and configured GitHub Actions, below).
  • GitHub Actions: Define a job that invokes Claude with a verification skill, and the same checks you run locally fire on every push or PR.
  • Spec validation: A skill that helps verify each change against a markdown spec in the repo and looks to fix violations.
  • Rubrics in Claude Managed Agents (beta): A managed agentic service that allows you to verify outcomes against a rubric using a separate grader agent. Failures loop back for rework automatically.

Writing verification loops

When you have an existing project and you find yourself making the same small corrections every time Claude implements a new feature for you, it’s time to turn those steps into your own custom verification loop. The first step is to write down everything that you find yourself doing every time

The same goes if you're starting a new project and need to figure out how the project should behave. Write the best-practices version in plain English, the way you'd hand it to a new teammate on day one.

If you're struggling to articulate the verification check itself, ask Claude for best practices first and edit from there. Your version probably differs on a few specific points, and those differences are exactly what you want to capture.

Pro tip: The check doesn't have to be qualitative to belong here. "Reject any migration that drops a column without a backfill step" is a deterministic rule no generic linter will catch but a project-specific one will. Anything you keep having to enforce by hand as a manual check qualifies for capture as a loop.

Make it a skill

The most common way to encode repetitive steps into a verification loop is to write it as a skill, and the fastest way to create a skill is to install the skill-creator plugin and let Claude interview you:

Example:

/skill-creator Create a skill for verifying frontend changes end-to-end. Interview me about my workflow.

You can also hand-write a skill by dropping a markdown file in .claude/skills/ inside your project. The simplest possible verification skill is a few lines of frontmatter plus a body:

# .claude/skills/verify-log-hygiene/SKILL.md
---
name: verify-log-hygiene
description: Check that error logs include the request ID and never
  include the request body. Use when the diff touches error handling
  or logging.
allowed-tools: [Read, Edit, Grep]
---
Read the error-handling paths in the current diff.

For each log call on an error path, confirm it includes the request ID
and does not pass the request body, headers, or any user-supplied payload.

Report each violation with file:line, then fix it: add the request ID
where it's missing and strip the payload from the log call.

The full schema and the philosophy behind it are in our complete guide to building skills.

Match the check to where it runs

The next thing to determine will be how the verification loop kicks off: standalone, embedded, chained, or tied to PR.

Standalone

You invoke it deliberately, after the artifact exists. A standalone skill earns its place for cross-cutting checks that don't apply every time: a pre-commit security scan, a pre-PR accessibility audit, license-header verification across a repo. Anything you want available across many workflows but don't want firing on every code change.

The cost is that each invocation is still a turn you have to remember to take. The signal that you've outgrown standalone is when you're running it after every change. At that point, the procedure has earned a permanent home: embed it or chain it.

Embedded

Fires automatically as part of the producing skill. The check belongs to one specific workflow, and the workflow now runs it without you asking.

The simplest version is a one-line append to the producing skill's body:

# .claude/skills/scaffold-component/SKILL.md
---
name: scaffold-component
description: Scaffold a new React component under src/components/, including the component file, its co-located test, and an index export. Use when the user asks to create a new component.
allowed-tools: [Read, Write, Edit, Bash, Glob]
---

# Scaffold a new React component

Given a component name (PascalCase), create the following under `src/components/<Name>/`:

1. `<Name>.tsx`: function component with a typed props interface and a default export.
2. `<Name>.test.tsx`: React Testing Library test that renders the component and asserts it mounts without throwing.
3. `index.ts`: re-export the default and any named exports.

Follow the patterns in `src/components/Button/` as the reference. Match the import alias style (`@/components/...`) used throughout the codebase.

# code continues...

After creating the component file, run eslint on it and
address any errors before reporting completion.

Verify the embed works by invoking the skill on a fresh task and confirming the new step runs as part of the output. If it doesn't, the skill's description or earlier instructions aren't pulling the appended check in.

Embedded only works on skills you can edit: ones you wrote yourself, or ones installed at a project level where the SKILL.md file is under your control. Built-in skills and plugin-managed skills (the kind that get overwritten on update) are off-limits for this pattern; for those, chain instead.

Skip embedded for checks that span workflows; those want standalone, so you can invoke them from any context.

Chained

One skill calls another at its end, and several verified handoffs run end-to-end.

Members of Anthropic's Claude Code team use this pattern in their day-to-day: /code-review hunts for bugs, /simplify cleans up the diff, a /verify skill confirms end-to-end behavior, and a custom /design skill checks against guidelines in a DESIGN.md file if the change touched UI.

Chaining is also how you add verification to a skill you can't modify: build a custom wrapper skill that invokes the original, then invokes your verification skill, as depicted below:

# .claude/skills/safe-refactor/SKILL.md
Run /simplify on the current diff first.
When /simplify finishes, invoke /verify-no-public-api-changes.

What started as a habit ("I always run /verify after /simplify") becomes a contract ("/simplify always runs /verify when it finishes"). The chain runs the whole dev cycle on its own. You only step in when something escalates back to you.

You can skip chaining when the steps are independent enough that you sometimes want to run one without the others; chaining trades flexibility for automation. Chained verification loops can increase token spend, so it's best to test these loops before deploying them broadly.

On every PR

Once the chain is solid for your own changes, the same procedure can run on every PR. A teammate's change passes the same gates yours did, whether they remembered to invoke the chain or not. The infrastructure is the same kind of thing as the chain you already wrote, one step further along: the same skills, the same rubrics, the same standards, applied without depending on the author's diligence.

This is where verification stops being personal infrastructure and becomes team infrastructure. The check you wrote down to save yourself two minutes a week is now saving everyone two minutes a week, on every change. Hold off on PR-wide gates while the chain is still in flux; every adjustment becomes a team-visible event.

Once you have the process down, you’re ready to expand your loop engineering. The verification loop creation process is consistent, no matter what you’re automating or in what environment:

  1. Pick the manual follow-up you did most often this week.
  2. Try out the built-in /verify skill first and see if it helps your process.
  3. Write the procedure in plain English, the way you'd hand it to a new teammate on day one.
  4. Hand it to skill-creator, or drop the markdown file in .claude/skills/ yourself.
  5. Invoke it on a new task and confirm the check runs as part of the output, iterate if needed.
  6. Experiment with skill chaining to create an end-to-end verification flow.

The more you can encode for Claude to follow, the more often Claude's response will land closer to what you want on the very first try. The corrections you no longer have to fiddle with now free up your attention for the individual and exclusive work that no skill can write down for you.

Get started with verification loops in Claude Code.

This article was written by Delba de Oliveira, a member of the Claude Code team.

Transform how your organization operates with Claude

Get the developer newsletter

Product updates, how-tos, community spotlights, and more. Delivered monthly to your inbox.

Please provide your email address if you'd like to receive our monthly developer newsletter. You can unsubscribe at any time.