The evolution of agentic surfaces: building with Claude Managed Agents

As model intelligence and agentic harnesses evolve, Anthropic's Claude Managed Agents allows teams to build and deploy agents in production environments reliably at scale. Here’s why and how teams are using it.

Getting an agent into production takes more than a good prompt. The agent needs somewhere to run the code it writes, credentials to reach your data, observable sessions, and infrastructure that scales with usage. On the Applied AI team, we work at the intersection of product, research, and the customers building on Claude—and we see the same pattern repeatedly: infrastructure is what separates a prototype from a production agent. All too often, teams burn development cycles on security, state management, permissioning, and harness tuning.

Claude Managed Agents, our suite of composable APIs for building and deploying production-grade agents, pairs an agent harness tuned for performance with production infrastructure, allowing teams to go from prototype to launch in days rather than months. In this post, we'll cover the evolution of Anthropic’s agentic building blocks, why we built Claude Managed Agents, and how teams are using it in production today.

Evolving the agent architecture

When we opened up Claude to developers in 2023, the API was deliberately simple: tokens in, tokens out. You sent a prompt, Claude returned a completion, and you built the harness and underlying infrastructure.

The API grew steadily richer over the years, but the contract underneath never changed: one request, one model turn, and your application decides what happens next. For a long time, that was enough. Summarizing a document, classifying a support ticket, rewriting a block of text—the kind of work that fits comfortably in a single turn.

Over time, however, the tasks people wanted to hand off stopped fitting. They wanted Claude to carry a task all the way through, look something up, act on it, see what changed, and decide what to do next. And they wanted it to operate in the systems their work already ran on, like a codebase, internal wiki, or ticketing system.

With the API, turning Claude into an agent meant building your own loop: ask the model what to do, run the tool, feed the result back, and repeat. You were responsible for building and deploying the agent scaffolding, which may need tuning as models evolve. For agents that require full customization, this approach makes sense. For agentic workloads that are more predictable and less complex, optimizing harnesses as models and products evolved became tedious.

Claude Code, the agentic coding tool we launched in 2025 that lets Claude interact directly with your codebase, contained our own version of that harness: the loop, tool execution, subagents, context management, and rich capabilities that made it an effective agent. Developers naturally wanted similar harness machinery for their own agents across various domains.

To enable teams to build agents on top of the Claude Code harness, we released Claude Agent SDK. Claude Agent SDK gives developers tools to build their own agents on the same machinery that runs Claude Code instead of maintaining a homegrown loop. For a lot of teams, this is when agents became practical: the harness arrived already tuned for Claude with infrastructure primitives and it kept improving as Claude Code did.

Even with a harness, though, deploying agents in production environments can be challenging for several reasons:

  • Hosting and scaling. Where does the agent run, how long can a process stay alive for a multi-hour task, and what scales it when usage grows?
  • Session management. Where does an agent's history and progress live? Can a run survive an interruption and resume unencumbered? Can you go back and inspect what happened in previous sessions?
  • Filesystem management. Doing real work means producing artifacts: editing code, writing files, building outputs. Where does the agent get a workspace to act on, and what happens to that workspace between runs?
  • Execution isolation. The code Claude writes has to execute somewhere. What's the blast radius if it's wrong, and what boundary would you actually trust in production?
  • Credentials. The agent needs access to your systems. How does it get that access without exposing proprietary information to the code it generates?
  • Observability. When an agent works autonomously for an hour and does something surprising, can you reconstruct every step it took?

With the Agent SDK, many elements of the aforementioned production infrastructure are provided through Claude Code’s machinery. The agent gets a real filesystem to work in, session state is persisted locally or on external storage, and observability is exportable through OpenTelemetry into whatever monitoring stack you already run.

However, as teams increasingly built agents that moved out of local development into production, they needed a way to deploy them at scale and with managed infrastructure. And as models and their surrounding harnesses become more advanced–running longer, executing more code, touching more systems, and taking more actions– scaling, security, and sandboxing became more challenging.

Several of these hurdles stem from a common architectural choice: agent harnesses often run inside the same container as the filesystem it works on. A container has to spin up (paying a startup cost) before Claude can think, the agent along with code execution lives right next to your credentials, and when the container dies, the run dies with it.

Managed Agents solves these problems by decoupling the brain from the hands. The harness that calls Claude runs separately from the sandbox where code executes, and the session–an append-only log of every model call, tool call, and result–connects the two. Claude can start reasoning before any container exists, the sandbox stays far away from your credentials, and a whole run can be reconstructed from its session at any point.

When and why to use Claude Managed Agents

When building with Managed Agents, users define the task, the tools, and the guardrails, and Anthropic runs the agent on our infrastructure and handles the agentic loop underneath: how to give an agent an execution environment to call tools, how to recover when something fails, multi-agent orchestration, and more.

When the harness doesn’t evolve alongside model intelligence, the agent breaks down. On Claude Sonnet 4.5, an agent would rush to finish as it neared the end of its context, cutting work short rather than using the room it had left—a pattern called "context anxiety." Our fix was to add context resets to the harness, baking in an assumption that Claude needed help staying coherent near the limit. That assumption didn't survive the next model. On Claude Opus 4.5, the behavior was gone, and the resets we'd added were just overhead.

For most organizations, maintaining a harness is overhead that doesn't differentiate their product. Harnesses have to be tuned for certain model behaviors; primitives like compaction, tool execution, and caching works differently on Claude than other models. With Claude Managed Agents, the harness evolves alongside the model, allowing teams to focus on what will differentiate their agents: context management and domain expertise.

To enable developers to configure the context and tools necessary to build effective agents, Managed Agents is built around three primary resources: agents, environments, and sessions. An agent is a configuration: a model, a prompt, a set of tools, and the guardrails around them. An environment is the execution context the agent runs in: the sandbox container, its networking rules, and the packages pre-installed in it, hosted on our cloud or on infrastructure you control. Each run is a session, which pairs an agent with an environment and gets its own isolated sandbox instance. Sessions persist their full event history, sandbox state, and outputs server-side, so long-running work can pause, resume cleanly, and be traced step by step after the fact. With Managed Agents, you can define an agent and an environment once, then run many sessions against the same configuration as your workload grows.

Building for production and scale on Managed Agents

Within Applied AI, we see agents go from prototype to production both inside Anthropic and across our customers’ systems, across coding, finance, support, legal, and a dozen other domains. This gives us a clear view of what separates a demo from a production-ready agent and where teams often get stuck.

Below, we share the most common reasons to build on a managed service like Claude Managed Agents:

1. Credentials are kept out of the sandbox. When everything runs in one container, the code Claude generates sits right next to your credentials, so prompt injections could lead the model to leak a token by convincing the model to read its own environment. We can protect against this by setting up robust guardrails within the same container, but decoupling the architecture enables a much more secure approach by keeping credentials out of the sandbox entirely. Tokens for tools like MCPs, CLIs, and GitHub repos live in a separate vault, and a proxy fetches them and decrypts them only on demand. Managed Agents provides Vaults that handle credentials out-of-the-box, so you don’t need to run your own secret store, transmit tokens on every call, or lose track of which end user an agent acted on behalf of. Vault credentials are protected with envelope encryption before storage, and retrieval requires a signed request token for verification.

2. Lower latency from eliminated sandbox overhead. Latency is a metric that is top-of-mind for many enterprise teams, since users acutely feel when they’re waiting for Claude to respond. Without the Managed Agents architecture, a container has to be spun up for every session, even the ones where the agent only needs to think and never runs a tool. That setup time is wasted, and the user feels it as a delay before the first response. With Managed Agents, Claude begins reasoning immediately while the environment spins up in parallel, and sessions that never run a tool skip the container entirely. This means the user sees the first token without waiting on container startup, and the environment is ready by the time the agent needs to run something. In our testing, that cut the time-to-first-token by roughly 60% in the median case (p50) and by over 90% in the slowest cases (p95).

3. Reliable, persistent sessions that enable session management, observability, and memory. Instead of request/response, Managed Agents thinks in terms of events. A session is an ongoing stream of events: every model call, tool call, and result, are appended to a log that lives outside the process running the agent. With this architecture, you get real-time updates as events stream in while the agent works, and you can resume any session later with no database or save-points to manage. History is preserved between interactions unless you delete the session, and when a session goes idle its container is checkpointed so you can pick up cleanly from where it paused. And because the whole run is already a record of events, observability and memory come with it: the Claude Developer Console offers a native visual timeline view of your agent sessions, and a debugging experience that allows you to examine any transcript in-depth. Managed Agents also comes with features like Memory and Dreaming that also use this session durability. Dreaming is a scheduled process that reviews your agent sessions and memory stores, extracts patterns, and curates memories so your agents improve over time. Dreaming refines memory between sessions so that it can improve from recurring mistakes and user preferences by reading from the persistent session logs.

4. Flexibility in Anthropic-managed or self-hosted cloud containers. By default, with Managed Agents, you can delegate both orchestration and tool execution to Anthropic-managed cloud containers. This makes hosting and scaling simple and easy, delivering a faster path to production. Because the brain is decoupled from the hands in Managed Agents, the hands can live anywhere, including inside your Virtual Private Cloud (VPC). Thus, we also offer self-hosted sandboxes for teams that want control over tool execution, so the agent’s code, filesystem, and network egress never leave their environment. We also provide MCP tunnels, which let you connect Claude to Model Context Protocol (MCP) servers that run inside your private network. So self-hosted sandboxes control where the agent’s code executes, and MCP tunnels control how Anthropic reaches MCP servers in your network, giving you the ability to control exactly what stays inside your boundary.

The built-in observability console for Claude Managed Agents records every event, so you can scrub the timeline, open any step, and read its raw payload.

Beyond these features, additional capabilities include outcomes that let an agent grade its own work against a rubric, multiagent orchestration, permission policies, and webhooks. Learn more here.

How customers are building on Managed Agents today

Across industries, customers are already shipping agents in production with Claude Managed Agents. Here are a few examples:

  • Notion runs its Custom Agents on Managed Agents: teams assign work to Claude straight from a task board, Claude picks up the docs, meeting notes, and connected data around each task, and the finished code, decks, and sites land back in the workspace for review. Dozens of tasks run in parallel, and their team has described an early prototype turning roughly twelve hours of work into twenty minutes.
  • Rakuten used Managed Agents to ship specialist agents across product, sales, marketing, and finance, each live within about a week.
  • Sentry paired its Seer debugging agent with a Claude agent that writes the patch and opens the PR, built in weeks instead of months by a single engineer.
  • Asana built AI Teammates that pick up tasks inside projects, and Atlassian put developer agents into Jira workflows.

Getting started with Claude Managed Agents

We built Managed Agents to make it as easy as possible to spin up agents through Claude Code and the Claude Developer Console at platform.claude.com. The Console’s quickstart, for example, lets you start from an agent template or describe an agent in plain language, then turn it into a production-ready agent you can secure and deploy in minutes.

The agent quickstart at platform.claude.com: start from a template or describe what you want to build.
A few steps later: the agent is created, the environment is configured, and a session is live. The console streams the run as it happens.

In Claude Code, the /claude-api skill is provided by default and provides Claude with detailed, up-to-date reference material for building applications on Claude Managed Agents. We highly recommend that you utilize it for the best practices on setting up your Managed Agents application. Get started by running /claude-api managed-agents-onboard for an interview-driven walkthrough for setting up a new Managed Agent from scratch.

The future of building managed agents

As teams share what they’re building with Managed Agents, we see that the time they used to spend on production infrastructure now goes to what differentiates their agents: managing context and tailoring the experience to users. Now, when a new model comes out, you update your agent to use it, rerun your evals, and ship the improvement without touching the architecture underneath.

We’re excited to see what you build.

Get started with Claude Managed Agents.

This article was written by Gagan Bhat and Isabella He, Members of Technical Staff on Anthropic’s Applied AI team. They'd like to thank Hema Thanki, Jess Yan, and Molly Vorwerck for their contributions.

Transform how your organization operates with Claude

Get the developer newsletter

Product updates, how-tos, community spotlights, and more. Delivered monthly to your inbox.

Please provide your email address if you'd like to receive our monthly developer newsletter. You can unsubscribe at any time.