How Carta Healthcare gets AI to reason like a clinical abstractor

Inside a clinical data abstraction platform processing 22,000 surgical cases a year—and how the team reached 99% accuracy by getting context engineering right.

‍

  • Product Claude Platform
  • Date April 8, 2026
  • Reading time 5 min
  • Share

In our new series, How startups build with Claude, we highlight how hypergrowth organizations are transforming their industries with AI. In this article, we share engineering lessons learned behind the creation of Lighthouse, Carta Healthcare's clinical data abstraction platform, and why context engineering matters as much as model capability when you’re building AI-powered systems at scale.

The quick pitch
NameCarta Healthcare
Founded2017
CEOBrent Dover
StackClaude in Amazon Bedrock
Growth10x growth in the last 3 years, supporting 125+ hospitals

Clinical registries collect standardized data on patients who share a common diagnosis, procedure, or condition. Hospitals submit to registries to benchmark outcomes, identify gaps in care, and drive quality improvement, but registries are only as valuable as the data that feeds them, and producing that data is harder than it looks.

Turning patient records into registry-ready data is called clinical data abstraction. Trained abstractors read through charts, interpret physician notes, reconcile conflicting documentation, and apply clinical judgment where the record isn't clear. A routine case can take 60 minutes; a complex one can take five or six hours. For a large health system, that adds up to more than 11,000 hours of skilled labor annually for a single registry program.

Traditional automation tools haven't been able to close the gap. Rules-based systems and NLP can handle predictable documentation, but clinical language rarely is. The same finding might appear as a structured field at one hospital and buried free-text at another. Edge cases multiply, context matters, and the cost of getting it wrong isn't a bad recommendation—it's flawed quality data that undermines the registry entirely.

That gap is exactly what Carta Healthcare, a clinical data management solution, built software to close at scale. Their platform, Lighthouse, uses Claude to reason across clinical documentation the way a trained abstractor would.

What they discovered in the process reshaped their approach and offered a blueprint for any team trying to get AI from pilot to production.

From rules-based extraction to clinical reasoning

The questions registry abstractors answer aren't simple lookups in a database.

For example, answering the question "what was the most recent glucose before the procedure?" requires knowing the exact procedure start time, then finding a lab value that precedes it. "Was aspirin prescribed at discharge?" requires distinguishing between a medication ordered for a patient to take home versus one administered during their stay.

The obvious approach is to automate those judgments with rules: map how clinicians document specific findings, build extraction logic around those patterns, and scale from there. But clinical documentation isn't consistent enough for that approach to work. The same clinical finding gets documented in a structured field at one hospital and as free-text in a clinical note at another.

Carta Healthcare’s early systems used natural language processing (NLP) to extract registry data automatically. Pattern recognition, it turned out, can't replicate clinical judgment.

"That's where Carta Healthcare started years ago with NLP, and it's exactly why we moved to LLMs," says Hannah Glaser, Applied AI Applications Manager at Carta Healthcare.

Getting reasoning right is critical as three abstractors can review the same cardiac case and reach different but defensible answers. Physician notes point one way, imaging studies another. The right answer requires weighing both, and that's not a problem you can rule your way out of.

"What an AI system needs to understand is what a trained clinical abstractor understands: how to read clinical language in context, weigh conflicting evidence across documents, apply temporal logic relative to specific procedure dates, and handle ambiguity," Glaser says. "If weight was assessed after the procedure, a skilled abstractor knows that doesn't count as a pre-procedure weight, and the system needs to know that too.”

Carta Healthcare evaluated several models before settling on Claude.

“No other model we evaluated showed the same capability for understanding and interpreting clinical documentation,” says Glaser.

Building the right context

Every data point Lighthouse extracts needs different source documents, a different time window, and a different amount of context to answer correctly.

This is the core challenge of context engineering: an AI agent's performance isn't determined solely by the model. It's determined by what the model is given to work with. The best prompt in the world underperforms if it's fed incomplete, unordered, or poorly scoped information. Getting context right—what to include, what to exclude, and in what sequence—is the engineering work that separates a prototype from a production system.

Take pre-procedure weight. The requirement isn't "find a weight in the record." It's "find a weight documented before a specific procedure start time." The most recent weight may have been recorded two days after the operation. That value is inadmissible.

Carta Healthcare’s system incorporates patient-specific context at runtime so Claude has a precise time boundary for each question. The prompt for pre-procedure glucose specifies the procedure start time and asks for the most recent glucose before that moment. Without that specificity, even a strong model is working from incomplete information that any trained abstractor would catch immediately.

“The hardest problems we solved weren't about building a perfect prompt, they were about context construction,” says Matthew Mazzanti, Software Engineering Manager at Carta Healthcare. For Carta Healthcare’s team, the hard work was building the pipeline that assembles the right information at runtime—the right documentation, the right timeframe, the right priority order.

“Integrating, organizing, and surfacing the right data at the right time is the real work. A perfectly written prompt with bad context gives bad answers. A straightforward prompt with the right context delivers the results you need," says Mazzanti.

Glaser's advice for teams in the same position? Start by asking whether you're giving the model what it needs to reason, or asking it to figure things out from whatever's available.

"When something underperforms, you can trace it back to a specific prompt, a context issue, or a retrieval gap rather than staring at an aggregate score wondering what went wrong," says Mazzanti. "Build your evaluation framework early, make it granular, and design it to isolate variables. Skip this, and you'll spend more time debugging than building."

At one large health system, Lighthouse processed over 22,000 surgical cases annually across 14 hospitals, with inter-rater reliability reaching 98-99%, the industry's standard measure of abstraction accuracy.

Keeping clinical expertise in the loop

Once context construction is solid, the people who understand clinical documentation best can start shaping how the system behaves.

Building trust with abstractors came down to transparency. Lighthouse isn't a black box. For every data point it extracts, abstractors see the supporting evidence and Claude's rationale. They can validate findings and exercise clinical judgment rather than accepting outputs.

From there, prompting becomes the mechanism through which clinical expertise directly shapes how Claude reasons. When an abstractor finds that a specific registry data point isn't being extracted correctly, her explanation of why—the edge cases, the documentation patterns, what the prompt is missing—becomes a direct input to how Claude handles that field.

By prioritizing context engineering early on, Carta Healthcare turns that explanation into a revised prompt and ships it the same day.

"Our clinical abstractors regularly hand us long explanations of how a specific data point works in practice," Glaser says. "Instead of spending weeks translating that into data science models and custom code, we use that feedback directly in the prompts. What used to take months of engineering and QA per registry now ships in a week."

As one of Carta Healthcare’s abstractors put it: "Lighthouse doesn't replace my judgment. It enhances it."

To learn more, read Carta Healthcare's full story. ‍

Transform how your organization operates with Claude

Get the developer newsletter

Product updates, how-tos, community spotlights, and more. Delivered monthly to your inbox.

Please provide your email address if you'd like to receive our monthly developer newsletter. You can unsubscribe at any time.