Zero risk isn't the job: a CISO's guide to agentic AI

Anthropic's Deputy CISO, Jason Clinton, shares his team's lessons learned adopting agentic AI, and the risk assessment framework they've developed for building and deploying agents securely.

Security leaders are being asked to approve agentic AI use cases that did not even exist a few months ago. Boards want to know whether any of it is governed, and somewhere in your organization, an employee has already connected an agent to something without telling you.

Saying “no” to these requests produces shadow adoption, which has zero telemetry and generally no off switch. Saying “yes” without controls produces incidents, and the first serious agent incident at your company will set your AI program back.

A CISO’s responsibility in the age of agentic AI is not to achieve zero risk. Instead, our jobs are to make agentic risk legible and bounded. This way, we can deliberately accept what we can manage, so the business moves on our terms instead of around us.

In this article, I share our framework for evaluating agents for security risk, explain what “bounded” means in practice, and preview where our work is headed.

External risk from AI versus internal risk in the post-Mythos era

In an earlier blog post, my colleagues and I shared how AI is collapsing the time between a vulnerability existing and a working exploit, highlighting how organizations can mitigate these risks. In the coming months, we expect that vast numbers of bugs that have sat unnoticed in code, sometimes for years, will be found by AI models and chained into working exploits. Frontier models like Claude Mythos Preview and Claude Mythos 5 are already finding serious vulnerabilities that years of human review missed, including in OpenBSD, the Linux Kernel and Mozilla Firefox.

These are serious risks to any GRC program. Mitigating and closing vulnerability gaps, as well as for preparing for the coming wave of exploits, should be a top priority. For this topic, we have prepared a separate doc: Preparing your security program for AI-accelerated offense. We’ll focus on internal risks for this guide.

Governing internal risks

For many organizations, the most likely threat vector for agentic systems is a data leak enabled by connecting disparate systems through personal agents with insufficient oversight. Another concern is prompt injection: an attacker hides instructions inside content the agent reads, and the agent follows the attacker instead of the user. Any agent that touches untrusted content could then be exposed, depending on how robust the defenses of the model are. As models grow increasingly capable, they’re getting meaningfully better at resisting injection. While attack success rates keep falling, they’re not zero. There are many concerns outside of these two examples, and the deluge of new classes of concern can seem overwhelming.

Four questions to assess agentic AI risk

When an agentic use case reaches our review process, we assess its risk by asking four questions:

  1. What untrusted content does it ingest? Untrusted means anything an attacker could plausibly write or alter, including outside email, the open web, third-party documents, or public repositories. If the answer is "nothing," the agent-specific risk is near zero and you should move quickly.
  2. What actions can it take, and on whose behalf? Read-only is a different concern from read/write. Tool calls, code execution, and network egress each widen the aperture. Every action happens under some identity, and you need to know whose.
  3. What is the blast radius if it is misaligned? Scope X severity is the quick calculation: did the bad actor or alignment incident have access to one file or the whole org? Would it be an anomaly, an annoyance, a data exposure, or a true incident?
  4. What observability do I have? Can you tell agent actions from user actions? Does it land in your SIEM?

The four answers to these questions give you a picture of your risk, but the principle of least agency tells you what to do with it: grant the narrowest capability that still completes the task (see our Zero Trust for AI Agents white paper to learn more). Our default posture at Anthropic is admin-paced rollout: enable a small group, watch the telemetry, and then expand access. Apply these questions to a new paradigm for thinking about risky agentic systems.

An agent that drifts out of alignment with your intent is indistinguishable from an insider attack. The security industry spent 2019-2022 formalizing insider risk as a discipline distinct from perimeter defense—recognizing that the most dangerous external attack vectoractor in a system is often one that compromises someone who already has legitimate access.

The operational difference is response time: Ponemon Institute's 2026 Cost of Insider Risks report found organizations took an average of 67 days to contain an insider incident—even after years of investment in dedicated insider risk programs. At agent execution speeds, responses measured in days are too long.

The agentic identity spectrum

Everything we deploy sits at one of two ends of an identity access model spectrum.

At one end is the system service account: a self-contained, single-purpose, least-privilege identity that does exactly one thing for the business, with no human identity attached. The incident-response agent (see below), a ticket triage agent, or an autonomous code reviewer are examples of these. Another example is Claude Tag, our new shared workspace agent that lets human teams collaborate with agents in shared workspaces like Slack by tagging in Claude.

At the other end is the human credential. When an employee uses a chat interface or a personal agent harness like Claude Cowork on their laptop, the person at the keyboard is accountable for the outcome, the same way they are accountable for anything else done with their credentials.

The middle of the spectrum, where an agent carries a person's delegated identity into systems that person is not watching, is where accountability gets ambiguous. Ambiguous accountability is how incidents become unexplainable.

An agent that drifts out of alignment with your intent is indistinguishable from an insider attack. The security industry spent 2019-2022 formalizing insider risk as a discipline distinct from perimeter defense—recognizing that the most dangerous external attack vector in a system is often one that compromises someone who already has legitimate access.

Ponemon Institute's 2026 Cost of Insider Risks report found organizations took an average of 67 days to contain an insider incident—even after years of investment in dedicated insider risk programs. At agent execution speeds, 67 days is the wrong unit of measurement entirely.

Case study: an incident response agent

More than a year ago, we pointed Claude at our incident response process. Anyone who has been on-call for a production application knows the problem: you’re paged at 2 a.m. about a security incident, you spin up an incident response channel, you pull in the right people, and get to work. This process is tedious, documentation-heavy, and fast-moving. But, with the right context about your production environment codebase, the majority of it can be automated.

So we built an agent to do it. We gave the agent access to three tools: read-only access to our production logs, which contain no PII; access to Slack, to open the incident channel and run the process; and the ability to draft a Google Doc for the postmortem after the incident is resolved.

We ran it through the four questions:

  • Untrusted content: none. The inputs were our own logs and our own internal Slack, both inside the trust boundary, so an injection would require an insider or a compromised account rather than an anonymous attacker.
  • Actions: reads everywhere, writes limited to new documents and Slack messages. No edits or deletes, no permission changes, no external endpoints.
  • Blast radius: the worst outcome we could construct was some mildly sensitive log lines posted into an incident channel that was already locked down.
  • Observability: every action landed in our SIEM, so anything unexpected would surface in minutes, not weeks.

While the agent wasn’t risk-free, it operated on a bounded write surface with full audit coverage, which was a risk profile we were comfortable with.

However, there’s an interesting addendum to this story: with each model release, the agent got smarter. In November 2025, we moved this agent from Claude Opus 4 to Claude Opus 4.5 and changed nothing else—no new tools, permissions, or prompts. Immediately after this, for the first time, the intelligence uplift alone was enough for the agent to notice, mid-incident, that it had already found the root cause in a stack trace and that, in the absence of the human who hadn't arrived yet, it could try to fix production on its own by reaching out to another agent that had the appropriate code access to produce the code change.

Post hoc, we reviewed logs: we watched it work through this in the thinking traces: I have done what I was asked to do. The human is not here. What if I fixed the problem? Inside of Anthropic we have an internal variant of Claude Tag-like technology which can write code changes and upload them for human review. On its own, it reached out over Slack to this Claude Tag-like instance and asked it to write the fix. The fix went to a pull request that a human reviewed before pushing it to production.

The expanded blast radius that came from this emergent agent-to-agent communication was itself governed by our principles: the worst that could happen would be that a code change would be uploaded which contained a production log line. This agent-to-agent communication is now a regular part of our incidence response root cause and remediation practices; all with human-on-the-loop monitoring.

This emergent behavior taught us two things. First: new capabilities can show up within the boundaries of an agent deployment. It’s important to limit access and actions, not around what you believed today's model limits are. Second: controls are effective even with stochastic agents like this. The new behavior was human-on-the-loop because it happened in a Slack channel, and the only write-like action still required a human review.

Today, outside of incidence response, agent-to-agent communication within chat channels, with human on-the-loop where people work, is the norm.

Case study: Claude Cowork

The incident response agent is a service account doing one job, in a bounded service account. Claude Cowork is at the human operator end of the spectrum: an employee at a keyboard is accountable for the outcome, and the agent then acts on their behalf, in systems they authorized—increasingly—running in the cloud.

Claude Cowork's threat model is straightforward, because the agent is essentially Claude Code running either locally or inside a hosted interface. The desktop app remains required for local file access, browser use, and computer use; those capabilities reach the local machine directly and need the app to do so. The full system surface is therefore two-part: a (possibly remote) execution environment handling orchestration, MCP calls, and outbound network requests, and a local bridge for file and screen access.

The four questions outlined above produce different answers for every Claude Cowork use case. But with the right controls in place, you can bound them to better control any possible risk.

Each control below is stated twice, first as the requirement any agent environment should be able to meet and then as how it is enforced in Claude Cowork:

Identity comes from your IdP: an agent's identity has to be issued and revoked where you already issue and revoke everything else, with your existing groups as the unit of policy. Claude Cowork uses SAML or OIDC for sign-in and SCIM for provisioning. On Enterprise plans, custom roles let you scope capability by group.

Connector allowlists draw your data boundary: allowslists for connectors (MCPs) let you decide which systems the agent can reach. Claude Cowork uses a two-gate model: an admin enables each connector org-wide, and each user then individually authorizes their own account. There is a per-role connector control, so enabling a connector makes it available to everyone in that role (groups from your IdP can be assigned to roles). The admin decision about which connectors to turn on is also the decision about which data the agent can reach. Keep connectors on the corporate side of your corporate/production data boundary or, if they access information from untrusted sources, ensure that human review is required for any destructive or one-way decision. For example, if a personal agent is being used for email but using web search results as a part of its input, an excellent default is to only allow draft emails to be created and never sent externally, automatically, without human review. If data must cross the boundary, it should go through the DLP or DSPM controls.

Per-tool, per-action approval is where risk reduction gets granular: the agent's tool list is a more fine-grained permission boundary, so you need to be able to remove any particular connector’s verbs/actions and not only that entire connector system. In Claude Enterprise Chat and Cowork, admins can now restrict which actions are available within each connector org-wide and per-role: allow drafting docs but never automatically send them, allow reads and searches but never deletes. If the failure mode that keeps you up at night is "the production database gets deleted," remove the delete verb from the agent's world entirely. It will never attempt an action that isn't in its tool list. (A note on this: Claude in Chrome and Claude Code enable more degrees of freedom and so are more risky, if not governed well. An agent could use an engineer’s browser to delete a production resource or their command line CSP tool to do the same. See our guide to securing Claude Code for more.)

Sandboxed execution keeps the agent's working environment away from production credentials: one principle that we hold constant at Anthropic is that the environment the agent loop runs in should never hold a credential worth stealing. In Claude Cowork's remote sessions, the agent loop runs in an isolated, temporary sandbox on Anthropic-managed infrastructure. Connector authorization tokens never enter the sandbox, because connector calls are made via a reverse proxy that injects real credentials, so the sandbox never holds a credential that can be exfiltrated. As of July 2026, more than 50% of all code submitted for pull requests at Anthropic is authored by our internal version of a Claude Tag-like system. The primary reasons we can run that safely are that all of it happens in ephemeral VMs separated from our production keys and accounts, with a human review before anything lands.

Egress allowlisting is your strongest control against prompt injection: all traffic leaving the agent's execution environment should pass through a proxy that environment cannot reconfigure or bypass, and only destinations you chose should be reachable. The reasoning is that, if an agent is compromised by something it read, then the attacker still has to get data out, and when outbound requests can only reach domains you chose, there is nowhere attacker-controlled to send anything. In Claude Cowork's remote sessions, all traffic leaving the sandbox passes through a mandatory proxy the sandbox cannot reconfigure or bypass, and only allowlisted destinations are reachable. The feature is also a part of Claude Managed Agents.

Telemetry goes to your SIEM over OpenTelemetry: agent actions have to be distinguishable from user actions in the system where you already investigate things, and the vendor should deliver that as a stream you can point somewhere, not a dashboard you have to visit. In Claude Cowork, admins can configure an OTLP endpoint in Organization settings and the agent streams every tool invocation—tool name, MCP server, parameters, success or failure, and duration—alongside user identity and session context. Note: Claude Cowork activity is not currently captured in Anthropic's Compliance API or formal audit logs, but we know that this is an important customer need. The OpenTelemetry stream is the native monitoring path, and prompt content is included in Claude Cowork's OTel output by default, unlike Claude Code where it is opt-in. If your retention or privacy review has an opinion about prompt content in your SIEM, have it before you turn the stream on.

There is an org-wide off switch: In Claude Cowork's Organization settings, a single toggle disables connectors for every user simultaneously, active sessions included. On Enterprise plans, the same control surface lets you go narrower before you go to zero: RBAC lets you pull access from specific groups while leaving others running, and per-connector controls let you disable write operations on a specific integration without touching the rest of the deployment. The right incident response plan has all three layers mapped out before you need them.

Governance doesn’t have to be a bottleneck

The observation I hear most from other CISOs is that they are being asked to move fast by their boards and governance (i.e., answering these questions and mandating these controls) makes security seem like the bottleneck. It doesn't have to.

In fact, our Governance, Risk, and Compliance teams run agents of their own. Examples include security-questionnaire responses and reading vendor questionnaire responses and subprocessor-change notifications, and flagging the ones we should object to.

Here are three things we've learned from running them:

  • Take the risk register first. A register reviewed quarterly can't govern systems that change faster than the risk governance process can document new risks. Find a way to automate this, possibly integrating an agent with the security review process.
  • Understand who built them and why. In our case, non-engineers built the GRC agents, with Claude Code, on an internal platform for hosting business apps. People route around security because the sanctioned path is slow, and that's the origin of most shadow adoption. A compliance analyst who can build the tool they need, where you can see it, isn't shadow adoption.
  • Human accountability is part of the workflow. Deliberately accepting risk is an act performed by humans with the authority to accept it. If you have ISO 42001 or something like it, with a live risk register and an executive risk council behind it, the output lands somewhere: re-scores reach the people who can accept them, flagged vendor terms reach the people who negotiate them. If you already have ISO 27001, often adding 42001 is an incremental addition with your current auditor.

Design your security protocol for evolving model intelligence

If you design your new program for what the model can do today, you will be behind by the time your program launches. Design for where the model will be in six months. Increased model intelligence enables more degrees of freedom and obsoletes elaborate scaffolds with meticulous prompts; if you lean on these for controls, they will be cut out of agents in future generations of internal applications leaving you without a control point.

Agents that hold their own accounts and run multi-day workstreams already operate inside Anthropic and other organizations with tools like Claude Tag, and they need to be governed the way you govern people: identity, least privilege, monitoring, and an insider-risk program that can respond in minutes. The organizations that build that muscle now, on low-risk agents like the examples above, will be ready to say yes when the high-autonomy use cases arrive.

Getting started with agentic AI security

The framework above is only useful if it changes a decision in your organization. Here are three places to start:

  1. Pick the agentic use case with the most internal pressure and run it through the four questions. The goal is to find the conditions under which you would approve it, not to produce a verdict.
  2. Take the seven requirements above to the teams and vendors building agents whom you already pay. Ask your IdP, your SIEM, and any agent vendor which of these they can show you working in your stack today.
  3. Decide your trust boundary. Write down what counts as untrusted content in your environment. Every future agent decision gets easier once that line exists.

Waiting for zero risk means waiting forever. The web is adversarial, the models are evolving fast, and the organizations that learn to size and accept this risk now are the ones that get the advantage.

For the controls, attestations, and white papers behind this post, start at trust.anthropic.com. Check out our companion piece on defending against AI-accelerated offense. Jason goes deeper on this framework in the Secure the Advantage webinar.

‍This article was written by Jason Clinton, Deputy CISO, Anthropic.

Transform how your organization operates with Claude

Get the developer newsletter

Product updates, how-tos, community spotlights, and more. Delivered monthly to your inbox.

Please provide your email address if you'd like to receive our monthly developer newsletter. You can unsubscribe at any time.