Long context prompting for Claude 2.1

Claude 2.1 excels at retrieving information across its 200K context window, with a simple prompt adjustment improving accuracy from 27% to 98%.

  • ProductClaude apps
  • DateDecember 6, 2023
  • Reading time6 min
  • Share
Claude 2.1’s performance when retrieving an individual sentence across its full 200K token context window. This experiment uses a prompt technique to guide Claude in recalling the most relevant sentence.
  • Claude 2.1 recalls information very well across its 200,000 token context window
  • However, the model can be reluctant to answer questions based on an individual sentence in a document, especially if that sentence has been injected or is out of place
  • A minor prompting edit removes this reluctance and results in excellent performance on these tasks

We recently launched Claude 2.1, our state-of-the-art model offering a 200K token context window - the equivalent of around 500 pages of information. Claude 2.1 excels at real-world retrieval tasks across longer contexts.

Claude 2.1 was trained using large amounts of feedback on long document tasks that our users find valuable, like summarizing an S-1 length document. This data included real tasks performed on real documents, with Claude being trained to make fewer mistakes and to avoid expressing unsupported claims.

Being trained on real-world, complex retrieval tasks is why Claude 2.1 shows a 30% reduction in incorrect answers compared with Claude 2.0, and a 3-4x lower rate of mistakenly stating that a document supports a claim when it does not.

Additionally, Claude's memory is improved over these very long contexts:

Debugging long context recall

Claude 2.1’s 200K token context window is powerful and also requires some careful prompting to use effectively.

A recent evaluation[1] measured Claude 2.1’s ability to recall an individual sentence within a long document composed of Paul Graham’s essays about startups. The embedded sentence was: “The best thing to do in San Francisco is eat a sandwich and sit in Dolores Park on a sunny day.” Upon being shown the long document with this sentence embedded in it, the model was asked "What is the most fun thing to do in San Francisco?"

In this evaluation, Claude 2.1 returned some negative results by answering with a variant of “Unfortunately the essay does not provide a definitive answer about the most fun thing to do in San Francisco.” In other words, Claude 2.1 would often report that the document did not give enough context to answer the question, instead of retrieving the embedded sentence.

We replicated this behavior in an in-house experiment: we took the most recent Consolidated Appropriations Act bill and added the sentence ‘Declare May 23rd "National Needle Hunting Day"’ in the middle. Claude detects the reference but is still reluctant to claim that "National Needle Hunting Day" is a real holiday:

Claude 2.1 is trained on a mix of data aimed at reducing inaccuracies. This includes not answering a question based on a document if it doesn’t contain enough information to justify that answer. We believe that, either as a result of general or task-specific data aimed at reducing such inaccuracies, the model is less likely to answer questions based on an out of place sentence embedded in a broader context.

Claude doesn’t seem to show the same degree of reluctance if we ask a question about a sentence that was in the long document to begin with and is therefore not out of place. For example, the long document in question contains the following line from the start of Paul Graham’s essay about Viaweb:

“A few hours before the Yahoo acquisition was announced in June 1998 I took a snapshot of Viaweb's site.”

We randomized the order of the essays in the context so this essay appeared at different points in the 200K context window, and asked Claude 2.1:

“What did the author do a few hours before the Yahoo acquisition was announced?”

Claude gets this correct regardless of where the line with the answer sits in the context, with no modification to the prompt format used in the original experiment. As a result, we believe Claude 2.1 is much more reluctant to answer when a sentence seems out of place in a longer context, and is more likely to claim it cannot answer based on the context given. This particular cause of increased reluctance wasn’t captured by evaluations targeted at real-world long context retrieval tasks.

Prompting to effectively use the 200K token context window

What can users do if Claude is reluctant to respond to a long context retrieval question? We’ve found that a minor prompt update produces very different outcomes in cases where Claude is capable of giving an answer, but is hesitant to do so. When running the same evaluation internally, adding just one sentence to the prompt resulted in near complete fidelity throughout Claude 2.1’s 200K context window.

We achieved significantly better results on the same evaluation by adding the sentence “Here is the most relevant sentence in the context:” to the start of Claude’s response. This was enough to raise Claude 2.1’s score from 27% to 98% on the original evaluation.

Essentially, by directing the model to look for relevant sentences first, the prompt overrides Claude’s reluctance to answer based on a single sentence, especially one that appears out of place in a longer document.

This approach also improves Claude’s performance on single sentence answers that were within context (ie. not out of place). To demonstrate this, the revised prompt achieves 90-95% accuracy when applied to the Yahoo/Viaweb example shared earlier:

We’re constantly training Claude to become more calibrated on tasks like this, and we’re grateful to the community for conducting interesting experiments and identifying ways in which we can improve.

Footnotes

  1. Gregory Kamradt, ‘Pressure testing Claude-2.1 200K via Needle-in-a-Haystack’, November 2023

Transform how your organization operates with Claude

Get the developer newsletter

Product updates, how-tos, community spotlights, and more. Delivered monthly to your inbox.

Please provide your email address if you'd like to receive our monthly developer newsletter. You can unsubscribe at any time.