Claude 2 on Amazon Bedrock

Claude 2 is now available on Amazon Bedrock, helping enterprises like LexisNexis, Lonely Planet, and Ricoh USA build secure, scalable AI applications.

  • Product Claude Platform
  • Date August 23, 2023
  • Reading time 4 min
  • Share

We’re excited that Claude 2 is now available to customers on Amazon Bedrock.

Claude 2 is our state-of-the-art model that excels at thoughtful dialogue, content creation, complex reasoning, creativity, and coding, built with Constitutional AI.

Amazon Bedrock is a fully managed service that makes leading foundation models accessible via an API so it’s easier for businesses to build and scale generative AI-based applications. When the service launched in April of this year, Claude 1.3 and Claude Instant were among the first foundation models available to Amazon Web Services (AWS) customers.

Here are a few examples of teams building with the newly available Claude 2 on Amazon Bedrock:

LexisNexis Legal & Professional is a leading global provider of information and analytics serving customers in more than 150 countries across law firms, corporate, government, and academic markets, and is committed to responsibly developing AI solutions with human oversight. Claude 2 via Amazon Bedrock will help power LexisNexis’ legal AI capabilities.

“It’s important to understand AI’s capabilities and limitations, and to work with partners that deliver data security and provide best-in-class training of large language models. Legal use cases also require high-quality technical analysis, long context windows for processing detailed documents, and fast outputs. That’s why we’ve chosen Claude 2 on Amazon Bedrock as an important part of our AI strategy,” said Jeff Reihl, Executive Vice President & Chief Technology Officer at LexisNexis Legal & Professional.

Lonely Planet and AI-supported travel planning

Lonely Planet is one of the world’s most trusted sources of travel information. Its team is using Claude 2 on Amazon Bedrock to unlock decades of travel content and help customers plan memorable trips.

“We’ve turned to Claude 2 on Amazon Bedrock to integrate generative AI in a scalable, reliable, and secure way, making it easier than ever for our customers to access our world-class travel content when and how they want,” said Chris Whyde, Senior Vice President of Engineering and Data Science at Lonely Planet.

Ricoh USA and AI-driven operations

Ricoh USA offers workplace solutions and digital transformation services designed to manage and optimize the flow of information across businesses. It’s using Claude 2 on Amazon Bedrock to infuse generative AI into its operations.

“We wanted to integrate a large language model that could produce high-quality training datasets while preserving data integrity and customer security. We selected Claude 2 on Amazon Bedrock for its proficiency in generating this data, as well as its adherence to stringent standards including HIPAA and SOC II,” said Ashok Shenoy, Vice President of Portfolio Development at Ricoh USA.

Getting started

To learn more about building next-generation AI applications with Claude on Amazon Bedrock, please visit aws.amazon.com/bedrock/claude.

We’re grateful for the interest in this important collaboration, and we look forward to making our safer, more reliable AI models even more accessible through Amazon Bedrock in the future.

Transform how your organization operates with Claude

Get the developer newsletter

Product updates, how-tos, community spotlights, and more. Delivered monthly to your inbox.

Please provide your email address if you'd like to receive our monthly developer newsletter. You can unsubscribe at any time.