Claude and Slack

Access Claude directly in Slack so you can get help in channels and threads, or connect your Slack workspace to Claude for searching conversations and pulling context when you need it.

  • ProductClaude Enterprise
  • DateOctober 1, 2025
  • Reading time5 min
  • Share

Editor's note: Mentions of Max in this post from before October 30, 2026 include what are now the Max and Ultra plans.

Update: The Slack connector is now available for Claude Pro and Max subscribers. (January 26, 2026)

We're introducing two ways to use Claude with Slack. Add Claude directly to your Slack workspace, or connect Slack to the Claude apps so Claude can search and reference relevant Slack messages during conversations.

With Claude and Slack deeply integrated, you can work wherever you’d like. Get Claude's help directly in Slack conversations, or have Claude search your Slack workspace when you need context for deeper research projects. Draft responses to critical messages, prep for meetings by pulling in relevant discussions, or analyze shared documents—all where you are already working.

Bringing Claude to Slack

When you work with Claude in Slack, you get all the capabilities you already use—web search, document analysis, and your existing connections. That means Claude can pull context from your docs, emails, and any other tools you've connected, right in Slack.

Claude only searches public and private Slack channels you have access to. When you ask Claude to help in a public thread, it drafts responses privately first. You can review, edit, or regenerate before sharing with your team, staying in control throughout the process.

There are three ways to use Claude in Slack:

  • Direct messages: Start a private conversation with @Claude for one-on-one assistance with research, writing, or analysis.
  • AI assistant panel: Click the Claude icon in Slack's AI assistant header from any channel to access Claude without interrupting ongoing conversations.
  • Thread participation: Add Claude to any thread by mentioning @Claude. Claude will draft a response based on the conversation context, which you can review before sharing.

Connecting Slack to Claude

When you connect Slack to Claude, Claude searches your workspace's channels, direct messages, and shared files to find the context you need for better responses and research.

Claude helps you prepare for meetings by pulling relevant Slack discussions, gathering project updates from multiple channels, or finding action items buried in team conversations. Use it for:

  • Meeting preparation: Review Slack discussions, pull relevant documents, and create briefings with recent updates and key decisions
  • Project coordination: Search across channels to gather status updates, identify blockers, and summarize progress
  • Onboarding support: Help new team members understand ongoing projects by reviewing channel history, shared documents, and related email threads
  • Create documentation: Formalize team discussions into documentation, pulling context from conversations and relevant background materials

This integration represents a significant step toward more intelligent, AI-powered workflows:

"Every company is on its way to becoming an agentic enterprise, where AI agents work hand-in-hand with humans. Partnering with Anthropic to integrate Claude into Slack and Slack context into Claude accelerates that journey — bringing best-in-class AI directly into the flow of work,” shares Rob Seaman, Chief Product Officer of Slack at Salesforce. “By bridging the gap between Claude and Slack users, we're creating a seamless AI experience that makes work more productive, more enjoyable, and more intelligent than ever.”

Security and controls

Claude in Slack maintains the same security standards and privacy settings as the user’s Claude account. Workspace administrators control organization-wide app approval, and individual users authenticate with their existing Claude accounts.

In Slack, Claude only accesses channels and conversations you have permission to view—respecting all existing Slack permissions. Slack conversations follow your organization's retention policies and security settings.

Getting started

Claude in Slack is available today through the Slack Marketplace for teams on paid Slack plans. Workspace administrators must first approve the Claude app before individual users can authenticate with their Claude account.

The Slack connector is available for Claude Team and Enterprise plan customers who have installed Claude in the Slack app. Admins must first enable the connector for their organization before users can set it up in the “Connectors” tab of their Claude settings.

Transform how your organization operates with Claude

Get the developer newsletter

Product updates, how-tos, community spotlights, and more. Delivered monthly to your inbox.

Please provide your email address if you'd like to receive our monthly developer newsletter. You can unsubscribe at any time.