Claude now creates interactive charts, diagrams and visualizations

  • Product Claude apps
  • Date March 12, 2026
  • Reading time 3 min
  • Share

Update: Now available in Claude Cowork on all paid plans (April 22, 2026).

Last fall, we previewed Imagine with Claude: a new way for Claude to build visuals in real time, without any code. We’re now bringing a version of this feature, in beta, to Claude’s chat conversations. Claude can create custom charts, diagrams and other visualizations in-line in its responses—and then tweak and modify its creations as the conversation develops.

‍

Claude’s conversations already include artifacts: permanent tools and documents created by Claude, designed to be shared or downloaded as more polished work. By contrast, these charts, diagrams and visualizations serve a different purpose: Claude builds them to aid users’ understanding as it’s discussing the topic at hand. They appear in-line, rather than in a side panel, and they’re temporary—they change or disappear as the conversation evolves.

Here are a couple of examples. You can ask Claude how compound interest works, and it’ll give you a curve to play around with. Or you can ask about the periodic table, and it’ll build an interactive visualization in which you can click around for more details, as in the example below:

This feature will be on by default. Claude will decide when to build a visual for something, or you can ask it to do so directly (with a query like “draw this as a diagram” or “visualize how this might change over time”). Once Claude has created something, you can ask for adjustments or to dig in deeper.

These visuals are part of a broader set of improvements we’ve made to Claude’s responses recently. Earlier this year, Claude began using purpose-designed formats for some topics: recipes, for example, now appear with ingredients and steps, and Claude provides a visual when you ask it for the weather. You can also interact directly with apps like Figma, Canva, and Slack within your discussions.

Try it today. This feature is available on all plan types.

Transform how your organization operates with Claude

Get the developer newsletter

Product updates, how-tos, community spotlights, and more. Delivered monthly to your inbox.

Please provide your email address if you'd like to receive our monthly developer newsletter. You can unsubscribe at any time.