Claude Code and new admin controls for business plans

Claude brings its conversational AI and powerful coding agent together in one enterprise subscription.

  • ProductClaude Platform
  • DateAugust 20, 2025
  • Reading time6 min
  • Share

Enterprise and Team customers can now upgrade to premium seats that include more usage and Claude Code—bringing our app and powerful coding agent together under one subscription. Users can move seamlessly between ideation and implementation, while admins get the visibility and controls they need to scale Claude across their organization.

We are also introducing a new Compliance API, giving organizations programmatic access to usage data and customer content for better observability, auditing, and governance.

Add Claude Code to your plan

Admins have full flexibility to assign standard or premium seats according to individual user requirements and organizational roles. Premium seats give users access to both Claude and Claude Code, enabling them to partner with Claude throughout the entire development lifecycle.

For example, developers can research unfamiliar frameworks through interactive chats with Claude, then implement production-ready code using Claude Code in their terminal. They can explore architectural approaches and evaluate trade-offs in Claude conversations, then switch to Claude Code to build their chosen architecture.

Early customers like Behavox, a compliance and security company, have seen immediate results. “Since bundling Claude for Enterprise with Claude Code, we’ve rolled it out to hundreds of developers, and it has quickly become our go-to pair programmer,” shares Artem Pikulin, Senior Manager of Machine Learning Operations. “Its coding assistance consistently outperforms other agents, delivering superior results and value every day.”

Altana, the AI-powered Product Network connecting the global supply chain, has experienced similar transformational results. “Claude Code and Claude have accelerated Altana's development velocity by 2-10x, transforming how we build sophisticated AI/ML systems that facilitate multi-party collaboration on large-scale knowledge graphs of global supply chains,” says Peter Swartz, Co-founder and Chief Science Officer. “We're taking on significantly more ambitious projects as a result.”

Flexible pricing, predictable costs

Claude seats include enough usage for a typical workday, but for times when your teams need access to more intelligence and additional conversations with Claude–admins can enable extra usage for individual users at standard API rates. Admins have control over the maximum amount a user can spend with extra usage to ensure that users get flexibility and admins get predictable billing.

This approach provides a simple way to scale with Claude, while offering centralized billing, management, and enterprise-grade administrative controls at every step.

Admin control and management

We've built new comprehensive controls that give organizations the visibility and management capabilities they need to enable employees to work productively with Claude.

  • Self-serve seat management: Purchase new seats, directly manage seat allocation, and provision users through the admin panel.
  • Granular spend controls: Set spending limits at the organization and individual user level to stay within budget while maintaining flexibility for essential projects.
  • Usage analytics: View Claude Code analytics in Claude, including metrics like lines of code accepted, suggestion accept rate, and usage patterns.
  • Managed policy settings: Deploy and enforce settings across all Claude Code users to match internal policies, including tool permissions, file access restrictions, and MCP server configurations.

Compliance API

Enterprise organizations can now better meet regulatory requirements with our new Compliance API. Rather than manual exports and periodic reviews, compliance teams get real-time programmatic access to Claude usage data and customer content, enabling them to build continuous monitoring and automated policy enforcement systems.

Administrators can integrate Claude data into existing compliance dashboards, automatically flag potential issues, and manage data retention through selective deletion capabilities. This provides the visibility and control organizations need to scale AI adoption while meeting regulatory obligations.

Getting started

Team and Enterprise plan admins can now upgrade to premium seats with Claude Code—and take advantage of flexible pricing with extra usage options. Both Team and Enterprise plans include granular spend caps, self-serve seat management, and Claude Code usage analytics.

To explore how Claude for Enterprise can transform your organization's productivity and learn more about the Compliance API, contact our sales team.

Transform how your organization operates with Claude

Get the developer newsletter

Product updates, how-tos, community spotlights, and more. Delivered monthly to your inbox.

Please provide your email address if you'd like to receive our monthly developer newsletter. You can unsubscribe at any time.