Claude Code and Slack

  • Product Claude Code
  • Date December 8, 2025
  • Reading time 3 min
  • Share

Today, we're introducing the ability to delegate tasks to Claude Code directly from Slack. Now in beta as a research preview, Claude makes it easy to move context from Slack conversations to coding sessions.

From discussion to implementation

The critical context around engineering work often lives in Slack, including bug reports, feature requests, and engineering discussion. When a bug report appears or a teammate needs a code fix, you can now tag Claude in Slack to automatically spin up a Claude Code session using the surrounding context. Use it for:

  • Bug investigation and fixes: Ask Claude to investigate and fix bugs as soon as they’re reported.
  • Quick code reviews and modifications: Have Claude implement small features or refactor code based on team feedback.
  • Collaborative debugging: When team discussion provides crucial context—error reproductions or user reports—Claude can use that information to inform its debugging approach.

Route tasks to Claude Code automatically

This functionality expands on our existing Claude app for Slack, allowing Claude to relay tasks back to Claude Code on the web. When you mention @Claude in Slack, Claude reviews your message to determine if it’s a coding task. If it is, a new Claude Code session will automatically be created. You can also manually tell Claude to handle requests as coding tasks.

Claude gathers context from recent channel and thread messages in Slack to feed into the Claude Code session. It will use this context to automatically choose which repository to run the task on based on the repositories you’ve authenticated to Claude Code on the web.

As the Claude Code session progresses, Claude posts status updates back to your Slack thread. Once complete, you'll find a link to the full session where you can review changes, and a direct link to open a pull request.

Getting started

To get started, ensure the Claude app is installed in your Slack workspace via the Slack App Marketplace. Once installed, authenticate with your Claude account and start mentioning @Claude for coding tasks. You’ll need access to Claude Code on the web for Claude to route coding tasks.

Explore documentation to learn more.

‍

Transform how your organization operates with Claude

Get the developer newsletter

Product updates, how-tos, community spotlights, and more. Delivered monthly to your inbox.

Please provide your email address if you'd like to receive our monthly developer newsletter. By submitting, you acknowledge the Anthropic Privacy Policy(opens in new tab) and can unsubscribe at any time.