Redesigning Claude Code on desktop for parallel agents

Today, we're releasing a redesign of the Claude Code desktop app, built to help you run more Claude Code tasks at once.

  • ProductClaude Code
  • DateApril 14, 2026
  • Reading time4 min
  • Share

It includes a new sidebar for managing multiple sessions, a drag-and-drop layout for arranging your workspace, an integrated terminal and file editor, plus performance and quality-of-life improvements.

The new desktop experience

For many developers, the shape of agentic work has changed. You're not typing one prompt and waiting. You're kicking off a refactor in one repo, a bug fix in another, and a test-writing pass in a third, checking on each as results come in, steering when something drifts, and reviewing diffs before you ship.

The new app is built for how agentic coding actually feels now: many things in flight, and you in the orchestrator seat.

Run sessions in parallel

The new sidebar puts every active and recent session in one place. Kick off work across multiple repos and move between them as results arrive.

You can filter by status, project, or environment, or group the sidebar by project to find and resume sessions faster. When a session's PR merges or closes, it archives itself so the sidebar stays focused on what's live.

When you need to ask a question mid-task, you can open a side chat (⌘ + ; or Ctrl + ;) to branch off a conversation. Side chats pull context from the main thread, but don’t add anything back to the thread, to avoid misdirecting your tasks.

Review and ship without leaving the app

The redesign brings more commonly-used tools into the app, so you can review, tweak, and ship Claude's work without bouncing to your editor:

  • Integrated terminal: Run tests or builds alongside your session.
  • In-app file editor: Open files, make spot edits directly, and save changes.
  • Faster diff viewer: Rebuilt for performance on large changesets.
  • Expanded preview: Open HTML files or PDFs in-app, in addition to running local app servers in the preview pane.

Every pane is drag-and-drop. Arrange the terminal, preview, diff viewer, and chat in whatever grid matches how you work.

Fits your stack

The desktop app now has parity with CLI plugins. If your org manages Claude Code plugins centrally, or you've installed your own locally, they work in the desktop app exactly the way they do in your terminal.

You can still run sessions locally or in the cloud. SSH support now extends to Mac alongside Linux, so you can point sessions at remote machines from either platform.

Customize for how you work

Three view modes—Verbose, Normal, and Summary—let you dial the interface from full transparency into Claude's tool calls to just the results. New keyboard shortcuts cover session switching, spawning, and navigation; press ⌘ + / (or Ctrl + /) to see the full list. A new usage button shows both your context window and session usage at a glance.

Under the hood, the app has been rebuilt for reliability and speed, and now streams responses as Claude generates them.

Getting started

The redesigned desktop app is available now for all Claude Code users on Pro, Max, Team, and Enterprise plans, and via the Claude API.

Download the app, or update and restart if you already have it. Explore the documentation to learn more.

Transform how your organization operates with Claude

Get the developer newsletter

Product updates, how-tos, community spotlights, and more. Delivered monthly to your inbox.

Please provide your email address if you'd like to receive our monthly developer newsletter. You can unsubscribe at any time.

Redesigning Claude Code on desktop for parallel agents | Claude by Anthropic