The Claude Code guide for startups

How fast-growing startups use Claude Code to ship—five operating principles drawn from interviews with more than a dozen companies.

  • Product Claude Code
  • Author Michael Segner
  • Date August 20, 2026
  • Reading time 16 min
  • Share

AI natives working at the frontier

If you want to take a peek at the future of work, ask startups how they are operating today. So we did.

We spoke with more than a dozen fast-growing startups about how they use agentic coding tools to build products and scale their companies. These startups are changing the rules of who gets to build, what gets scrapped, and how to create a flywheel between how you build and what you build.

And they are shipping like organizations ten times their size.

30%

more features shipped

2–3x

engineering productivity

100%

of bug triage automated

6,000+

PRs a week

In this guide, we'll dive into the unique deployments of these organizations to learn the rules they follow to ship fast and maintain their competitive advantage.

In doing so we'll also start to glean an answer to the question: what would it look like if an organization built their product development lifecycle with Claude Code from the ground up?

Featuring founder insights from

01 Everyone ships

Agentic coding lowers the barrier to entry, so the person who understands the problem can ship the first version of the fix.

Agentic coding lowers the barrier to entry for non-technical employees to build products. With Claude Code, you can create functional features without being fluent in a coding language or how to use an IDE.

"Not only were engineers shipping much more, but non-technical people (like me) were also suddenly shipping UI changes and other product improvements."

Mads Lunau Liechti, co-founder, Parahelp

For startup founders this has obvious advantages. For one, they don't have the headcount of their larger competitors so it's "all hands on deck." But it's not just raw capacity that founders are after–these non-technical members of the team bring domain expertise as well.

"Claude Code changed what it meant to be a lawyer at Crosby. The lawyers have the best product insights, because they are the users. It's been amazing to watch them cook."

Ryan Daniels, co-founder and CEO, Crosby

We heard the same thing from Dr. Thomas Kelly, co-founder and CEO of Heidi.

"For us, Claude Code solved the broken telephone problem. The way a new idea used to move through a team was the person with the idea tells a PM, who tells a designer, who then tells an engineer… and inevitably the essence of the idea gets lost in that chain. By the time something shipped, it often didn't resemble what the person had in mind. And it took weeks. Claude Code collapses that chain. The person who actually understands the problem can ship a PR bringing in designers and engineers for the parts where their expertise matters."

Dr. Thomas Kelly, co-founder and CEO, Heidi

Saying "everyone ships" makes for a great LinkedIn post, but how does that work in reality? Is the marketing team approving pull requests? Is the legal team working through the intricacies of bisecting flaky tests?

The answer we got is that there is still a division of labor. Marketers still focus on marketing and developers still focus on developing. But the all important first step of getting an idea to working prototype, of going from 0 to 1, is open to everyone.

We also saw the most effective startups create mechanisms to make these contributions systemic rather than leaving it to chance or individual ambition.

Create connections

It's one thing to create expectations for employees to use AI, it's another to give them access to Claude Code and the tools they need.

"We're actually not running away from [having non-technical employees contribute], we're going towards it. Our take is every role is becoming an engineering role because you can build software for it… so we hire people who are tinkerers, who are interested in building"

Kareem Amin, co-founder and CEO, Clay

At Crosby, the team didn't bring lawyers to Claude Code, they brought Claude Code to the lawyers by connecting it to the tools and operating systems they were familiar with and worked in every day.

MCP Connector Directory in Claude Code desktop.

Standup showcases

At some point, ideas need to be given the opportunity to be prioritized so that organizational resources can help bring them to market. That road is clear for product managers—it's their job after all—but not as clear for non-technical employees.

Clay creates quarterly reviews where prototypes are considered and can enter the formal roadmap. This is how a go-to-market team member at Clay built an autonomous agent that visits your websites, fills out your lead-capture forms, times how long it takes to respond, rates the experience, and generates a performance report.

Omni has a dedicated Slack channel for Claude generated prototypes with contributions from everyone including senior technical staff. They also practice the corollary of "everyone ships," which is "everyone talks with customers."

Even though engineers don't naturally gravitate toward customer calls, Omni deliberately puts them in front of customers because it closes the feedback loop faster.

Chris Merrick, co-founder and CTO, Omni

Share skills

The line between "everyone ships" and "piecemeal" can be a thin one. Feature prototypes, whoever they come from, still need to be integrated into a product that feels like a cohesive whole. This is where skills, reusable instruction files that encode your team's standards and context, can help ensure development stays aligned even as the process becomes increasingly democratized.

"Anyone on the team can draft product components, marketing collateral or deck material from Claude Code using our design system as reference. AI that touches the product must clear a much higher bar, which Claude Code helps us meet with more precision," said Dr. Thomas Kelly, Heidi.

They can also get new developers and non-technical employees onboarded and up and running quickly.

"...we also have a GitHub repo of Claude Code skills which works as a shared knowledge base to quickly bootstrap a Claude Code session with known Emergent details like database [and data warehouse] location, some schema [information], overall company context….instead of trying to be perfect here, it is ok to live with slightly outdated context files as long as the agent can quickly verify and course correct."

Mukund Jha, co-founder and CEO, Emergent

"Our engineers use Claude Code to spin up an in-house marketplace of specialized internal agents, organized by role, so engineering, delivery, and sales each get tools built for how they actually work."

Jack O'Hara, founder and CEO, Translucent

02 Automate the tedium

Agents own the mechanical 80% of the lifecycle so engineers spend their time on the cases that actually need judgment.

All companies have sought to gain efficiencies through technology since the dawn of the industrial revolution, but these startups separated themselves by the speed and depth of their adoption.

These founders believe AI is an essential component of their mission. Many are explicit that agents own the mechanical 80% so engineers spend their time on the cases that actually need judgment.

"Everyone's racing to build AI products. Far fewer are rebuilding how their company actually runs. The second one is the bigger unlock. Artemis Security runs as an AI-native company, not a company that happens to use AI. This supercharges our velocity and allows us to help customers stop attacks at machine speed."

Shachar Hirshberg, co-founder and CEO, Artemis Security

Specifically, we saw AI more tightly integrated across their SDLC stages than others as well as more purpose built agents designed to take recurring tasks end-to-end. Let's look at a couple examples of both.

AI-native SDLCs

Many of these featured startups have implemented means of accelerating their teams' onboarding into their agentic coding processes. For example, at Emergent, Mukund told us, "on day one, a new hire bootstraps their entire dev setup by pointing Claude at the right markdown file. If Claude hits anything broken or out of date during onboarding, it updates that file."

Code Review tags each finding with a severity level.

These engineers need to be onboarded quickly because these teams ship fast.

"Engineers here are orchestrating agent fleets, shipping fixes to production data problems the same day they're found, and running multiple PRs in flight simultaneously. One engineer ran a ~13-ticket initiative with Claude subagents in parallel, each owning a ticket and its PR."

Tanay Tandon, CEO and founder, Commure

At these organizations, Claude Code not only helps generate code, but reviews it too. "We run automated code reviews against our vetted technical and compliance frameworks, flagging critical issues and routing suggested changes to the right reviewers before anything ships," said Dr. Kelly of Heidi.

Some of these organizations have also built custom agents for code review, testing, and CI. These startups have placed considerable attention on building loops vs just deploying code.

"My favorite [agent] is the "Translucent code reviewer," which fans out across a change, reviews it from multiple angles, and synthesizes the results the way one of our senior engineers would but faster than any one person could," said Translucent founder Jack.

Clay "...built an agent that handles…bug triage, from first pass to suggesting code changes for fixes," said Kareem.

Claude Tag picks up an on-call thread in Slack and reports progress in-channel.

This was most pronounced at ClickHouse, where co-founder and CTO Alexey Milovidov reported the database company had turned nearly every SDLC stage into an autonomous loop. Two purpose-built agents designed to fix flaky tests and find missing test coverage are now the #2 and #3 contributors to the ClickHouse repo. A separate family of agents handles operations, and the team uses Claude Code to build and iterate on those agents themselves.

Accelerating processes with agents

Another consistent pattern was that these startups were not only using agentic loops in Claude Code to accelerate their development efforts, but they were also creating agents to accelerate recurring and often tedious processes.

This was often routine work so that more attention could be focused on their competitive advantage, customer relationships, and on top-line growth. One of the most common processes we saw accelerated by Claude was self-service data analytics.

Nearly every one of these companies had some process in place so they could make quick decisions with fresh data, including unstructured data, that fuels the pivoting so essential in the life of a startup.

For example, Clay built an internal analytics agent and Heidi uses Claude Code to categorize customer and clinician feedback alongside usage data to surface signals that matter for product insights.

Both ClickHouse and Omni ship products that package this type of AI data analysis within them, all powered by Claude.

Other examples include summarizing thousands of legal documents with subagents (Crosby), sweeping claims data to flag anomalies across sites (Commure), and continuously mining hospital financial data for warning signs no analyst team could catch in time (Translucent).

03 Trust, but verify

You can't automate a process unless you have a reliable means of monitoring and verifying the outcome.

This rule is the necessary corollary to Rule 2: Automate the tedium. You can't automate a process, unless you have a reliable means of monitoring and verifying the outcome.

Artemis Security co-founder Dan Shiebler said their increased deployment speed only works…"because we've invested deeply in testing infrastructure, codebase organization, and team knowledge systems that let agents ship end to end. This is the flywheel we've built with Claude: structure your codebase, knowledge base, and team the right way, and every contribution compounds."

Dan Shiebler, co-founder, Artemis Security

"Early on we gave Claude full autonomy and it did what AI does. It shipped plausible code fast. The problem was it drifted from our architecture in ways that looked right but weren't. So we…wrote down every invariant. How we frame problems. What has to be true no matter what. How to prove something works instead of trusting a confident answer. 567 lines of how this team thinks."

Victor Hunt, co-founder and CEO, Zingage

To be clear, none of these startups are having agents merge to main and hoping for the best. Many of them operate in highly regulated industries and require strong governance frameworks. Cainex is a particularly illustrative example of combining agents with deterministic checks to read medical records and generate codes that direct hospital billing.

"In medical coding, a wrong code isn't a typo. It's a billing and compliance event. That one fact governs how we build."

Uriah Israel, co-founder and CTO, Cainex

"Here's the loop Claude Code runs for us. We process a batch with an agent, and our auditors review the output in an internal app. They don't just see the codes. They see the model's reasoning, and they comment on both….Everything is versioned and auditable," he said.

"Then Claude Code takes over. It reads the original predictions, along with every correction and comment, straight from the database. Each correction is tagged by the kind of code involved, so Claude Code knows whether it's looking at a diagnosis issue, a procedure issue, or another category, and it can go straight to the guidance that governs that specific kind of coding.

From there, it finds the part of the agent's instructions that produced the mistake and revises it, or writes new guidance when the case is genuinely new. Every change is made against a versioned set of instructions and tested against the records that failed. The rule we enforce: fix the principle, not the example," he continued.

"Then the back-test. A record can have more than one acceptable coding, so it's not a string match. The check combines semantic matching against our accepted sets with a judge that asks, 'Is this a real error or just a different valid path,' and Claude Code adds its own comparisons on top.

It runs the candidate change across a golden set plus random samples and surfaces any regressions before anything ships. What comes back is a short list: suggested edits, the records it couldn't resolve, and the questions it wants answered. Engineers spend their time on genuinely hard cases rather than the mechanical 80%," he said.

There are many generalized takeaways that founders can glean from this healthcare billing specific workflow.

For example, Cainex uses subject matter experts to routinely review and guide Claude's reasoning, and ensure that guidance becomes part of a self-improvement loop. However, those experts aren't there to fix example by example, their guidance is used as part of a self-improvement loop. As Uriah puts it "fix the principle, not the example."

Loops repeat cycles of work until a stop condition is met.

The other takeaway is the diligence placed on maintaining a strong evaluation "golden set," or group of verified question answer pairs the team uses to verify the agent's accuracy. Every startup should maintain multiple sets of evals for their key use cases, and update them regularly, so they can prevent drift and evaluate future models.

"[Claude Code has] also transformed how we manage model velocity. New video and image models arrive constantly. Each requires new skills, evaluations, routing logic, and production testing before deployment. Claude Code has compressed that cycle from days to hours, allowing us to identify issues in production and deploy fixes in the same session….When you're competing against companies with 10x the headcount, that kind of leverage changes everything."

Alex Mashrabov, co-founder and CEO, Higgsfield

The final point Uriah makes is that this process can take some work. "It didn't start this clean. Our first version overfitted. It would 'fix' things by encoding the specific case, and we were accumulating patches instead of getting smarter. We changed the approach to force general principles and to cap how many specifics can enter a change at all."

04 Build for rebuilding

Model capability keeps shifting underneath these teams, so very little is treated as permanent.

Many of these AI-native startups are in a state of constant reinvention.

AI is often at the heart of what they are building as well as how they are building it. Since model capability continuously evolves, groundbreaking features and critical scaffolding were discarded the minute they became sunk costs. Many of these organizations saw this constant rebuilding as part of their competitive advantage.

"What we do at Clay is you build it and then you build it again and then you build it again. And then the fourth time you build it, you know everything that's needed and you get it right. And so we don't necessarily throw away things. We just rebuild it: and this time with more clarity," said Kareem.

"A rebuild isn't done when the new path ships. It's done when the old path is gone. Teardown always lost the prioritization fight before: it's tedious and it ships no features," said Commure co-founder Tanay. "Now one of Commure's engineers just invokes a Claude skill to the tune of 'for every feature flag already released to everyone, open a PR removing it and the associated code,' then the engineer reviews what comes back. Migrations that used to eat a lot of dev cycles are now a plan and a fan out, done in a couple of hours."

One repository, one object store — three checkouts you can work in simultaneously, each on its own branch.

Each linked worktree is an ordinary directory with its own checked-out branch; all three share the single .git object store inside acme-web.

Kareem also described part of Clay's moat as the ability to constantly rebuild, evolve, and create self-improvement loops.

"I think the moat for any company right now is that it needs to be self-improving. So Clay is a self-learning revenue engine. So the more you use this, the more we know who your best customers are, what should you say, what's worked, what hasn't and that's changing over time," he said. "The race is really, whoever can get to the distribution fastest… so you can help each [customer] so that you can self-improve."

At a May 2026 Code with Claude event, Niko Grupen, Harvey's Head of Applied AI, spoke about how each new wave of model capabilities — emergent reasoning, agentic automation, planning and orchestration — required a full re-architecture of the platform.

"If you asked me six months ago what our architecture looks like, I'd give a fundamentally different answer from what it looks like today. If we hadn't been willing to say 'Hey, we need to scrap this and go agent native' we simply could not have these capabilities in our platform right now."

Niko Grupen, Head of Applied AI, Harvey

05 Prototype, dogfood, productionize

Building with AI helps these startups create disruptive products with AI — the flywheel at the heart of their process.

Many of these startups have a key flywheel at the heart of their development process. Building with AI helps them create disruptive products with AI.

When developers advance their agentic coding practices, they have a stronger grasp on the model's capabilities and insights into how harness design evolves at the frontier. They can then use this inspiration in their own agents and products.

"We took inspiration from [Anthropic's] file vs embedding approach, which emboldened us to keep things simple in our own product. We avoided a lot of complexity that would have come from a RAG pipeline," said Chris, Omni. "We also saw how Claude Code's harness was enabling users to do things in parallel and adapted some of those concepts into our own UI."

It also helps them stay attuned to their own product performance.

"Because our app builder also uses Anthropic models behind the scenes, if we ever see a behavior on our product… we can quickly debug locally via Claude Code to tell whether it's model behavior or a harness issue. This has tremendously helped improve our triage cycles," said Mukund, Emergent.

The pattern we heard repeatedly was build an internal agent with Claude Code, use internally (dogfood), and depending on the response, promote to a customer facing product often using the Claude API, SDK, or Claude Managed Agents.

"We built our own AI agents [in our product] that teams interact with directly, including an agent in the SQL console and an AI SRE. We use Claude Code to build and iterate on these agents themselves. The tooling that powers our customers' AI experiences is, in part, built with AI," said Alexey, ClickHouse.

The Checklist

This guide covered a lot of ground. Here are the key tips consolidated on one page:

Chapter 1: Everyone ships

Chapter 2: Automate Tedium

Chapter 3: Trust, but verify

Chapter 4: Build for rebuilding

Startups on the frontier build at the frontier

These insights come from your peers building at the frontier and we hope you found them practical and actionable. The Claude startup community is a constant source of inspiration, best practices, and advice. You can join this community by:

Transform how your organization operates with Claude

Get the developer newsletter

Product updates, how-tos, community spotlights, and more. Delivered monthly to your inbox.

Please provide your email address if you'd like to receive our monthly developer newsletter. By submitting, you acknowledge the Anthropic Privacy Policy(opens in new tab) and can unsubscribe at any time.