Customize Claude Code with mods

Change how Claude Code behaves and looks with a few lines of TypeScript.

  • ProductClaude Code
  • DateOctober 1, 2026
  • Reading time5 min
  • Share

Today we're introducing mods, small TypeScript functions that change how Claude Code works. A mod can rewrite a prompt, add new UI, replace a built-in feature, or add entirely new functionality. You can write a mod yourself, or ask Claude Code to write one for you. Mods ship inside plugins, so you install and share them like any plugin. They work in the Claude Code CLI and desktop app.

Mods run with the same access to your machine as Claude Code itself. They aren’t sandboxed, and you should only install mods from sources you trust, the same way you'd install any code on your computer.

To see what mods can do, read our guide to building your first mod.

Why we built mods

Developers have asked for more control over how Claude Code works, without waiting for us to ship a feature. Hooks helped give users some of this control, but hooks can't rewrite events, draw new UI, or replace features. Mods can.

We want Claude Code to feel like yours, so you can shape it to the way you work. We shared the design for mods on GitHub before launch to get feedback from developers. Thank you to everyone who weighed in.

How mods work

Each time Claude Code does something, it emits an event. Examples include calling a tool, asking for permission, and drawing part of the screen. A mod is a function that hooks into one of these events. A mod can run before the event, after it, or instead of it. It can also wrap the event, running code both before and after. With one function, a mod can:

  • Rewrite a prompt before it reaches the model.
  • Block, rewrite, or retry a tool call.
  • Approve or deny a permission request.
  • Redact secrets from tool output before Claude reads it.

A mod can also change what you see. It can edit or replace part of the interface Claude Code draws, like a tool result or a question from Claude. It can add buttons and inputs, and other mods can respond when you press them. Today, a mod can target the terminal, the desktop app, or both.

When several mods hook the same event, they run in the order they load. The first mod to load sees the event first and the result last. This lets you stack mods from different authors.

You can also use Claude Code to mod Claude Code. Ask Claude to create a mod, and it can write the TypeScript, install it, and hot reload it in your session.

Swap built-in features for your own

Some built-in features of Claude Code now ship as mods. For example, the built-in /diff feature is now a mod, so you can turn it off (in /plugin) or replace it with your own version. We plan to move more built-in features to mods over time, so you can pare Claude Code down to a small core and add back only what you want.

Mods for teams and enterprises

Mods ship inside plugins, so your existing plugin controls apply. Admins can allow or block plugin marketplaces. On Team and Enterprise plans, an owner sets this in the admin console. On Claude API and third-party API plans, admins push managed settings to users' machines.

On Team and Enterprise plans, and on any machine with managed settings, a built-in mod called sec-default (“security default”) loads first. It stops mods that users install from doing risky things, like overriding your permission deny rules. You can view the source code to see what it restricts. Admins can load their own mods first instead. If you do, add sec-default to your list to keep its restrictions.

Teams can also use mods to build their own controls and functionality. For example:

  • CI/CD status: a mod can show your pipeline’s status in a pane beside the conversation, and update it as builds pass or fail.
  • Production safeguards: a mod can require confirmation before any command touches production config.
  • Audit logging: a mod that loads first can record every call that every other mod makes.

Getting started

Mods are available today in the Claude Code CLI and desktop app. Install plugins that include mods from the Claude directory or by running /plugin in the CLI. To share a mod, package it in a plugin and submit it to the directory.

To build your own mods, read our getting started guide or see the documentation.

Transform how your organization operates with Claude

Get the developer newsletter

Product updates, how-tos, community spotlights, and more. Delivered monthly to your inbox.

Please provide your email address if you'd like to receive our monthly developer newsletter. You can unsubscribe at any time.

Customize Claude Code with mods in TypeScript | Claude by Anthropic