Claude Code on the web

  • ProductClaude Code
  • DateOctober 20, 2025
  • Reading time4 min
  • Share

Update: Cloud sessions (previously known as Claude Code on the web) are now generally available for Pro, Max, Ultra, and Team users, and for Enterprise users with premium seats or Chat + Claude Code seats. Read the docs for the latest information, or our field guide to cloud sessions. September 23, 2026.

Today, we're introducing Claude Code on the web, a new way to delegate coding tasks directly from your browser.

Now in beta as a research preview, you can assign multiple coding tasks to Claude that run on Anthropic-managed cloud infrastructure, perfect for tackling bug backlogs, routine fixes, or parallel development work.

Run coding tasks in parallel

Claude Code on the web lets you kick off coding sessions without opening your terminal. Connect your GitHub repositories, describe what you need, and Claude handles the implementation.

Each session runs in its own isolated environment with real-time progress tracking, and you can actively steer Claude to adjust course as it’s working through tasks.

With Claude Code running in the cloud, you can now run multiple tasks in parallel across different repositories from a single interface and ship faster with automatic PR creation and clear change summaries.

Flexible for every workflow

The web interface complements your existing Claude Code workflow. Running tasks in the cloud is especially effective for:

  • Answering questions about how projects work and how repositories are mapped
  • Bugfixes and routine, well-defined tasks
  • Backend changes, where Claude Code can use test-driven development to verify changes

You can also use Claude Code on mobile. As part of this research preview, we’re making Claude Code available on our iOS app so developers can explore coding with Claude on the go. It’s an early preview, and we hope to quickly refine the mobile experience based on your feedback.

Security-first cloud execution

Every Claude Code task runs in an isolated sandbox environment with network and filesystem restrictions. Git interactions are handled through a secure proxy service that ensures Claude can only access authorized repositories—helping keep your code and credentials protected throughout the entire workflow.

You can also add custom network configuration to choose what domains Claude Code can connect to from its sandbox. For example, you can allow Claude to download npm packages over the internet so that it can run tests and validate changes.

Read our engineering blog and documentation for a deep dive on Claude Code’s sandboxing approach.

Getting started

Claude Code on the web is available now in research preview for Pro and Max users. Visit claude.com/code to connect your first repository and start delegating tasks.

Cloud-based sessions share rate limits with all other Claude Code usage. Explore our documentation to learn more.

Transform how your organization operates with Claude

Get the developer newsletter

Product updates, how-tos, community spotlights, and more. Delivered monthly to your inbox.

Please provide your email address if you'd like to receive our monthly developer newsletter. You can unsubscribe at any time.