Customize Claude Code with plugins

Claude Code now supports plugins: custom collections of slash commands, agents, MCP servers, and hooks that install with a single command.

  • Product Claude Code
  • Date October 9, 2025
  • Reading time 5 min
  • Share

Share your Claude Code setup with plugins

Slash commands, agents, MCP servers, and hooks are all extension points you can use to customize your experience with Claude Code. As we've rolled them out, we've seen users build increasingly powerful setups that they want to share with teammates and the broader community. We built plugins to make this easier.

Plugins are a lightweight way to package and share any combination of:

  • Slash commands: Create custom shortcuts for frequently-used operations
  • Subagents: Install purpose-built agents for specialized development tasks
  • MCP servers: Connect to tools and data sources through the Model Context Protocol
  • Hooks: Customize Claude Code's behavior at key points in its workflow

You can install plugins directly within Claude Code using the /plugin command, now in public beta. They’re designed to toggle on and off as needed. Enable them when you need specific capabilities and disable them when you don’t to reduce system prompt context and complexity.

Product screenshot showing Claude Code plugin menu

Moving forward, plugins will be our standard way to bundle and share Claude Code customizations, and we’ll continue to evolve the format as we add more extension points.

Use cases

Plugins help you standardize Claude Code environments around a set of shared best practices. Common plugin use cases include:

  • Enforcing standards: Engineering leaders can maintain consistency across their team by using plugins to ensure specific hooks run for code reviews or testing workflows
  • Supporting users: Open source maintainers, for example, can provide slash commands that help developers use their packages correctly
  • Sharing workflows: Developers who build productivity-boosting workflows—like debugging setups, deployment pipelines, or testing harnesses—can easily share them with others
  • Connecting tools: Teams that need to connect internal tools and data sources through MCP servers can use plugins with the same security and configuration protocols to speed up the process
  • Bundling customizations: Framework authors or technical leads can package multiple customizations that work together for specific use cases

Plugin marketplaces

To make it easier to share these customizations, anyone can build and host plugins and create plugin marketplaces—curated collections where other developers can discover and install plugins.

You can use plugin marketplaces to share plugins with the community, distribute approved plugins across your organization, and build on existing solutions for common development challenges.

To host a marketplace, all you need is a git repository, GitHub repository, or URL with a properly formatted .claude-plugin/marketplace.json file. See our documentation for details.

To use plugins from a marketplace, run /plugin marketplace add user-or-org/repo-name, then browse and install plugins using the /plugin menu.

Discover new marketplaces

Plugin marketplaces amplify the best practices our community has already developed, and community members are leading the way. For instance, engineer Dan Ávila's plugin marketplace offers plugins for DevOps automation, documentation generation, project management, and testing suites, while engineer Seth Hobson has curated over 80 specialized sub-agents in his GitHub repository, giving developers instant access via plugins.

You can also check out a few example plugins we've developed for PR reviews, security guidance, Claude Agent SDK development, and even a meta-plugin for creating new plugins.

Getting started

Plugins are now in public beta for all Claude Code users. Install them with the /plugin command and they'll work across your terminal and VS Code.

Check out our documentation to get started, build your own plugins, or publish a marketplace. To see plugins in action, try this multi-agent workflow we use to develop Claude Code:

/plugin marketplace add anthropics/claude-code

/plugin marketplace add anthropics/claude-code
/plugin install feature-dev

Transform how your organization operates with Claude

Get the developer newsletter

Product updates, how-tos, community spotlights, and more. Delivered monthly to your inbox.

Please provide your email address if you'd like to receive our monthly developer newsletter. You can unsubscribe at any time.