Remote MCP support in Claude Code

Connect your favorite development tools and data sources securely to Claude Code through remote MCP servers.

  • Product Claude Platform
  • Date June 18, 2025
  • Reading time 3 min
  • Share

Today, we’re announcing support for remote MCP servers in Claude Code. Connect your favorite tools and data sources to personalize your coding experience without needing to manage local servers.

Using Claude Code as your primary development interface

Claude Code can access both tools and resources exposed by MCP servers, giving it the ability to pull context from your third-party services—such as dev tools, project management systems, and knowledge bases—and take actions within those services.

You can integrate Claude Code with any remote MCP server, and the growing ecosystem of servers means that new capabilities are constantly coming online.

For example, by integrating Claude Code with the Sentry MCP server, you can access errors and issues from Sentry. Then, you can debug using the context of those issues without leaving your terminal.

You can also integrate Claude Code with the Linear MCP server to work with the context of your active projects.

“Linear's MCP integration brings Linear projects and issues directly into Claude Code,” shares Tom Moor, Head of Engineering at Linear. “With structured, real-time context from Linear, Claude Code can pull in issue details and project status—engineers can now stay in flow when moving between planning, writing code, and managing issues. Fewer tabs, less copy-paste. Better software, faster.”

Seamless connections with minimal maintenance

Remote MCP servers offer a lower maintenance alternative to local servers: just add the vendor’s URL to Claude Code—no manual setup required. Vendors handle updates, scaling, and availability, so you can focus on building instead of managing server infrastructure.

Claude Code also features native OAuth support for remote MCP servers, ensuring secure connections to your existing accounts. Simply authenticate to your servers once, and Claude Code handles the rest—no API keys to manage or credentials to store.

Getting started

Remote MCP server support is available now in Claude Code. View the documentation to get started or explore our MCP directory with recommended servers.

Transform how your organization operates with Claude

Get the developer newsletter

Product updates, how-tos, community spotlights, and more. Delivered monthly to your inbox.

Please provide your email address if you'd like to receive our monthly developer newsletter. You can unsubscribe at any time.