Claude Design now stays on brand for daily work
Update, September 2026: Claude Design now works inside any conversation with Claude, including Claude Code and the Artifacts tab, in beta on paid plans. Slide decks have their own starting point in Claude Slides. Details in the launch post.

Claude Design now sticks to your design system across projects, works fluidly with Claude Code, lets you edit directly on the canvas, and connects to more tools you already use. It has a new home in the sidebar on the Claude desktop app; https://claude.com/product/design
Our goal remains the same as before: letting you explore more directions than a deadline usually allows and making the handoff to polish or build as easy as possible. That goal now serves a lot more people. Over one million people used Claude Design in its first week, and your feedback is shaping what we build next.
Build with your design system components
We rebuilt the design system import to give you more flexibility and increase precision. Bring in one or several design systems from a GitHub repo, design files, or raw uploads. Claude builds with your components, checks its output against your design system, and makes corrections before you see it. For larger teams, a new admin role can approve one standard system and lock down edits, so the work always matches your company guidelines.
Move between design and code
It's now easier to move between working in Claude Design and Claude Code while keeping your work synced. Use /design-sync to pull in your design system, so everything you build in Claude Design starts from your existing components. When a design is ready to become software, you can hand it off to Claude Code, which continues from your existing work instead of starting over from a screenshot.
Prefer to begin in Claude Code? Ask for a design from your session on desktop or in the terminal, or use /design to create, edit, and sync design projects. Import a design into your codebase, turn your code into a live prototype, or let Claude carry a project all the way through.
“"Claude design gives me the intelligence of frontier models with the functionality & capabilities of tried & true design tools. Anytime I'm working on design directions for Tenex's site, new brand assets, or presentations, Claude Design is the first place I go. The combination of approachable UX with strong taste & design instinct is why it's become a core part of my tech stack. And then the hand-off between Claude Design and Claude Code makes the process of prototype to production seamless." - Alex Lieberman, Cofounder, Morning Brew & Tenex”
Steadier for daily work
Our new editor gives you direct, fine-grained control over every element of your designs. New, rich layout controls let you drag, resize, and align elements. Hundreds of stability fixes make the editor hold up under real use.
Claude Design also now shares usage limits with the rest of your work with Claude, including Claude Code, so most people will get much more headroom to create, and those hitting limits will do so less often.
From the canvas to the tools you use
Export reliably to PDF, PowerPoint, or HTML, or send your work to the apps you already use—the list of connectors includes Adobe, Base44, Canva, Gamma, Lovable, Miro, Replit, Vercel, and Wix.
“Replit and Anthropic share a belief that anyone, anywhere should be able to bring their ideas to life with AI. Our mutual goal is to meet builders wherever ideas begin. The Claude Design MCP integration is a natural next step: builders can now design on-brand apps in Claude Design and build, refine, and ship them in Replit, all in one seamless experience.”
“At Lovable, we believe the people closest to a problem should have the power to solve it themselves. Through our partnership with Claude Design, we're excited to see even more people sketching out solutions for the world around them. Now they can seamlessly bring those ideas to life inside Lovable as production-ready applications.”
“Generating a deck is the easy part now; making it yours has always been the hard part. Connecting Claude Design to Gamma closes that gap, we built this with Anthropic so anything you design in Claude can move straight into Gamma, fully editable, the moment you want to take it further.”
“Wix has always been a home for designers - we're now excited to be taking that one step further with Anthropic. Claude Design connects seamlessly to Wix Headless, giving designers a straight path to Wix's backend infrastructure without leaving their creative process. The design community can now take their UX vision from first sketch to a fully functional, scalable product - exactly the way they imagined it.”
“Adobe’s mission is to empower everyone to create — wherever they choose to work. We're excited to build on our Anthropic collaboration, making it possible for anyone to start their concepts in Claude and use the Adobe for creativity connector to take social posts, presentations, flyers and more from draft to done in Adobe Express. Marketers can also turn an idea from Claude Design into a personalized, on-brand website or email campaign ready to deliver to customers in just a few clicks with Adobe Experience Manager and Adobe Journey Optimizer.”
“Miro is where teams come together to turn ideas into impactful decisions, on a shared canvas built for collaboration. Connecting with Claude Design means a concept can land on that canvas early, ready for the whole team to refine and build on together. It's been great working with Anthropic to make that first step from idea to alignment feel effortless.”
“At Vercel, we're focused on shortening the path from idea to production. That's why we like Claude Design. Designers and developers can take a first concept all the way to a polished, on-brand interface, then push it straight to Vercel to ship.”
“We've loved partnering with Anthropic and seeing how users turn an initial prompt in Claude Design, into real, usable work inside Canva's AI and design platform. Design is deeply human. People don't just want faster ways to create, they want their work to feel personalized and full of intent. Canva brings that layer to the process, helping people move from idea to outcome while staying in control of the design. We're excited to keep building on this.”
Getting started
Claude Design is in beta on paid plans. It's on by default on Pro, Max, and Team plans and off by default on Enterprise, where an admin turns it on in Organization settings > Artifacts for the whole organization or for specific groups. On Team and Enterprise plans, links are shared inside your organization by default. Ask for a design in any conversation with Claude, including Claude Code, start one from the Artifacts tab, or keep using claude.ai/design. Bring in your design system and create. No ideas? Ask for three directions on your next landing page, and pick the one worth refining.