Introducing Claude Duet
Claude Duet is now available on Pro, Max, Ultra, and Team plans in supported countries, with no waitlist.
Update, December 10, 2026: Claude Duet is now out of research preview. It’s included in Pro, Max, Ultra, and Team plans in supported countries, with no waitlist. Learn more.
Today, we’re opening a research preview of Claude Duet, a new app where Claude works as a proactive agent. It comes to you with what needs your attention, completes tasks you ask of it, keeps working even when you step away, and checks with you before it acts on your behalf. We built Claude Duet for professionals and small business owners with more on their plates than they can track.
It’s available as a standalone app on iOS and Android, and on claude.ai. Claude Duet is included in Pro, Max, Ultra, and Team plans and uses the same usage limits as the rest of Claude. Get started (opens in new tab) with Claude Duet.
Put your attention where it matters most
We designed Claude Duet to be a partner you can trust. Professionals of all kinds have to juggle many decisions a day, and we think they’ll find Claude Duet most useful. It helps you prioritize where to spend your time and energy, and to leave room for the ambitious projects that felt impossible or daunting before.
What makes Claude Duet so helpful is its judgment. We designed it around Claude Opus 5.5 (opens in new tab) and built it to be resourceful and to decide what needs you, what can wait, and when to check with you first.
Each morning, it sends you a short brief on the most important items across your connected apps. Throughout the day, it keeps tabs on those apps and messages you only when something needs your attention. You can also hand it tasks of all shapes—from simple administrative tasks of scheduling meetings to more complex ones, such as building dashboards with dozens of tools, creating financial or sales forecasts, prototyping, and building web apps.
Safety and discretion are built in
Claude Duet draws on years of security, safety, and privacy work on agents, both our own and the infrastructure businesses use to run theirs:
- Claude Duet draws on our framework for trustworthy agents (opens in new tab), which also guides agents like Claude Code and Claude in Chrome.
- Claude Duet’s handling of credentials follows the design we use for Claude Managed Agents (opens in new tab), so it never directly sees your passwords or sign-in tokens.
- Actions are approved by our auto mode classifier (opens in new tab), the same safeguard that protects Claude and Claude Code from taking steps you didn’t ask for.
- Claude Duet’s defenses against hidden instructions and prompt injection come from our browser-use research (opens in new tab), and our models and safeguards also cover this more broadly.
- We run adversarial tests for Claude Duet’s security infrastructure. Red teams and an external firm penetration tested Claude Duet, and it’s covered by our public bug bounty program (opens in new tab).
How Claude Duet handles sensitive information. We’re also releasing Claude Duet with a new dedicated classifier and safety system prompt that checks each message and guards against leaks of sensitive information. An agent that reads email and sends messages for you is constantly deciding where information should go. This new classifier and prompt are designed to reject requests to share the strictest tier of information, including credit card numbers and government identification. Other sensitive information, such as health or personal finances, are let through only when you’ve explicitly instructed Claude Duet to send it.
We’re continuing to develop and strengthen these protections, and will share more details about how Claude Duet is designed for safety in the coming days.
How testers are using Claude Duet
People at Anthropic have been using Claude Duet to accomplish more, but also to leave more room for thinking and being present. Boris Cherny, who leads our Claude Code team, talks through his mental to-do list with Claude Duet on walks, instead of saving the work for his desk. Chelsea Larsson, who leads our model and product behavior design team, hands Claude Duet her to-do list before leaving to be with her kids and it saves the results for an evening report. And the team behind Claude Duet uses it to build the product. Karan Ahuja, who leads the team, works with it to schedule user interviews, partner with him on prototypes, and even ship code.
We gave small business owners and entrepreneurs early access to Claude Duet, and some have been using it to help run their businesses. Here’s what some of them said:

Jess gets a rundown from Claude Duet each morning. One day, without being asked, it flagged a property showing that was on her calendar for the wrong day. “[This is] exactly the kind of thing I want caught without having to ask,” she said.

Amin owns Shahs of Kabob in South Florida with about 110 employees. He’s used Claude Duet for accounting, customer support, and marketing, and has worked through his invoices store by store. “It brings it all together,” he said. “I don’t need to open up 100 tabs.”

Mya had a call coming up with a potential client. Claude Duet saw it on her calendar and prepared a brief. It also noticed the call fell right before her flight and offered to move it. “I didn’t realize that it was right before my flight,” she said. “I love that proactivity.”
How Claude Duet works
Your context from Claude is the foundation. Claude Duet carries over your memory, skills, and connected apps from your Claude account, so setting it up requires minimal work. What changes is how you work together: Claude Duet comes to you first, and you can message it through typing or voice in one ongoing thread, so a quick reply and a weeklong project both start in the same place.
Work continues when you step away. Claude Duet has a virtual machine with its own browser, so it doesn’t require your laptop or phone to be on. Describe a task in a short message, and it works out which apps to use and what steps to take in the background. You’ll receive a notification when the task is complete or needs your review.
Receive a message when something needs you. Claude Duet checks your connected accounts every few hours, because checking nonstop would use up your plan’s limits much faster. We’re continuing to test its judgment about when to message you, and we’ll keep tuning it based on what testers tell us. You can also tell it what you want to hear about and how often.
Important decisions stay with you. Claude Duet reads, drafts, and prepares work on its own. It’s built to check with you before important actions, like sending an email or making a purchase, but it won’t always ask first, for example when it runs a task you’ve scheduled. A few things are off-limits even with your approval, like trading securities or moving money between accounts. You’re also able to disconnect any app Claude Duet has access to.
Connect with the tools your business runs on. Claude Duet can use the over 6,000 connectors and plugins in the Claude Marketplace (opens in new tab) to:
- Find the Gmail and Slack messages you’ve missed and help you reply.
- Check Intuit QuickBooks or Stripe for unpaid invoices and draft reminders.
- Prepare and run payroll in Gusto, with hours, bonuses, and reimbursements filled in.
- Draft a job posting and, once you edit and approve, post it to LinkedIn.
- Help prepare agreements and send them for review and signature through Docusign.
- Draft follow-up emails using the contact and deal history in HubSpot.
- Turn your product launch into a social campaign in Canva.
- Set up, design, and manage your Shopify store. Coming soon, a richer visual editor will let you design your storefront and preview it before anything goes live.
In the US, you can also use Claude Duet to purchase things for your business using Link, Stripe’s digital wallet. Claude Duet confirms the item with you, and Link asks you to approve the spend. It then pays with a virtual card, so your real card number isn’t shared. In the US, it can also use Shop Pay from Shopify to check out at online stores. Coming soon, with your permission, it will be able to sign in to sites with logins you’ve saved in 1Password.

Get started with Claude Duet
Claude Duet still might misread a thread or miscalibrate what’s urgent. We built its core functionality around work, so personal errands, such as booking tickets, aren’t quite as strong. You can watch its browser as it works and take over at any time. Claude Duet lives in its own app, separate from the main Claude app, and what we learn from users will shape how the two work together.
Claude Duet shares your plan’s usage limits with the rest of Claude, and it uses them differently than a typical conversation does. Its background checks count toward those limits, and larger tasks, like building a financial model or a deck, require more model turns and background work.
Claude Duet is now available to Pro, Max, Ultra, and Team subscribers, except in the EEA, the UK, and Switzerland. Get started (opens in new tab) by downloading the app.