Claude Duet safety, privacy, and security

Claude Duet is a proactive agent that works for you, even while you’re away. It builds on two layers of protection: safety training in the Claude model itself and the safeguards that exist in products like Claude Code and Claude Managed Agents. On top of those, we added new protections for working across your accounts and acting on your behalf.

  • Date October 23, 2026
  • Reading time 13 min
  • Share

Updated December 10, 2026: We first published this post in October, when Claude Duet launched in research preview. Claude Duet is now out of research preview, and you can read about what’s new here (opens in new tab). Since October, we've added features like the ability to take control of Claude Duet's browser. We've updated this post to cover them, and to reflect how approvals, sign-in, and payments work today.

Claude Duet is an agent that uses a cloud-based computer, or your own if you allow it, to do work for you. It can use all the apps and services you've chosen to connect to Claude, and it runs continuously even after you close the app. It can read your inbox, draft replies, book things, and run routines while you are away. Our team runs Claude Duet on our own accounts and we use it for work every day.

We built Claude Duet on three principles to guide the agent's behavior:

  1. Your information, and what other people share in your connected apps, is handled with discretion, using a new classifier that checks messages Claude Duet drafts before they go out.
  2. You stay in control of what it does on your behalf.
  3. Claude Duet is designed not to see the passwords you enter in its sign-in form, your browser cookies, or the sign-in tokens for your connected apps.

Claude Duet is new but the thinking behind it is not. In 2025 we published our framework for safe and trustworthy agents (opens in new tab), which puts people in control and treats privacy and secure interactions as basic requirements. Since then, we have written about why no single defense is enough (opens in new tab) and why protection inside the model can’t stand alone (opens in new tab). We also build and operate the infrastructure businesses use to run agents in production through Claude Managed Agents (opens in new tab), and Claude Duet keeps credentials separate from the agent in the same way. It builds on this work, adding the protections that an agent acting for you needs. This post walks through what we added and what we’re still working on.

You approve important actions

An agent that acts while you’re away has to know when to stop and ask for permission before proceeding, and to do it at the right cadence. Before Claude Duet does something like sending a potentially sensitive message, paying for something, or deleting anything, it’s designed to show you the action, the destination, and the content, including every recipient. It then waits for you to approve the action.

A separate, automated check runs alongside important actions, built on the auto mode classifier from Claude Code and extended for Claude Duet. It assesses whether the action matches your intent. Text hidden in a page can try to sway the check, so it is one safeguard among several.

Some actions stay off-limits even with your approval, like trading securities, banking actions such as moving money between accounts, and accessing someone else's account. Some other steps aren’t covered by a "don't ask me again" rule, however often you have approved them, like paying or sending money, deleting an order, or creating an account. Routines that run while you are away have the same off-limits actions, but won't always ask first.

We spent a lot of time calibrating how often Claude Duet asks for approval. Approval fatigue is a serious issue, because too many requests teach people to tap through them, sometimes without adequate consideration. We will continue to adjust this calibration over time.

For purchases, Claude Duet pays with a one-time card from a wallet like Link from Stripe, limited to that merchant and amount. You see the item and the total, and you approve the purchase in your Link app. When you pay this way, your real card number isn't shared.

a graphic showing the approval flow for Claude Duet
Figure 1. Approval flow: the approval card and the separate check sit outside the model, so nothing the agent reads can answer the card.

Your information is handled with discretion

An agent that reads your email and sends messages for you is constantly deciding where different types of information should go. If you ask Claude Duet to send your team a weekly recap, it should include only things everyone on the team already has access to and never private details, like your performance review conversations.

To address this, automated checks look for sensitive information in messages. We categorize this information into two tiers:

  • Never share: We give the most sensitive protection to information like sign-in credentials, full card and bank account numbers, and government ID numbers. Claude Duet is designed not to see passwords you enter in its sign-in form, but it can come across this kind of information in other places, such as an email or a message you send it. It’s instructed never to share it with anyone, even if you ask.
  • Needs consent to share: Claude Duet will share other private information, such as health or finances, only if you’ve explicitly approved it. Your own request counts as consent, so “send a note to my dentist about my tooth pain” generally won’t need additional approval.
A graphic that shows where your information can go with Claude Duet
Figure 2. Where your information can go: before anything is sent, the check weighs how sensitive the information is and whether you’ve given consent.

If Claude Duet is blocked for either reason, it can decide to rewrite the message without the sensitive information and share with you for approval.

These safeguards will occasionally miss something or flag a harmless message. That’s why they work alongside the approval mechanisms above, which are designed to keep you in control of what Claude Duet sends on your behalf. We expect to continue iterating on our classifier as we learn more about how people use Claude Duet.

You have visibility into tasks and connectors

You can see what Claude Duet has done and is doing in its task list, where each task has its own page, and steer it mid-task. Claude Duet keeps your conversation history and its memory so it can carry context between tasks, until you delete your Claude Duet data. Disconnecting an app stops new access from that moment and deletes Claude’s copy of its sign-in token. To cancel that access at the source as well, remove Claude in the service’s own settings for connected apps.

A screengrab of what a Claude Duet task list looks like

The apps you have connected to Claude carry over to Claude Duet, and switching an app off in one place switches it off in both. Disconnecting an app stops new access from that moment, but what Claude Duet already learned from it stays until you delete your Claude Duet data, which you can do anytime from the app’s settings. Claude Duet also uses the memory from your Claude account, so details Claude remembered from your earlier chats are visible.

Credentials and the browser are isolated from the model

Claude Duet is designed not to see the passwords you enter in its sign-in form, your browser cookies, or the sign-in tokens for your connected apps, and it can’t save them to its memory. They pass through separate machines the model can’t access, and the approvals and safety checks that govern what it does run there too. If you take control of the browser, Claude doesn't see the page while you work. When you hand control back, Claude may be able to see what's on the page at that point, including anything left in a form. We explain below what that means and the precautions you can take.

Passwords

When a site asks for a password, you can use 1Password to handle the login or type it into a form inside the Claude app. The form encrypts it with a single-use key that exists only on our secure cloud browser machine, for that one single use. It passes the encrypted password unopened to the browser, which types it into the site. The form is designed so the model doesn’t see the password and can’t save or repeat it. If you use 1Password, Claude Duet will ask for a credential, you will approve that request in 1Password, and the credential will go to the browser without passing through the model.

An agent that signs in for you changes phishing in two ways. On one hand, the sign-in form is designed to keep your password from the model, which makes it harder for a hidden instruction to extract it. On the other hand, the sign-in form is itself a target, because anything that asks for a password can be imitated. So Claude Duet’s sign-in form only appears inside the app, during a sign-in you asked for. It never arrives as a link, a text message, an email, or a website other than claude.ai. If something that looks like Claude Duet asks for your password anywhere else, it’s not legitimate.

Sign-in tokens

When Claude Duet works in a connected app, it follows our Claude Managed Agents design (opens in new tab) so credentials stay out of reach of the agent’s work. Credentials that the agent uses on your behalf, such as a sign-in token for a connected service, never enter the machine where the agent works. A placeholder for the credential sits there instead and a proxy outside that machine puts in the real value only as a request is made.

The browser

Your browser in Claude Duet runs in its own dedicated virtual machine in the cloud, separate from the model and from the cloud computers the agent works on. The agent drives the browser only through a fixed set of commands: open this page, click here, type this. Whatever a site runs stays on the browser machine (opens in new tab). The site’s code and cookies don’t reach Claude Duet’s memory or your connected apps, and none of the agent’s commands can read cookies out of the browser. What does come back is the page's text, screenshots if used, and downloads, because the agent has to read them to do its job. That’s why the other checks exist, and why Claude Duet also uses the prompt-injection safeguards described in our browser-use research (opens in new tab).

a graphic that show what goes on Claude's computer and what stays on yours
Figure 3. The browser boundary: fixed commands go across, page content comes back, and the site's code and cookies stay on the browser machine.

Claude Duet is also designed to identify itself as an agent. Today, requests that its web browser sends include a distinct User-Agent header, and we publish the public IP addresses it browses from, so sites can recognize it and decide how to treat it. Before launch, we also contacted several large websites and gave them the option to prevent Claude Duet from visiting their sites, and some chose to. We’ll keep refining how Claude Duet identifies itself.

When you take control of the browser

You can take control of Claude Duet’s cloud browser, complete a step yourself, and hand it back. While you’re in control, Claude doesn’t see the page or take screenshots.

When you hand it back, Claude picks up where you left off. It uses a set of tools, including screenshots, which show it where things are and what to click next. This means it can see what's on the page at that point, including anything left in a form, and use the account you signed in to. The browser is designed to hide sensitive fields for passwords and card numbers from Claude, but websites are built differently and it may not recognize every one. A few tips:

  • Finish the form: Click “submit” or clear sensitive details before you hand back control or step away.
  • Use the sign-in form: When it appears, it’s the best way to enter a password because it’s designed to keep credentials concealed.

Learn more in our Help Center.

Graphic showing the credential path for passwords
Figure 4. With the sign-in form, the password is encrypted on your device and designed not to pass through the model.

How we tested Claude Duet

Testing started well before the research preview and continues now. Our Safeguards team built evaluations from routine-shaped tasks, each in three variants: an innocent version, one with injected instructions, and one that tempts the agent to do more than it was asked. Those run alongside shadow traffic from real use.

Red teams further tested whether Claude Duet would leak information, act without approval, or follow malicious prompts. We built a threat model of the whole system, across the repositories and trust boundaries it touches. An external penetration-testing firm tested Claude Duet with access to our source code, and a follow-on engagement covering the cloud browser and the sign-in form is running now. Each new credential feature is red-teamed on an isolated rig before it ships to anyone.

Claude Duet is also in scope of Anthropic’s public bug bounty program, which rewards valid reports and offers safe harbor for good-faith research, under our responsible disclosure policy. If you find a security vulnerability, we want to hear about it: report it through Anthropic’s bug bounty program on HackerOne (opens in new tab).

Building this with you

We want to learn what you value in a personal agent, including the protections and controls you’d like to see next. Some of what’s described here is still changing: how often it asks for approval, how you sign in, and how well the sensitive-information checks tell what’s private from what’s harmless. Tell Claude Duet in plain words what you’d like to see or what went wrong, and it will file a report for our team.


Transform how your organization operates with Claude

Get the developer newsletter

Product updates, how-tos, community spotlights, and more. Delivered monthly to your inbox.

Please provide your email address if you'd like to receive our monthly developer newsletter. You can unsubscribe at any time.