Work has a new rhythm with Claude Duet

Claude Duet is now out of research preview and available in more than 150 countries for Pro, Max, Ultra, and Team plans, with no waitlist. We're working to bring it to the EEA, the UK, and Switzerland next.

  • Product Claude Duet
  • Date December 10, 2026
  • Reading time 8 min
  • Share

Claude Duet (opens in new tab) is a proactive agent for work, available as a standalone app. Throughout the day, it checks connected tools like your email and calendar and picks up tasks without waiting to be asked. It might propose a time for your next client call, build a slide deck you've been putting off, or prototype a website update from a meeting transcript. It can tee up drafts in the apps you use while you stay in control of what gets sent.

Much of the workday goes into keeping track of what's happening, updating documents, and communicating across different apps. Senior executives often have staff to help with this, but most people handle it themselves.

We built Claude Duet to be a partner in that work, so more people can make room for the decisions and projects that matter most. It runs on Claude Opus 5.5 (opens in new tab) by default, which holds context well over long, complex projects and is our strongest daily driver for knowledge work and computer use.

Claude Duet has its own computer and browser in the cloud, so it can keep working while you're away. Every morning, it sends you a short brief, which may include your priorities, overnight updates, and prep for the day's meetings. As your day goes on, it tells you what's urgent and what can wait, so you stay on top of what needs your attention and effort. You can message it in one ongoing conversation, as you would a teammate, and hand it objectives instead of straightforward tasks.

“Claude Duet is the closest thing I've had to a chief of staff who never clocks out. It reads everything, flags what needs me, and does the prep before I ask. The time savings are nice, but the real change is coverage. I can follow far more of the business than one person could and still know what's moving.”

Curtis Salinas, Head of Business Technology, Harvey

Claude Duet is now available on iOS, Android, Mac, and the web to all Pro, Max, Ultra, and Team subscribers, except in the EEA, the UK, and Switzerland, where we are working to add support.

Get started with Claude Duet by downloading the app (opens in new tab). Enterprise plans can request private beta access by either reaching out to their account team or filling out our contact sales form (opens in new tab).

What we learned and improved from the research preview

An agent that comes to you and works on its own has to decide when to check in, when to ask for permission, and when a task is done. When we opened the research preview (opens in new tab), we started with startups, founders, and small businesses, who helped us hone its judgment and make interactions more delightful, before expanding to more users and countries.

What we learned shaped the version of Claude Duet rolling out today in four ways: it finishes more of the work, interrupts you less often, integrates more deeply with other Claude products, and shows you more of what it's doing.

Finishing more of the work

Identifying where and when work needs to be done is only half of the job. We worked on making Claude Duet more proactive and thorough, so instead of sending you a list of steps, it will complete more of them itself and hand the work back to you for review.

To help take work further, Claude Duet connects with the tools your business runs on, with over 15,000 connectors and plugins in the Claude Marketplace (opens in new tab). For sites where there's no connector, it can use its own remote browser. You can also opt into computer use on the Mac, or give it read-only access to files you pick.

Finding the right balance with check-ins and approvals

Too many messages or requests add to the noise of a workday, but too few risk missing something important. In research preview, Claude Duet occasionally raised things that didn't need your attention, or asked too often for you to approve routine tasks. It now asks about a third less often before starting email, calendar, and document-related work, and when it does need a decision, it includes a recommendation so you can decide quickly.

You can also give it a standing rule, like letting it post updates in a particular Slack channel without asking first, and continue to leave feedback in the chat to help improve it. It's still designed to ask for your approval before higher-risk actions like payments and deletions.

Claude also spends more time reasoning before it sends a morning brief or a check-in, so its summaries are more accurate and its messages are clearer and shorter. It's also better at timing notifications and waiting for a pause in the conversation before sending.

One place to coordinate across other Claude products

Many early users enjoy having a separate app that's built for coordinating their work across Claude. You can now start a project or Claude Code session from the app, and choose what it can read and act on. Claude Duet can message your Claude Code sessions and projects without a permission card each time, and Auto mode checks each one. Claude is designed to still ask you about significant requests.

More visibility into what Claude Duet is doing

When we first opened the research preview, users couldn't yet see Claude Duet navigating a website, so a task like signing in may have stalled out. Now you can watch its browser, take over at any time, and hand it back to Claude after a step like signing or paying for something. In eligible countries, it can sign in to sites with logins you've saved in 1Password, and we plan to add a built-in password manager soon.

Claude Duet's browser and secure form are also designed not to see your credentials. When you're done filling out the form, submit or clear it and Claude will pick it up from there using any account you've signed in to.

All of Claude Duet's active, saved, and past tasks are now in one place with the Tasks tab. While channels are where you talk about the work with Claude, Tasks are a shared to-do list between you and Claude where you see what's in progress and steer the work it's doing.

Stronger safeguards and controls

Claude Duet draws on our years of security, safety, and privacy work on agents (opens in new tab)—both our own and the infrastructure businesses use to run theirs. It's designed to handle your information securely, with discretion. Before important actions, a separate safety system called a classifier checks that the action Claude Duet is about to take is in line with what you asked for. This is the same safeguard that protects Claude and Claude Code.

You can delete your history or reset what it remembers, and it asks before it learns your writing style. We've also strengthened the safeguards that keep sensitive information where it belongs.

We're continuing to build upon these protections, and will share more about how we designed them in the coming days.

How people use Claude Duet

We're hearing that customers now run core parts of their work through Claude Duet, such as prioritizing contract negotiations, working through invoices from several locations, or finding gaps in their company's systems. With help carrying that load, they can do their best work.

Start each day a step ahead

When your calendar is full, preparation is the first thing to slip. Claude Duet's morning brief pulls together what you need for the day: for example, the proposal you're meant to read, who will be on your calls, and a recap of the latest discussions. It flags calendar conflicts ahead of time, like a meeting scheduled over a trip to the airport, and offers to make adjustments.

Stay on top of what needs you

Claude Duet follows the connected chats and channels you're in and flags what's time-sensitive, even when you weren't tagged. It also keeps track of what you've committed to, like an update you promised to send to your manager, and even drafts one proactively for you to review.

Talk through goals big and small

Claude Duet can help with different kinds of work—from simple administrative tasks like managing your calendar to more complex ones, such as building dashboards (opens in new tab), creating financial or sales forecasts, and prototyping web apps.

Getting started

You can download the app (opens in new tab) for iOS, Android, or Mac, or go to claude.ai/duet (opens in new tab) on the web, then connect the tools you use for work. We're also working to add the ability to email and message Claude Duet on more of the platforms you use.

Claude Duet uses the memory, skills, plugins, and connected apps already in your Claude account, so it has context on your work from your first message. Pick one thing on your plate today and ask Claude to take it on.

In your plan, the work you do with Claude Duet uses the same limits as Claude and Claude Code. More complex tasks, like building a financial model, can use more than a typical conversation.

Learn more about how to get started in our help center. (opens in new tab) To see Claude Duet in action, register for our live webinar (opens in new tab) with the team that built it on Thursday, December 17 at 11 AM PT.

Connect the tools you use for work, then hand Claude Duet one thing on your plate today.

Get the app

Transform how your organization operates with Claude

Get the developer newsletter

Product updates, how-tos, community spotlights, and more. Delivered monthly to your inbox.

Please provide your email address if you'd like to receive our monthly developer newsletter. By submitting, you acknowledge the Anthropic Privacy Policy(opens in new tab) and can unsubscribe at any time.