Inference hooks: inline data loss prevention for Claude Enterprise

  • ProductClaude Enterprise, Claude apps, Claude Cowork, Claude Code
  • DateAugust 5, 2026
  • Reading time4 min
  • Share

Inference hooks lets your compliance team inspect and enforce policy on every prompt and tool call response before they reach Claude — across Claude Enterprise surfaces including chat, Claude Code, Claude Cowork, and more. Your DLP server makes the call to block or allow, and Claude enforces that decision in real time, blocking unapproved content before it reaches Claude.

Security teams require every channel where employees can move sensitive data to pass through an inspection point their team controls. Until today, native inline enforcement was limited to Claude Code's client-side hooks. Inference hooks closes the gap with a single enforcement layer that covers every Claude Enterprise surface without separate integration work or an agent per product.

How inference hooks works

When an organization turns on inference hooks, every inference request routes through a signed WebSocket connection to a security server. Before the model starts generating, Claude sends the prompt and its surrounding context to your server. Your server returns a verdict — allow or deny — and Claude only proceeds once it has one. The same check runs on tool calls: when Claude calls a tool — including tools connected through MCP, skills, and plugins — the tool's response is checked before it's sent back to the model.

Teams are already putting that real-time check to work. "Inference hooks add a checkpoint to inspect what's flowing to Claude in real time, before the model ever sees it," said Andrew Grimmett, Vice President of Information Security at Bandwidth. "This lets us safely move faster on AI without giving up control."

Ways to use inference hooks

Extend your existing DLP program to Claude. Inference hooks uses an open, webhook-based protocol with a published schema. That makes deployment easy — just point it at the same server your other tools already report to including Netskope, Palo Alto Networks, Proofpoint, Zscaler or an AI security server you built in-house.

Cover chat, Claude Code, Cowork, and additional Claude Enterprise products with one configuration. Turn on inference hooks once at the organization level and it applies to Claude Enterprise surfaces, including tool calls made through MCP connectors, skills, and plugins.

Simplify rollout with shadow mode (always allow), role-based exclusions, and percentage-based rollouts. Customize failure-policy tolerance, timeouts, and other settings to match your organization's risk tolerance.

Getting started

Inference hooks is available today in beta for Claude Enterprise customers. Read the documentation to configure your organization's DLP server and start enforcing policy across Claude Enterprise surfaces.

For security vendors, inference hooks is built on a webhook-based protocol with a documented schema, so you can build an integration, and Claude Enterprise customers can point their organization at your platform.

Transform how your organization operates with Claude

Get the developer newsletter

Product updates, how-tos, community spotlights, and more. Delivered monthly to your inbox.

Please provide your email address if you'd like to receive our monthly developer newsletter. You can unsubscribe at any time.