More visibility and control over Claude Enterprise for security teams

  • Product Claude Enterprise, Claude apps
  • Date November 5, 2026
  • Reading time 9 min
  • Share

Claude Enterprise has new security and admin features, including a security center, generally available inference hooks, centralized management, and additional access controls.

To see how Claude is set up, the security center shows how your organization’s Claude settings compare with Anthropic’s recommended configuration. To apply your policies, inference hooks send prompts and tool calls to your data security tools for a check. To manage access, centralized management gives your company one admin console for company-wide settings, and new access controls let you sign members out through the Admin API, manage your IP allowlist yourself, and help prevent shadow IT by blocking personal and other outside Claude accounts in Claude Desktop on managed computers.

We also recently announced an Endpoint Detection and Response (EDR) integration, which runs your organization's sensor inside the unified Claude and Cowork virtual machine on the user's computer.

Security teams need to see how Claude is configured, what it does on company devices, and how data is handled as people work. These features give them that visibility and control.

Security center: review your Claude security settings in one place

Security posture dashboard in Claude Organization settings, with 13 of 16 controls passed.

Security teams can review Claude's security settings for chat, Cowork, and Claude Code on one page, instead of setting by setting. The security center is a new page in Organization settings that compares settings with Anthropic's recommended configuration, so your team can see what to change and where to change it.

For each control, the security center shows the current value, the recommended value where there is one, and a link to the setting where you can change it. It also shows which settings are new or recently changed. The security center checks your configuration each time the page loads, so automatically checked controls reflect your current settings. Organizations with the Compliance API can read the same results through it.

Attestations give your admins a shared workspace for security reviews. They can work through the process together once, recording the current state of each control, accepting risks, and flagging issues in one place.

You can download the security center page as a report to share with auditors and relevant stakeholders. The report marks which controls the page checked automatically and which an Owner confirmed. The security center is guidance based on Anthropic's recommendations, not a certification or a guarantee of compliance with any law or standard.

Inference hooks

Inference hooks connect Claude to the data security tools your organization already uses, so your data loss prevention (DLP) and security policies can apply to prompts and tool calls as people work.

There are two kinds of hooks, both now generally available:

  • Prompt hooks send prompts from supported Claude products to your security tool for a check.
  • Pre-tool-call hooks check tool calls in supported Claude products before they run.

Hooks work with security vendors. Your team keeps the policies it has already written and applies them to Claude.

Centralized management: one console for identity and access across your organization

Centralized management gives your parent organization, which represents your company across its Claude Enterprise and Claude Platform organizations, its own admin console at admin.claude.com. Admins manage company-wide settings there once for the organizations under your parent, instead of from individual organization settings. These settings include single sign-on, directory sync (SCIM), domain verification, groups, and Compliance API keys.

The console shows every organization under the parent in one place and adds two roles. Parent organization owners can manage everything at the parent level, including who holds the owner and admin roles. Parent organization admins can manage everything except those role assignments.

Companies can also connect more than one identity provider, each with its own single sign-on and SCIM configuration. An acquired company can keep its existing provider, or your team can move to a new provider one domain at a time.

Each organization keeps its own members, roles, settings, and organization-level security controls, such as IP allowlisting, tenant restrictions, and session duration. A parent role doesn't grant access inside an organization by default, but Compliance API keys created at the parent can read data across organizations.

Access controls: member sign-out and shadow IT prevention

Security teams can now sign a member out of Claude with a single Admin API call, without removing them from the organization. The call ends that member's sign-in sessions on every browser and device, and apps like Claude Code have to sign in again. It doesn't end API keys, cloud sessions already running, or scheduled routines, and the member can sign in again afterwards.

Enterprise admins can now set up and manage their IP allowlist themselves, without going through Anthropic. An IP allowlist limits access to most Claude products to the IP addresses your organization approves.

Admins can now set the most-used Claude Desktop settings, with no device management push. To help prevent shadow IT, admins can also block personal and other outside Claude accounts in Claude Desktop on managed computers. Owners can also limit which workspace folders people can use with Claude.

Endpoint Detection and Response (EDR) in Cowork and unified Claude

When Cowork and unified Claude work locally, they run shell commands and code in an isolated virtual machine on the user's computer for additional protection. That isolation helps protect the device, and security teams have asked for the same visibility into the virtual machine that they have everywhere else on the endpoint.

Admins can now run their organization's EDR sensor inside the Cowork virtual machine. The sensor reports activity there to the same console your security team already monitors. This covers the virtual machine on the user's computer, not Cowork sessions in the cloud.

Admins set up the integration through device management on macOS and Windows. Each time the virtual machine starts, Claude verifies the sensor package's signature from your EDR vendor before installing it. Sensors run in detection mode: they report activity to your security team and don't block it. The integration works with supported EDR vendors, which are listed in the Help Center.

Getting started

These features are available for Claude Enterprise, with some exceptions during beta listed in the Help Center.

The security center is in beta. Inference hooks, including prompt hooks and pre-tool-call hooks, are generally available. Admins can manage both inference hooks and the security center in Organization settings.

Centralized management is generally available. To start setup, an admin of any organization under your parent goes to admin.claude.com and proposes the parent organization admins. Admins of the other organizations review and approve, and the last approval completes setup. Setup can't be undone, so identify your parent organization admins before you start.

Signing members out through the Admin API and the self-serve IP allowlist are in beta. Owners can manage Claude Desktop settings in Organization settings, also in beta.

Endpoint detection and response in Cowork is in beta on macOS and Windows for Claude Team and Enterprise, and for the Claude desktop app on Amazon Bedrock, Google Cloud Vertex AI, and Microsoft Foundry, deployed through MDM for supported vendors.

Transform how your organization operates with Claude

Get the developer newsletter

Product updates, how-tos, community spotlights, and more. Delivered monthly to your inbox.

Please provide your email address if you'd like to receive our monthly developer newsletter. You can unsubscribe at any time.