Advancing Claude for Excel and PowerPoint

Claude for Excel and PowerPoint now share full context across open files, and skills make any workflow instantly repeatable.

Update: Claude for Word beta now available on Team and Enterprise plans. (April 10, 2026)

Starting today, Claude for Excel and Claude for PowerPoint share the full context of your conversation across all open files, so every action Claude takes in one application is informed by everything that’s happening in the other.

Skills are also now available inside the Excel and PowerPoint add-ins, and Claude for Excel and PowerPoint are available via the three leading cloud platforms: Amazon Bedrock, Google Cloud’s Vertex AI, and Microsoft Foundry.

These updates enable Claude to move between tasks, spreadsheets, and slides, so you can work with a higher degree of efficiency and quality, without having to re-explain at every step.

One conversation across Excel and PowerPoint

Claude can pass context across multiple Excel and PowerPoint files in one continuous conversation—reading cell values, writing formulas, merging data sets, editing slides, and carrying user conversations across open Excel and PowerPoint files.

A financial analyst can pull comparable company financials from an open workbook and other data sources. From there they could build out a trading comps table in Excel, drop the valuation summary into the pitch deck, and draft the email to the MD—without switching tabs or re-explaining the dataset at each step. Reducing the back-and-forth across tools is the crux of getting to a finished deliverable faster.

Turn best practices into one-click actions with skills

Skills turn complete workflows into a one-click action. When someone on the team figures out the right way to run a variance analysis or compose a client deck using the firm's template, saving it as a skill makes that process instantly repeatable for the future.

We've shipped a preloaded starter set of skills that cover the most common Excel and PowerPoint use cases. For Excel, the starter skills cover the workflows that come up most often in financial analysis:

  • Auditing a model for formula errors and balance-sheet integrity
  • Building and populating LBO, DCF, and 3-statement model templates
  • Running comparable company analyses
  • Cleaning messy spreadsheet data—a range, active sheet, or whole file

For PowerPoint, the starter skills cover the presentation-layer work that follows an analysis:

  • Building competitive landscape decks including market positioning and peer deep-dives
  • Updating an existing deck with new information or additional data
  • Reviewing an investment banking deck for number consistency, data-narrative alignment, and language polish

Every skill already set up in Claude via the desktop or web app—either personal or organization-wide—works inside the add-ins out of the box, the same way MCP connectors do. The starter skills for Excel and PowerPoint are also available through the Financial Analysis plugin, which auto-installs on both add-ins. New skills added to the plugin are available without any additional setup.

Finally, instructions handle persistent, app-level preferences that should always apply. This could include always using the firm’s number formatting in Excel, keeping PowerPoint bullets to one line, or flagging cells that reference hardcoded assumptions. Instructions can be set once and applied automatically without additional prompting. Claude can also help write and edit instructions for you.

Deployment flexibility

Claude for Excel and PowerPoint can now meet customers where their compliance posture already lives. Organizations can access both add-ins with a Claude account, or route traffic through an existing LLM gateway to Claude models running on Amazon Bedrock, Google Cloud’s Vertex AI, or Microsoft Foundry. See the guide on using Claude for Excel and PowerPoint with an LLM gateway.

Claude also powers Agent Mode natively inside Excel, so Microsoft 365 Copilot customers can build, edit, and analyze workbooks side by side with Copilot.

Getting started

All Mac and Windows users on paid plans can access the improved communication between Claude for Excel (see guide) and Claude for PowerPoint (see guide) in beta. Skills in Excel and PowerPoint are also available on all paid plans. For best practices on getting the most out of these new tools, register for our webinar.

We're proud of our partnership with Microsoft and aspire to help more people experience the power of Microsoft 365 and Claude together.

‍

Transform how your organization operates with Claude

Get the developer newsletter

Product updates, how-tos, community spotlights, and more. Delivered monthly to your inbox.

Please provide your email address if you'd like to receive our monthly developer newsletter. You can unsubscribe at any time.