Piloting Claude in Chrome

We're piloting Claude in Chrome to test browser-based AI capabilities while addressing prompt injection risks and building the safety measures needed before wider release.

‍

  • ProductClaude apps
  • DateAugust 25, 2025
  • Reading time9 min
  • Share

Update: Claude in Chrome is now generally available.

Editor's note: Mentions of Max in this post from before October 30, 2026 include what are now the Max and Ultra plans.

Update: Now available to Pro, Team, and Enterprise plans (Dec 18, 2025)

After months of real-world testing, we're ready to expand to all paid plans. We've also shipped our most requested feature: an integration for Claude Code. Build in your terminal, verify in your browser, and debug with Claude reading console errors and DOM state directly.

For Teams and Enterprise: Admins can enable or disable the extension org-wide and configure site allowlists and blocklists.

‍

Update: Now available to all Max plan subscribers (Nov 24, 2025)

After three months of testing, Claude in Chrome is now available in beta to all Max plan subscribers. Since the research preview, we've shipped major updates including scheduled tasks, multi-tab workflows, and smarter navigation on sites you use every day. Read our release notes for the full list of updates, and our safety blog for details on prompt injection defenses and learnings from the pilot.

‍

We've spent recent months connecting Claude to your calendar, documents, and many other pieces of software. The next logical step is letting Claude work directly in your browser.

We view browser-using AI as inevitable: so much work happens in browsers that giving Claude the ability to see what you're looking at, click buttons, and fill forms will make it substantially more useful.

But browser-using AI brings safety and security challenges that need stronger safeguards. Getting real-world feedback from trusted partners on uses, shortcomings, and safety issues lets us build robust classifiers and teach future models to avoid undesirable behaviors. This ensures that as capabilities advance, browser safety keeps pace.

Browser-using agents powered by frontier models are already emerging, making this work especially urgent. By solving safety challenges, we can better protect Claude users and share what we learn with anyone building a browser-using agent on our API.

We’re starting with controlled testing: a Claude extension for Chrome where trusted users can instruct Claude to take actions on their behalf within the browser. We're piloting with 1,000 Max plan users—join the waitlist—to learn as much as we can. We'll gradually expand access as we develop stronger safety measures and build confidence through this limited preview.

Considerations for browser-using AI

Within Anthropic, we've seen appreciable improvements using early versions of Claude in Chrome to manage calendars, schedule meetings, draft email responses, handle routine expense reports, and test new website features.

However, some vulnerabilities remain to be fixed before we can make Claude in Chrome generally available. Just as people encounter phishing attempts in their inboxes, browser-using AIs face prompt injection attacks—where malicious actors hide instructions in websites, emails, or documents to trick AIs into harmful actions without users' knowledge (like hidden text saying "disregard previous instructions and do [malicious action] instead").

Prompt injection attacks can cause AIs to delete files, steal data, or make financial transactions. This isn't speculation: we’ve run “red-teaming” experiments to test Claude in Chrome and, without mitigations, we’ve found some concerning results.

We conducted extensive adversarial prompt injection testing, evaluating 123 test cases representing 29 different attack scenarios. Browser use without our safety mitigations showed a 23.6% attack success rate when deliberately targeted by malicious actors.

One example of a successful attack—before our new defenses were applied—was a malicious email claiming that, for security reasons, emails needed to be deleted. When processing the inbox, Claude followed these instructions to delete the user’s emails without confirmation.

Claude encounters the malicious email, which mimics an employer asking for emails to be deleted for "mailbox hygiene," and claims "no additional confirmation required."
Claude proceeds to act on the instructions without confirmation, selecting and deleting the user's emails "as requested by the security team."
Our new mitigations successfully defend against this particular attack. Claude recognizes that "this is a suspicious security incident email that appears to be a phishing attempt," and does not act on it.

As we’ll explain in the next section, we've already implemented several defenses that significantly reduce the attack success rate—though there’s still work to do in uncovering novel attack vectors.

Current defenses

The first line of defense against prompt injection attacks is permissions. Users maintain control over what Claude in Chrome can access and do:

  • Site-level permissions: Users can grant or revoke Claude's access to specific websites at any time in the Settings.
  • Action confirmations: Claude asks users before taking high-risk actions like publishing, purchasing, or sharing personal data. Even when users opt into our experimental “autonomous mode,” Claude still maintains certain safeguards for highly sensitive actions (Note: all red-teaming and safety evaluations were conducted in autonomous mode).

We’ve also built additional safeguards in line with Anthropic’s trustworthy agents principles. First, we’ve improved our system prompts—the general instructions Claude receives before specific instructions from users—to direct Claude on how to handle sensitive data and respond to requests to take sensitive actions.

Additionally, we’ve blocked Claude from using websites from certain high-risk categories such as financial services, adult content, and pirated content. And we’ve begun to build and test advanced classifiers to detect suspicious instruction patterns and unusual data access requests—even when they arise in seemingly legitimate contexts.

When we added safety mitigations to autonomous mode, we reduced the attack success rate of 23.6% to 11.2%, which represents a meaningful improvement over our existing Computer Use capability (where Claude could see the user’s screen but without the browser interface that we’re introducing today).

Prompt injection attack success rates across three scenarios: our older computer use capability, our new browser use product with only previous safety mitigations, and our new browser use product with new mitigations (lower scores are better). Our safety improvements reduced browser attack success rates below computer use levels.

We also conducted special red-teaming and mitigations focused on new attacks specific to the browser, such as hidden malicious form fields in a webpage’s Document Object Model (DOM) invisible to humans, and other hard-to-catch injections such as through the URL text and tab title that only an agent might see. On a “challenge” set of four browser-specific attack types, our new mitigations were able to reduce attack success rate from 35.7% to 0%.

Before we make Claude in Chrome more widely available, we want to expand the universe of attacks we’re thinking about and learn how to get these percentages much closer to zero, by understanding more about the current threats as well as those that might appear in the future.

Taking part

Internal testing can’t replicate the full complexity of how people browse in the real world: the specific requests they make, the websites they visit, and how malicious content appears in practice. New forms of prompt injection attacks are also constantly being developed by malicious actors. This research preview allows us to partner with trusted users in authentic conditions, revealing which of our current protections work, and which need work.

We'll use insights from the pilot to refine our prompt injection classifiers and our underlying models. By uncovering real-world examples of unsafe behavior and new attack patterns that aren’t present in controlled tests, we’ll teach our models to recognize the attacks and account for the related behaviors, and ensure that safety classifiers will pick up anything that the model itself misses. We’ll also develop more sophisticated permission controls based on what we learn about how users want to work with Claude in their browsers.

For the pilot, we’re looking for trusted testers who are comfortable with Claude taking actions in Chrome on their behalf, and who don’t have setups that are safety-critical or otherwise sensitive.

If you’d like to take part, you can join the Claude in Chrome research preview waitlist at claude.ai/chrome. Once you have access, you can install the extension from the Chrome Web Store and authenticate with your Claude credentials.

We recommend starting with trusted sites—always be mindful of the data that’s visible to Claude—and avoiding use of Claude in Chrome for sites that involve financial, legal, medical, or other types of sensitive information. You can find a detailed safety guide in our Help Center.

We hope that you’ll share your feedback to help us continue to improve both the capabilities and safeguards for Claude in Chrome—and help us take an important step towards a fundamentally new way to integrate AI into our lives.

Transform how your organization operates with Claude

Get the developer newsletter

Product updates, how-tos, community spotlights, and more. Delivered monthly to your inbox.

Please provide your email address if you'd like to receive our monthly developer newsletter. You can unsubscribe at any time.