Building commerce agents with Claude
Retailers running shopping agents on Claude have seen carts up to 35% larger and shoppers 60% more likely to complete a purchase.
Many of the world’s largest retailers, marketplaces, e-commerce platforms, and travel companies use Claude to build agents that make shopping easier. Enterprise customers like Shopify, Priceline, and others have agents that let consumers use AI to search for what they want in plain language, find it, compare it, and buy it.
Today, we're launching a blueprint to help build commerce agents on Claude. It contains the harnesses, patterns, and guardrails an engineering team needs to get a commerce agent running in days, with reference implementations of a shopping agent and a merchant agent for retail, travel, telecom, and ticketing platforms. It also includes a Claude Code plugin to get you started.
The code deploys where you already build with Claude, including the Claude API, Amazon Bedrock, Microsoft Foundry, or Google Cloud Vertex AI. You can also work with our solutions and ecosystem partners such as Accenture, Mastercard, and Visa, who are working with us to enable clients and merchant communities to leverage the blueprints.
It’s available today, with live demos for each vertical and an engineering deep-dive on how it was built, just in time for holiday season planning.

What's in the blueprint
The repository contains complete, working implementations of a shopping agent and merchant agent that can be built using the Messages API, Agent SDK, or Claude Managed Agents (beta). You can see them running in a self-guided demo before writing any code, and then work with Claude Code to customize them to your catalogs, policies, brand, and more.
The shopping agent
The shopping agent lives inside your app or website. The blueprint includes the integration points for catalog, cart, checkout, customer preferences, and order history, and leaves payment to you, whether that is your existing checkout or an agentic payments provider.
A customer can say “I need a tent, sleeping bag, and stove for a weekend trip with two kids,” and the agent can take it from there. Here’s what it can do:
- Search the catalog and assemble the right set of items, including multi-item requests.
- Remember the customer's preferences and tailor what it suggests.
- Show products, comparisons, and the cart right in the conversation, not just as text.
- Build the cart and hand it to checkout.
- Answer customer service questions in the same conversation, like where an order is, how to return or exchange an item, and what the refund policy says, instead of sending the customer to a support page.
The agent features guardrails designed to constrain prices and products to actual catalog data, and avoids manipulative upsell patterns. In the repository, these are skills and tools for catalog search, multi-item planning, deep research, personalization, customer care, and in-conversation UI.
The merchant agent
The merchant agent supports the people running the store. A user can ask “what should we discount to clear last season’s inventory?” and get an answer based on their own data. Here’s what it can do:
- Answer questions about sales performance like what's selling and what isn't.
- Track inventory and proactively flag problems, like an item about to sell out before a promotion starts.
- Recommend pricing and promotions based on the store's own sales history.
- Draft marketing campaigns to move the products that need moving.
When the agent proactively suggests a change, a person approves it before anything goes live, meaning users get the final say while their agent watches the store. In the repository, these capabilities ship as skills for sales analytics, catalog and inventory management, marketing and promotions, and in-portal UI such as charts and dashboards.

Trusted across the industry
Companies that serve shoppers, travelers, subscribers, and merchants build and run agents on Claude. Here's what they have to say about building commerce agents with Claude:
“AI will fundamentally reshape commerce, but trust must remain at the center of every transaction. Merchants are telling us they want more control over how AI engages their customers. Our collaboration with Anthropic on their commerce blueprint helps bring together the intelligence of Claude with the trust, security, and global reach of the Visa network, empowering merchants to deliver better customer experiences while maintaining the relationships that drive their businesses forward.”
“Trust is the currency of commerce, and it is even more critical in the agentic era. With Anthropic's commerce blueprint, we're helping merchants build their own agents with Claude to drive their growth. By combining AI innovation with trusted payments and commerce infrastructure, we're helping connect consumers, merchants and AI agents securely, seamlessly and at scale.”
“Commerce agents are quickly becoming a critical capability for organizations seeking to deliver the personalized, intelligent customer experiences that today’s consumers expect. Our latest research revealed that 85% are now open to collaboration with an AI agent and nearly three in four would trust a personal AI agent more than their best friend to make a purchase on their behalf. This is more than a shift in how people shop. Agentic commerce is rewriting the rules of brand value – fundamentally shaping what gets purchased, when, where and by whom. Anthropic’s commerce agent blueprint provides a proven starting point that can help organizations accelerate deployment and build differentiated experiences that increase customer satisfaction, loyalty, and growth. Combined with Accenture's deep retail and consumer goods expertise, we can help clients move from concept to production and realize value from agentic AI faster.”
“A trip is one of the most complex things a person buys: flights, hotels, cars, and dozens of options to weigh against each other. Penny, our AI assistant, navigates all of that in one conversation and surfaces the best options and best value. We built the latest generation of Penny on Claude because that kind of reasoning is exactly what Claude models are good at.”
“Millions of consumers, businesses and accountants run their finances on Intuit. Working with partners like Anthropic, we're building highly personalized experiences that provide customers with a clear understanding of what's shifting in their business and why, so they can take action with complete confidence. We are creating a financial system of intelligence by combining frontier AI reasoning, including Claude, with our proprietary data, capabilities, intelligence, and human expertise that powers the next level of prosperity for our customers.”
“We want our merchants to be everywhere customers are shopping, and increasingly that means a conversation with an agent. We're building on Anthropic's blueprints with a reference storefront implementation that connects them to a merchant's store through Catalog, UCP and Shop Sign-in. Merchants can use Claude to build agents that help customers find products, check out, and answer questions about their orders.”
“Commerce and stunning customer experiences require personalization, and every brand on Klaviyo sits on more customer data and decisions than any team could act on by hand. Claude closes that gap, turning consumer preferences and performance data into the insights, campaigns and personalization that drive revenue. That's why we keep building with Anthropic: agents do complex analysis, design and decision making, and businesses can focus on delighting customers.”
“Wix’s mission has always been to make complex technology simple and accessible for our users. For merchants, that means providing powerful commerce capabilities without adding operational complexity, and agents are a natural next step. Our engineers had a working commerce agent taking prompts within fifteen minutes, and the pilot showed the potential of combining Anthropic’s AI capabilities with Wix’s commerce platform and deep expertise in commerce for SMB.”
“Our engineers had the blueprint running with no blockers; the setup worked exactly as documented. The practices it bakes in, from tool iteration limits to prompt caching, are the ones we recognized from building Zomato's own agent. Teams standing up their first agent on Claude will skip weeks of trial and error.”
“Our engineers had both commerce agents from Anthropic's blueprint running locally in well under an hour, with live conversations working on the first attempt. We ran the Claude Code workflow twice and got two different architectures back, each designed to what we'd asked for. For a team starting from scratch, that turns days of agent scaffolding into hours.”
“Much of what we build at Square is about giving sellers time back, and agents are a big leap in our ability to do that. We're building agentic tools that watch sales, labor, and inventory and come back with real next steps, not just an answer, while keeping sellers in control. Trust is the hardest part of that work, and Claude helps us meet a high standard.””
Getting started
The blueprint is available today. Contact our sales team to learn more, schedule a demonstration, or discuss how to implement for your organization.
- Fork the repository at github.com/anthropics/commerce-agents.
- Read the engineering deep-dive at claude.com/blog/the-anatomy-of-effective-commerce-agents.
- See the vertical demos and request a working session at claude.com/solutions/commerce.
Register for our webinar to see the deep dive where we'll share live walkthroughs, demos, and cover how commerce builders can get the most out of Claude.