Claude for Enterprise

The Claude for Enterprise plan helps organizations drive cross-functional collaboration with AI at scale.

  • ProductClaude Enterprise
  • DateSeptember 10, 2024
  • Reading time5 min
  • Share

Today, we’re announcing the Claude Enterprise plan to help organizations securely collaborate with Claude using internal knowledge.

Teams with more context do better work. The Claude Enterprise plan offers an expanded 500K context window, more usage capacity, and a native GitHub integration so you can work on entire codebases with Claude. It also includes enterprise-grade security features—like SSO, role-based permissions, and admin tooling—that help protect your data and team.

With Claude, your organization’s knowledge is easier to share and reuse, enabling every individual on the team to quickly and consistently produce their best work. At the same time, your data is protected. We do not train Claude on your conversations and content. To get started with the Enterprise plan, contact our sales team.

Enterprise-grade control

The Enterprise plan introduces critical security and administrative controls that prioritize managing and protecting your company’s sensitive data, including:

  • Single sign-on (SSO) and domain capture: Securely manage user access and centralize provisioning control.
  • Role-based access with fine-grained permissioning: Designate a primary owner for your workspace to enhance security and information management.
  • Audit logs: Trace system activities for security and compliance monitoring. Audit logs will be available in the coming weeks.
  • System for Cross-domain Identity Management (SCIM): Automate user provisioning and access controls. SCIM will also be available in the coming weeks.

Enterprise features

By integrating Claude with your organization’s knowledge, you can scale expertise across more projects, decisions and teams than ever before.

With the Enterprise plan, you can collaborate with Claude with an expanded 500K context window—equivalent to hundreds of sales transcripts, dozens of 100+ page documents, or medium-sized codebases. Ingesting knowledge enables Claude to provide deep, function-specific guidance.

Claude UI shown with the user uploading in several documents, csvs, and PDFs

We’re also introducing a native GitHub integration for engineering teams to sync GitHub repositories with Claude. Now, you can work alongside your codebase to iterate on new features, debug issues, or onboard new engineers. GitHub is the first of the native integrations we're building to connect Claude to your most important data sources, enabling Claude to provide more relevant and insightful assistance. This feature is available in beta for early Enterprise plan users today. We plan to make it more broadly available later this year.

Claude UI where the user is selecting the GitHub connector to add knowledge to a project

When you combine expanded context windows with Projects and Artifacts, Claude becomes an end-to-end solution to help your team take any initiative from idea to high-quality work output. For example, marketers can turn market trends into a compelling campaign. Product managers can upload product specifications for Claude to build an interactive prototype. Engineers can connect codebases for help on troubleshooting errors and identifying optimizations.

Claude UI featuring a scatter plot artifact

Customer spotlights

Early customers like GitLab and Midjourney have used Claude for Work across a variety of tasks and stages of work—from brainstorming, to streamlining internal processes to creating and translating content, to writing code. Claude collaborates with team members to create intentional outputs that unlock creativity, boost productivity, and expand what’s possible.

“Claude offers our team members a tool that feels like an extension of their work and expertise, allowing us to take on more complex tasks and deliver greater impact while ensuring GitLab’s IP remains private and protected.”

— Taylor McCaslin, Product Lead for AI and ML Tech, GitLab

“Claude has been an incredible virtual collaborator for Midjourney. We use Claude for everything from summarizing research papers, to doing Q&A with user feedback notes, to iterating on our moderation policies. We're excited to keep working alongside Claude as we grow and explore new domains.”

— Caleb Kruse, Chief of Staff, Midjourney

Getting started

To get started with the Claude Enterprise plan and unlock the full potential of AI for your organization, contact our sales team today.

Transform how your organization operates with Claude

Get the developer newsletter

Product updates, how-tos, community spotlights, and more. Delivered monthly to your inbox.

Please provide your email address if you'd like to receive our monthly developer newsletter. You can unsubscribe at any time.

Claude for Enterprise | Claude by Anthropic