Claude for Financial Advisors
Financial advisors can now connect Claude to the custodians, portfolio platforms, CRMs, and planning tools they depend on, along with new skills tailored to the daily work of a financial advisor.
Today we're releasing Claude for Financial Advisors, a suite of connectors and workflow skills designed to help with research, prep, and documentation tasks that occupy an advisor’s time and keep them from client-facing work.
Time is scarce among financial advisors. A typical advisory practice spends only a sixth of its time in client meetings, according to Kitces research. The rest goes to work around those meetings, piecing together information across systems to prepare, plan, and
document what was discussed. Meanwhile, over four in 10 American workers say they don't know who to go to for good financial or retirement planning advice, according to EBRI's 2026 Retirement Confidence Survey. Time an advisor saves on prep and paperwork can go to a current client or new household they don’t yet have capacity to serve.
Claude for Financial Advisors includes:
- Connectors, which let Claude access the custodians, asset managers, and wealth technology providers advisors rely on most, so an advisor can work with a client’s information in one place.
- Skills, which use that information to help with specific tasks, like meeting prep, portfolio analysis, and compliance checks, always in service of the advisor's own judgment and style.
Connectors to the tools advisors already use
New connectors bring in the CRM, custodian, portfolio reporting, financial planning software, estate tools, and meeting capture that advisors rely on.
- Addepar brings investment intelligence into Claude, giving advisors governed access to portfolio data, analytics and workflows across public and private markets.
- BlackRock brings its portfolio construction expertise, model portfolios, and institutional analytics into Claude through Advisor Center, so advisors can deliver holistic advice across public and private markets.
- CAIS opens its alternative investment platform to advisors in Claude, so they can query fund data, review manager and fund performance, and see a client's public and private holdings together.
- Charles Schwab connects Claude to Schwab Advisor Services custodial data, including balances, positions, transactions, cost basis, alerts, and money-movement status, so advisors can review client information, see which clients need attention, and prepare for reviews.
- Conquest Planning brings its Strategic Advice Manager planning engine into Claude so advisors can create new client plans, review and apply strategies, update existing plans and prepare for client meetings all in one place.
- Envestnet lets advisors summarize Tamarac accounts and households in natural language, with a financial plan snapshot from MoneyGuide.
- FactSet brings multi-asset class content including funds and ETFs, news, company fundamentals, analyst estimates, and market data to Claude, so advisors can research the companies and securities in a client's portfolio.
- FINNY, the growth and prospecting platform, connects Claude to an advisor's campaign results by channel and sequence step, and lets advisors enrich prospect lists from their CRM, or upload new lists directly in Claude.
- Flourish connects Claude to financial advisors’ books of business, enabling them to work with client information, check rates, manage invitations, and prepare for client meetings, all within Claude.
- Franklin Templeton provides publicly approved fund and share-class information in Claude, including performance, fees, NAV, holdings, distributions, and fund documents, along with its published market and investment insights.
- iCapital brings a client's alternative investment holdings into Claude, enabling advisors to view NAV, commitments, unfunded capital, recent capital activity, and performance, while more easily connecting those insights to the client's broader portfolio.
- Invesco brings portfolio intelligence and practice management insights into Claude through its Invesco for Advisors connector.
- J.P. Morgan Asset Management (55ip) extends tax transition technology to Claude, so advisors can evaluate the tax impact of moving a client's holdings into a new portfolio.
- Jump, an AI platform for financial professionals, gives Claude client context (meetings, documents, tasks) and Jump-built skills that prepare next steps for the advisor’s review.
- MSCI brings its proprietary data and analytics into Claude, so wealth firms can assess investment options across public and private markets, monitor performance, and evaluate rebalancing opportunities.
- Nevis, the AI platform for wealth management, draws on client information from meetings, documents, and communications to support meeting prep and follow-up in Claude.
- Orion brings portfolio reporting and Redtail CRM insights into Claude for household reviews, opportunity analysis, meeting prep and follow-up.
- SS&C Black Diamond brings portfolio, performance, holdings and rebalancing data into Claude, so advisors can review their book, spot clients out of tolerance, surface tax loss harvesting opportunities, and generate client reports, tasks and rebalance sessions with their approval.
- Wealthbox connects Claude to client records and meeting history to power onboarding, meeting prep, and follow-up.
- Wealth.com gives Claude a structured view of each client's estate and tax picture, including trust and will summaries, tax return insights, and the full balance sheet, so advisors can begin planning with an organized summary of available information instead of documents spread across multiple systems.
- Vanguard brings information on its model portfolios and advisor investment solutions into Claude, so advisors can draw on Vanguard's trusted research, portfolio construction, and asset allocation expertise when making decisions for clients.
- Zocks, the AI meeting assistant for financial advisors, brings Claude the client intelligence it captures from every conversation, including profiles, goals, life events, and commitments.
These join other connectors already available in Claude, including Microsoft 365, Salesforce, DocuSign, Box, S&P Global, Morningstar, and more.
The Claude for Financial Advisors plugin, which bundles advisor skills and connectors into a single install, works with BlackRock, Charles Schwab, Addepar, Envestnet, iCapital, Orion, Wealthbox, Wealth.com and Zocks, and advisors choose which of these to connect during guided setup. Some partners also offer their own plugins: BlackRock is launching one for Advisor Center, joining existing plugins from S&P Global and LSEG.
Skills built around an advisor’s day
Each skill in the Claude for Financial Advisors plugin supports a specific moment in an advisor's day, from prepping for a client meeting to explaining a drifted portfolio, and routes to tools the firm already uses to run their business. Firms can adopt these skills as is from our Claude for financial advisors skill repository, or adapt them to their own workflows, service model and house style.
- Advisor onboarding connects a firm's tools and runs the first meeting prep automatically, helping a new advisor be productive on day one instead of week three.
- Alternative investments brief pulls a household's alternative investments from iCapital or Addepar into a meeting-ready summary, shown alongside the rest of the portfolio, instead of an advisor reconciling separate statements by hand.
- Compliance and AI policy highlights content that may warrant additional compliance review based on user-configured criteria, assists firms in documenting review workflows, and supports AI-governance documentation processes.
- Estate and tax brief checks a client's estate plan against actual account titling and beneficiaries, looks back at the prior year's taxes, and can create CRM follow-up tasks, so mismatches surface for the advisor to review.
- Portfolio rebalance review flags drift and concentrated positions against a client's target allocation, and creates a first draft explanation an advisor would otherwise write from scratch.
- Post-meeting notes and follow-up turns a transcript into a client summary, a recap email, and CRM tasks in one pass, instead of an advisor doing each by hand after the call.
- Pre-meeting prep consolidates information from connected systems (including a client's holdings, recent account activity, and open items from prior meetings) into a single brief for the advisor to review, so they can prepare for and walk in ready for a conversation about that client's specific situation instead of reconstructing context from three systems.
- Prospect intake organizes what a prospect shares into a summary, an analyst handoff, and a what-to-expect memo, so the first meeting starts with the basics already in place.
Together, the skills gather information, summarize it, and draft client communications across the advisor’s day. Investment recommendations, client communications, compliance determinations, and other regulated activities remain subject to human review and approval.
Built for regulated professionals
Claude for Financial Advisors is designed so that the advisor stays in control, with approval required on critical tasks. Claude prepares briefs, summaries, and drafts analyses for advisor review, and stages administrative actions like CRM updates or draft client communications for the advisor's review and approval. The compliance skill screens client-facing language against the SEC Marketing Rule to flag potential issues, helps firms document review activities within their existing governance and recordkeeping processes, and includes a self-guided AI-policy workflow that helps firms document their use of AI under SEC rules. Workflow activities can be documented to assist firms in maintaining appropriate records and oversight processes.
More households served well
When Claude handles administrative tasks like meeting prep, follow-up drafts and pipeline review, advisors can spend more of their time serving clients. Practices can expand their customer base, and offer more of the services they need, like tax, estate, insurance, and retirement planning.
Here’s what customers and ecosystem partners have told us about working with Claude:
“Advisors are navigating increasingly complex client needs while facing an accelerating pace of change across markets and technology. Our work with Anthropic is an important step in our broader effort to bring BlackRock’s portfolio intelligence and asset allocation expertise to more advisors to help them scale their business and build better portfolios. By making our institutional-quality portfolio analytics more accessible, we are helping more advisors leverage our portfolio intelligence so they can spend more time focused on client relationships.”
“Anthropic builds AI aligned with human values. Mercer Advisors builds family offices aligned with client interests. That shared obsession is core to both firms and anchors our partnership. Claude helps our teams to work seamlessly across clients’ financial lives, while judgment and accountability stay with the advisor. That is how AI should work in any profession built on trust.””
“We are pleased to see Anthropic’s continued investment in capabilities tailored to the unique needs of financial advisors. Our collaboration is rooted in a shared belief that technology should support advisors, not replace them, helping them navigate complexity and more efficiently serve clients while keeping human judgment and discretion at the forefront.”
“Vanguard is committed to helping advisors spend more time with clients and less time navigating complexity. Our integration with Claude expands access to Vanguard investment solutions, freeing up advisors’ time to deliver more personalized service.””
“The future of advisor technology will be defined by how well firms can connect trusted data, powerful intelligence, and everyday workflows. Our collaboration with Anthropic reflects Schwab’s commitment to helping registered investment advisors (RIAs) leverage innovation within the tools they already use, making it easier to serve clients, scale their practices, and grow with confidence."”

“AI is already part of the everyday workflow in the advice business. I don’t want my CFPs spending hours every week laboring over CRM updates and task assignments. I want them talking to clients and engaged in the planning itself, because that's the part clients truly value. Claude for Financial Advisors is the first thing I’ve seen that sits on top of the whole stack and does that work across it, with the compliance controls we need built in.”

“Nobody at Ritholtz is going to be replaced by a chatbot. The math on this business is hours, not headcount: an advisor has a finite number of them, and most were going to prep and paperwork instead of the people who actually pay us. Claude for Financial Advisors can move that busy work forward across the systems we already use, with the advisor staying in the loop on anything that reaches the client. That gives us meaningful time back across the firm, so clients get faster responses and more focused attention.”

“This is the moment the industry stops adapting to AI and starts running on it. The way we see it, Anthropic is the engine, Dynasty is the plane, and the advisor is always the pilot. We build the plane so advisors can fly it, at scale, safely, without ever touching the machinery underneath. The result is, we are not giving advisors another dashboard, we are giving them their time back!””
“Every hour an advisor spends assembling information is an hour not spent with a client. Bringing Claude together with Tamarac and MoneyGuide means an advisor can understand certain elements of a household or a financial plan in the time it takes to ask.”
“As private markets become a larger part of client portfolios, advisors need easier ways to navigate complexity. iCapital combines a comprehensive marketplace with the data and infrastructure to manage specialized investments, and connecting that data through Claude helps turn investment intelligence into actionable insights.”
“AI is most effective for advisors when it works with the data and systems they already use. Connecting Claude with SS&C Black Diamond Wealth Solutions allows advisors to bring client and portfolio information into their workflows, reducing preparation time and ensuring they remain in Control.”
“Addepar has built the data and intelligence foundation that the world’s leading investment professionals rely on to manage nearly $10 trillion in assets, with the governance, rigor and controls built natively into our platform. Addepar’s collaboration with Anthropic brings our uniquely deep understanding of sophisticated investment portfolios into Claude, giving clients access to Addepar’s industry-leading portfolio intelligence wherever they work.”
“Estate and tax are the layers of a client’s plan that have to be exact. Advisors already trust Wealth.com as the system of record for the estate and tax positions their clients actually have. Inside Claude, that record can answer questions directly, with every figure tracing back to the source document that produced it.”
“Advisors do their best work with the full picture of a client in front of them. Connecting Salesforce to Claude lets the relationships firms have built on our platform travel with the advisor, within the permissions and controls they already have in place. Together with Anthropic we're giving firms more ways to put that trusted client data to work for the people they serve.”
“Clients never see the work behind a good meeting, but they feel it when it’s missing. Through our collaboration with Anthropic, Orion’s plugin for Claude for Financial Advisors brings a firm’s portfolio and CRM data into meeting prep, follow-up drafts and pipeline review, all within the firm’s existing permissions and controls. The technology handles more of the preparation in the background so the advisor can stay focused on the client and the conversation. Advisors walk in prepared, without spending hours pulling everything together.”

“Good financial advice depends on knowing what’s going on in a client’s life, not just what’s in their accounts,” said Mark Gilbert, CEO and Co-founder of Zocks. “The expanded collaboration between Claude and Zocks brings together data and personal client context that used to be fragmented across sources and systems. Now, every task and analysis through Claude is grounded in a more complete understanding of the client. It also gives enterprise firms greater flexibility to build AI workflows around how their advisors actually work.”

“MCPs are fundamentally changing how we build technology for advisors. With Claude and Zocks integrated directly into our stack, problems that once required months of configuration and dependence on outside partners can increasingly be solved by our own development team. That gives us the freedom to move faster, work with best-in-class partners, and build around the way advisors actually operate. Instead of asking advisors to adapt to technology, we can make the technology adapt to them.”
“Advisors have spent years building deep client context in Wealthbox. This lets them bring that context straight into Claude and put a frontier model to work on it, such as preparing for meetings, handling follow-up, drafting communications, while everything stays connected to the CRM their practice runs on."”
Getting started
The advisor plugin is available today. We recommend Enterprise plans for registered investment advisers, because it includes the audit logs that support recordkeeping. If you already have an Enterprise license, open Cowork and find "Claude for Financial Advisors" in the plugin browser, and install it and follow the guided setup to connect your tools (or install from the marketplace here).
If you don't have an Enterprise license, request one using this form and an Anthropic team member will reach out with next steps. Firms that request a new license before the end of September 2026 will also receive a one-time usage credit to help them get started with the plugin.
Learn more at our solutions page and join our webinar this Friday 9/18 at 11AM ET.
This article was originally published on September 14, 2026. It has been updated to include additional connectors from Anthropic partners.