Building intelligent apps for Apple platforms with Claude in the Foundation Models framework

  • ProductClaude Platform, Claude apps
  • DateJune 8, 2026
  • Reading time3 min
  • Share

Today we're releasing Foundation Models framework support for Claude through a new Swift package that lets Apple developers use Apple's Foundation Models framework to call Claude for more complex workflows.

Apple’s Foundation Models framework gives developers access to tap into models natively from Swift. It is very easy to use and can return typed Swift values through guided generation in as few as three lines of code. Developers can use this to tap into Apple’s on-device models for fast, local tasks like summarization or extraction.

Developers can now use Apple’s Foundation Models framework to hand off to Claude when a request calls for multi-step reasoning, code generation, and more. Claude can also search the web for current information and execute code for data analysis. Stream Claude's response back into the same view.

Because Apple's framework returns typed Swift values from @Generable annotations, developers arrive at the Claude API call with clean inputs instead of raw user text.

What this unlocks

The Foundation Models framework already powers a range of intelligent on-device features — journaling apps that surface personalized prompts, document apps that summarize contracts, learning apps that explain a concept at a student's level. Adding Claude extends each of those patterns.

A journaling app can generate daily prompts on-device, then ask Claude to find threads across months of entries. A study app can define a term on-device, then hand off to Claude when the student follows up with "why does this matter for everything else we've covered?"

It's one experience for the user, backed by the right model for each step.

Getting started

Claude support with the Foundation Models framework will be available tomorrow and works through Apple's Foundation Models framework on iOS 27, iPadOS 27, macOS 27, and visionOS 27, and watch OS 27. Add it to your project, sign in with an Anthropic API key, and pass typed outputs from Apple's on-device pass into a Claude request — the package handles streaming, tool calls, and structured responses back into your SwiftUI view.

Transform how your organization operates with Claude

Get the developer newsletter

Product updates, how-tos, community spotlights, and more. Delivered monthly to your inbox.

Please provide your email address if you'd like to receive our monthly developer newsletter. You can unsubscribe at any time.

Claude support for Apple's Foundation Models framework | Claude by Anthropic