Claude for Government is now generally available

Claude Code CLI and Claude for Microsoft 365 also now available in early access.

  • DateSeptember 30, 2026
  • Reading time4 min
  • Share

Today, Claude for Government is generally available for federal and state agencies. The platform, which delivers Claude's coding and agentic work capabilities through a FedRAMP High authorized environment, has been in public beta since July.

Agencies access capabilities comparable to Anthropic’s commercial customers, without compromising compliance requirements. New capabilities generally arrive on the commercial release cadence.

Claude works directly with files on the desktop, allowing agency staff to use skills, plugins and projects for memo creation, RFP reviews, casework, and other tasks. With Claude Code, public sector teams can build and modernize the software systems that underpin public services.

Claude for Government governance controls are purpose-built for public sector agencies. Administrators can set configuration defaults as well as allocate and control spending across departments. Security teams and authorizing officials get audit logs and documentation that supports the agency ATO process. Procurement officers can contract with Anthropic directly and award on general-availability terms.

The Claude Code command-line interface and Claude for Microsoft 365 are also rolling out in early access through the same environment and with the same administrative controls.

Configuration view in the admin console

Billing, administration, and oversight

No seat fees. Agencies pay for usage in fixed increments with a hard not-to-exceed cap, so spend does not exceed what an agency has obligated. Administrators define user tiers with spend and model limits per group, track usage by user and by model, and get burndown alerts before a balance runs low.

Spend analytics view in the admin console

Administration that matches how departments are organized. Department-level administrators allocate prepaid usage to sub-agencies while each manages its own users. Agencies connect their own identity provider for single sign-on, with self-serve setup in the admin portal. SCIM group mappings set rate limits, dollar caps, and allowed models for each seat tier. Layered configuration sets defaults for sub-agencies, including what Claude can connect to and which features are available.

Oversight by design. Administrative actions are recorded in an audit log that organization administrators can review. Sensitive operations on Anthropic's side require two-person approval. Usage exports are metering data only, so agencies can answer ATO and IG requests without moving sensitive material. Conversation history stays local on the agency-managed device.

Getting started

Claude for Government is generally available to federal and state agencies today. Agencies do not need a separate cloud-provider relationship to get started. Existing customers can move to the desktop application and bring their conversation history with them through an in-app import.

Our FedRAMP Secure Configuration Guide is available through Anthropic's trust center. The application deploys through standard agency MDM platforms.

New agencies can request access at claude.com/solutions/government. To join the early access for Claude Code CLI or Claude for Microsoft 365, contact our public sector team.

Transform how your organization operates with Claude

Get the developer newsletter

Product updates, how-tos, community spotlights, and more. Delivered monthly to your inbox.

Please provide your email address if you'd like to receive our monthly developer newsletter. You can unsubscribe at any time.