Introducing Claude for Manufacturing

A new plugin with 17 skills and four connectors helps manufacturers draft quotes, quality reports, and supplier requests from the systems they already run.

  • Date November 12, 2026
  • Reading time 6 min
  • Share

Today we’re launching Claude for Manufacturing (opens in new tab), a plugin (opens in new tab) that includes skills (opens in new tab) for work from pricing a new job to diagnosing a stopped machine. An estimator can now have Claude read a customer’s request, compare costs on similar jobs, and draft the quote. The plugin works from a manufacturer’s own records through connectors to Autodesk Fusion, Infor, Microsoft 365, and Oracle NetSuite. Claude for Manufacturing is built so the person responsible can review and approve the work before it reaches a customer or supplier.

Manufacturing teams can spend much of the day gathering information. In a 2025 Manufacturing Leadership Council survey, 79% of manufacturers said they enter data (opens in new tab)manually. With Claude carrying each process to the point of review, an estimator can focus on the price, a quality engineer on the fix, and a technician on what to check first.

Skills built for manufacturers

The plugin’s 17 skills cover sales, quality, operations, supply chain, design, and setup. Some handle a single task, while others run several in order, so Claude can carry a job through several steps until a person needs to review it. The skills can run processes that include:

  • Quoting a new job: An estimator can ask Claude to read a customer’s request, list what’s missing, compare costs on similar jobs, and draft the quote for release.
  • Investigating a failed inspection: A quality engineer can have Claude document the failure, check past reports for the same problem, rank the likely causes, and draft the corrective action report.
  • Diagnosing a breakdown: A technician can have Claude read the sensor exports, repair notes, photos, and manual, then rank the likely causes for the technician to check and decide on next steps.
  • Sourcing from another supplier: A buyer can have Claude prepare the request for quotes, then compare the bids that come back.
  • Comparing designs with Autodesk Fusion: An engineer can have Claude generate variations from an existing model, score them against the engineer’s targets, and draft a decision memo.
  • Reporting on production: A plant manager can have Claude compile production data into one report showing output against target, equipment downtime, and what the downtime and missed output cost.

These skills are a starting point. Organizations can build on them to fit their specific operations, and we plan to add new manufacturing skills over time.

Connectors to manufacturing systems

Claude for Manufacturing works with the software at the core of manufacturing operations, and that software stays central to how teams run the business:

  • Autodesk Fusion: Engineers can compare more design options before choosing one, because Claude generates variations from their existing model.
  • Infor: Buyers and planners can check purchase orders and stock before they act, because Claude looks them up in Infor.
  • Microsoft 365: Quality engineers can bring procedures, supplier emails, and exported reports into one job, because Claude finds them in shared folders and inboxes.
  • Oracle NetSuite: Estimators can price new work against actual orders, inventory, production steps, and job costs, because Claude pulls those records when it drafts a quote.

Manufacturers can also use the plugin with systems that have no connector. They save regular exports from those systems to Microsoft 365, and Claude works from the files to draft a quote or compile a production report.

Making changes in Infor with Claude

Infor, which makes core software for manufacturers, is also releasing its own plugin (opens in new tab). With the Infor connector in Claude for Manufacturing, teams can look up records. With Infor’s plugin, they can also make changes in Infor from Claude.

For example, if a steel shipment slips by two weeks, a buyer can ask Claude which customer orders are affected and how much steel other sites have. Once the buyer approves, Claude can release a purchase order to another supplier and reschedule the affected production in Infor. Claude’s access follows the buyer’s Infor permissions.

Manufacturing teams stay in control

Skills are built to end with a user’s review, so an estimator checks and releases a quote, and a quality engineer verifies a fix for the corrective action report. To support that review, Claude can link figures and claims back to the underlying data and documents.

Claude for Manufacturing doesn’t operate equipment. For that, Anthropic is developing the Model Hardware Standard (opens in new tab), a research preview that gives programmable equipment a standard way to describe its measurements, settings, and safety limits.

How to get started

On Team or Enterprise plans, install the plugin (opens in new tab) and tell Claude, “Set us up.” Claude asks which systems the team uses, tests the connectors, and reports which skills can’t fully run yet.

To see the plugin at work, register for our technical webinar (opens in new tab) on November 17 at 11:00 a.m. ET. To talk through a company’s manufacturing systems, contact our sales team (opens in new tab).

Transform how your organization operates with Claude

Get the developer newsletter

Product updates, how-tos, community spotlights, and more. Delivered monthly to your inbox.

Please provide your email address if you'd like to receive our monthly developer newsletter. By submitting, you acknowledge the Anthropic Privacy Policy(opens in new tab) and can unsubscribe at any time.