Advancing Claude for Microsoft 365

  • Product Claude Enterprise
  • Date December 16, 2026
  • Reading time 3 min
  • Share

Claude for Outlook (opens in new tab) is now generally available on all paid plans, joining Claude for Excel, PowerPoint, and Word (opens in new tab).

We've also redesigned redlining in Word and improved how Claude builds decks in PowerPoint.

New in Outlook, Word, and PowerPoint

Email and meetings in Outlook. Claude helps you catch up on unread email and draft replies. With this update, you can tell it when a draft doesn't match your writing style, for example, if it's too formal or too long, and save that feedback for future email drafts. We've added support for recurring meetings as well.

Redlining in Word. We wanted to make Claude's edits easier to follow, especially for legal teams working on contracts. Its tracked changes are now listed in one place for you to accept or reject. There's also an expanded sidebar that shows the edits next to your chat, in case you have questions about any of them.

A screenshot showing tracked changes
Claude now lists all tracked changes in one place and shows edits in an expanded sidebar next to your chat. This screenshot was generated with demo information, for illustrative purposes only.

Deck building in PowerPoint. Claude is now better at following your company's templates and choosing charts that make sense for your data. It can also work on several slides at the same time, using the first one it builds as a style guide for the rest of the deck.

A screenshot showing Claude working in PowerPoint
An illustrative screenshot shows Claude working on a PowerPoint deck.
“In internal evals, the improvement of Claude for PowerPoint has been clear, with gains in visual craft as well as basic formatting. Our consultants see it too, reporting a notable improvement in understanding layout and slides that are closer to production-ready.”
Abhirath Sharma Manager, TSG Product Management, Bain & Company
“At PwC, our teams are using Claude for PowerPoint within the Microsoft 365 tools they already rely on every day, raising the bar on how we turn complex analysis into clear, compelling stories for clients. Our people focus their effort where clients see significant value: testing the thinking, sharpening the insight and shaping the recommendation. Every deliverable still gets human review before it reaches a client. That’s how we scale AI with trust.”
Sanjay Subramanian Anthropic Alliance Leader and Principal, PwC US

Controls for your security team

On Enterprise plans, your security team can review add-in sessions through the Compliance API (opens in new tab) or stream activity to your own OpenTelemetry collector (opens in new tab). They can also encrypt add-in data with customer-managed keys. If you use Microsoft Purview, (opens in new tab) you can choose which sensitivity labels are off limits.

Getting started

Admins can install the add-ins from the Microsoft 365 admin center. There's one listing for Excel, PowerPoint, and Word (opens in new tab) and another for Outlook. For help planning a rollout, talk to sales (opens in new tab).

Customers who run Claude through Amazon Bedrock, Google Cloud Vertex AI, Microsoft Foundry, or their own gateway can now manage the add-ins from the Enterprise Admin Console (opens in new tab) (beta).

Transform how your organization operates with Claude

Get the developer newsletter

Product updates, how-tos, community spotlights, and more. Delivered monthly to your inbox.

Please provide your email address if you'd like to receive our monthly developer newsletter. By submitting, you acknowledge the Anthropic Privacy Policy(opens in new tab) and can unsubscribe at any time.