Claude for Small Business launches new workflows, integrations, and training programs
We’re releasing new Claude for Small Business workflows and integrations to help owners run and grow their business. We're also kicking off the next leg of our Claude SMB tour, with free partner webinars and community-run workshops.
Claude for Small Business now includes 43 workflows and 27 new integrations with tools small businesses already use, including Shopify, Salesforce, TikTok, Atlassian, Zoom, Xero, Gusto, Square, Stripe, and Zapier. The new workflows extend Claude from running the back office to growing the business, and they arrive with a fall schedule of free in-person workshops and partner webinars for owners who want help getting started.
We launched Claude for Small Business in May as a set of connectors and ready-to-run workflows that put Claude inside the tools owners depend on. It has since been installed more than 900,000 times. Thank you to our original, and continued, partners Intuit Quickbooks, PayPal, HubSpot, Canva, Docusign, Google Workspace, and Microsoft 365.On our spring Claude SMB Tour, more than 1,000 owners in 10 cities told us what they wanted Claude to take on next. About a third asked for help growing the business: generating leads, answering inbound inquiries, and writing proposals. Many also wanted day-to-day reporting handled for them. We built this new release around those requests.
The tour returns this fall with free workshops in 10 US cities. More than 150 organizations we've trained as Approved Claude SMB Trainers will run over 750 workshops in their own communities, and 14 integration partners are hosting free webinars about their connectors.
Here's what small business leaders shared with us during the first leg of our Claude SMB tour:
“What used to take me 120 hours now takes me five minutes. I have so much time on my hands that I can now spend more time with my family, do things I like, and pursue parts of my business that I’ve always neglected.” — Pedro Rubio, Founder and CEO, Blackfyre GovCon, Washington, D.C.
"I really see Claude as an equalizer for small businesses, where we can do stuff as big as a 100 person, 200 person firm now. At 40 people and scaling, that's how we get time back for our clients and culture." — Cara Roellgen, Director of Strategy and Innovation, KBSO Consulting, Carmel, Indiana
"At 6:00 am every morning, it goes and looks through our CRM, gets all of the to-do list items, prioritizes them, and sends out an email saying, here's what needs to be done today, here's the biggest priorities. We call it the daily briefing." — Garrett French, Owner, Driller Design Co., Tulsa, Oklahoma
"I made $20,000 in the last month and a half using Claude to do these professional proposals. I know that's getting the business, and it put money in my bank account. How about that?" — Dan Ninerell, Founder, Modern Classical Chefs, South Jersey, New Jersey
"We tell it [Claude] what the end goal is. It goes and tests, and 90% of the time it gets it right. We're a five-person company. I think we've done quite a bit with it." — Bill Hood, Co-Founder, TruckingMBA, Chattanooga, Tennessee
"The thing that makes it most beneficial to us are the integrations. We use Slack, and that's how we talk to it. It integrates with Intuit QuickBooks. It's pulling everything from everywhere instead of us having to find different pieces of information all over. It's all in one place." — Kati Jo Hodges, Director of Operations, Premier Geotech and Testing, Baton Rouge, Louisiana
A week with Claude for Small Business
Here’s a week-in-the-life of a small business owner using Claude to run and grow their business, inspired by how small business owners are using Claude today.
01 Install and onboard
Sunday, 8:00pm. Connect the tools you already use and pick your first task.
help me get set up
/smb-onboard
Claude for Small Business runs in Claude Cowork, the desktop app where Claude works directly with your files and connected tools. You install the plugin, ask Claude to “help me get set up” or run /smb-onboard, connect the tools you already use, and pick a task. The plugin can also set each workflow to run on a schedule you choose.
02 The weekly brief
Monday, 7:00am. Cash, sales, pipeline, and overdue invoices on one page.
give me my Monday brief
/monday-brief
Set it to “weekly” during setup and it runs at the same time every Monday, with the option to push to a standing dashboard via an artifact or website.
All 37 partner connectors are eligible: Airwallex, Apollo, Atlassian, Canva, Clay, Docusign, Emergent, Expensify, Gmail, Google Calendar, Google Drive, Gusto, HubSpot, Intuit Mailchimp, Intuit QuickBooks, Microsoft 365, monday.com, MYOB, NetSuite, Notion, PayPal, Ramp, RingCentral, Salesforce, Shopify, Slack, Square, Stripe, TikTok Ads, Trello, Wix, Xero, Zapier, Zoho Books, Zoho CRM, Zoho Desk, Zoom.
Upload a spreadsheet and Claude builds the brief and your reports from whatever you share.
Cash position, last week's sales against the week before, what moved in the pipeline, which invoices are overdue, and the three things that need you this week, are on one page before you've opened a spreadsheet.
22%
in-store margins, credited in part to tighter scheduling, ordering, and inventory reporting
6
cafés run from one consolidated view
03 Responding to inbound leads
Monday, 9:40pm. After-hours inquiries qualified, answered, and logged.
answer new leads as they come in
/speed-to-lead
A standing workflow, on the schedule you set.
15 connectors: Apollo, Clay, Emergent, Gmail, Google Calendar, HubSpot, Intuit Mailchimp, Microsoft 365, monday.com, Notion, RingCentral, Salesforce, Trello, Zoho CRM, Zoom.
Forward the inquiry to Claude, get the reply drafted to send yourself, and Claude keeps your leads in a spreadsheet CRM.
A catering inquiry arrives after close through your website, email, or chat. Claude qualifies it, drafts a reply with two real openings from your calendar, and logs it to your CRM. If you've let this workflow run on its own, you see it Tuesday morning already booked; otherwise the reply is waiting for your OK.
$60,000
in sales tied to the tool in its first four days
18%
of online revenue newly attributed to in-person visits, two weeks into the pilot
04 Writing proposals
Wednesday. A voice memo becomes a priced, branded proposal.
turn this into a proposal
/proposal-builder
First: attach the memo, photos, or RFP, or pull a call transcript.
17 connectors: Apollo, Atlassian Confluence, Canva, Docusign, Google Drive, Microsoft 365, MYOB, NetSuite, Notion, PayPal, Intuit QuickBooks, Square, Stripe, Trello, Xero, Zoho Books, Zoom.
Upload the memo, photos, and a past proposal as your template, and Claude builds and prices from those. You send it for signature yourself.
You walk a job site and record a two-minute voice memo on the way back to your office. By the time you sit down there's a branded proposal, priced from your past jobs, waiting for your edits. Once you approve, it goes out for signature.
Weeks → minutes
from scoping a deal to a statement of work out for signature
05 Unblocking marketing campaigns
Thursday. Next week's posts and review replies, ready for your OK.
plan next week's content
/social-content-engine
Keeps the posting calendar full.
/marketing-monday
Runs on a weekly schedule for the numbers and reviews.
16 connectors: Apollo, Canva, Clay, Gmail, HubSpot, Intuit Mailchimp, monday.com, Notion, PayPal, Shopify, Square, Stripe, TikTok, Trello, Zoho CRM, Zoho Desk.
Claude drafts the calendar, captions, and design briefs, and builds your weekly page from exported sales and pasted reviews.
Next week's posts are drafted in your voice with on-brand graphics, cut into every format your channels need, and staged for your approval. Last week's sales by channel are on one page with your marketing results, and this week's new reviews have replies drafted and waiting for your OK.
06 Closing the books
Month end. Reconciled accounts and a close packet for your accountant.
close September
/close-month
Ask “connect my POS” or type /build-connector
Ask “make this part of the close” or type /build-agent
14 connectors: Expensify, Google Drive, Gusto, MYOB, NetSuite, PayPal, Intuit QuickBooks, Ramp, Shopify, Square, Stripe, Xero, Zapier, Zoho Books.
Upload your bank and processor statements and Claude closes from those.
Claude reconciles your books against every place money moves: sales settlements, card spend, and payroll. It flags mismatches down to the transaction, writes a plain-English P&L, and creates a close packet for your accountant. If one account never reconciles cleanly because your POS has no connector, Claude reaches it through Zapier or builds a connector, and the adjustment your bookkeeper makes by hand becomes a saved step in next month's close.
16
transactions isolated behind a $13,000 discrepancy
10 seconds
for a monthly reporting task that used to take two hours
See the full list of workflows and integrations.
“With Shopify in Claude for Small Business, merchants run their store where they already plan the week—see live sales and inventory, get a reorder drafted before a bestseller sells out, and turn the product catalog into next week’s campaign. The repetitive work comes off their plate so they can focus on growing.”
“With Stripe in Claude for Small Business, we’re helping small business owners delegate more of the day-to-day financial work, from monitoring cash flow and following up on invoices to spotting new opportunities for growth, while staying in control of every decision.”
“Running a small business means constantly translating conversations into work: updating a CRM, starting a project, getting an invoice out the door. With Zoom and Bonsai in Claude for Small Business, Zoom captures what was said and Bonsai turns it into the work, ready for the owner's OK. Owners get the follow-through, not just a summary of the call.”
“If you're a small business owner, you know payroll and compliance have to be right every time, and getting there eats hours you'd rather spend on the business. Claude for Small Business now handles the prep with Gusto: confirms there's cash to cover the run, pulls the hours, flags anything off, and stages it. You still review and approve before any action is taken.”
“Small business owners wear every hat, and organizing the work is often the heaviest one. With Jira, Confluence, Loom, and Trello in Claude for Small Business, that weight lifts: Claude and the Atlassian connector plan the week, track the campaign, and turn the tasks owners repeat into workflows they don't have to rebuild. Those are hours they'd rather spend with their customers.”

“TikTok has always been a place where businesses of any size can turn creativity and discovery into real growth. With TikTok business tools integrated into Claude for Small Business, an owner can go from an idea to a live TikTok campaign in one conversation, understand what their campaign returned, and know where and how to lean in next.”
“Xero is focused on bringing trusted financial data to small businesses and their accountants wherever they work. With Xero in Claude for Small Business, owners have a real-time source of truth on their numbers right in the conversation, so they can make better-informed decisions and have deeper conversations with their advisors.”
“Small businesses don't need more tools, they need more time, more leads, and more confidence that the work is moving the needle. With HubSpot in Claude for Small Business, every new lead gets answered, followed up, and logged to the CRM, so owners can focus on their customers instead of their operations.”
“The hard part of outbound for a small business is knowing who to contact and why they'd care. Clay does that homework inside Claude for Small Business: finds the prospects, scores them against your best customers, and tells you what to lead with. The owner decides who hears from them.”
“Small businesses often struggle to compete with larger enterprises that have massive technical teams. With Zapier in Claude for Small Business, we’re helping them even the odds: owners can connect the apps they already use, including ones without a native connector, and put those workflows to work.”
“Receipts, reimbursements, and the card statement are where a small business's books fall apart. Expensify in Claude for Small Business codes and matches transactions the moment they hit, catches anything outside policy before it becomes a problem, and hands you books that are ready to close at month-end. Business finance is becoming a conversation, not a spreadsheet. This is what that looks like.”

“Many small businesses already run sales, finance, and support on Zoho. With Zoho CRM, Zoho Books, and Zoho Desk in Claude for Small Business, an owner can ask one question and get an answer that draws on all three: which deals are stalling, which invoices are overdue, which tickets need a reply today. That means more time for serving customers and building the business they envision.”
“Post-meeting action items, identifying leads to call, what the month-end close turned up: Claude helps teams set their tasks and priorities, but then someone actually needs to go ahead and make them happen. The monday.com connector in Claude for Small Business places each of these items on your board with all the context, assigns the right owner, and keeps track of progress so the entire team can ensure its goals are being met.”
“Small businesses run on conversations, and every call, text and chat carries context an owner doesn't have time to go back and find. RingCentral with Claude for Small Business changes that. We're making your conversation data accessible and actionable where you already work, turning interaction context into next steps: the after-hours voicemail or chat message becomes a qualified lead with a reply drafted by morning, and the customer's full history is on screen before the renewal call. Every RingCentral customer gets that.”
“Lead generation, outreach, and pipeline used to take an entire go-to-market team. Now, business owners can describe who they sell to once, and Apollo's GTM engine inside Claude for Small Business builds the ranked prospect list, drafts outreach for their approval, and keeps the pipeline full, all in one conversation.”
“Small businesses need AI that turns intent into action. That's why we're bringing Wix's website builder and business platform into Claude for Small Business, so users can build their website and manage their business, all directly where they're already working."”
“With Airwallex now integrated in Claude for Small Business, simple prompts are all it takes for an owner to accept payments, convert currencies to pay global suppliers, manage their cash flow, and a lot more.”

“Every business owner needs confidence in the numbers they're working from, whether they're checking cash flow, preparing for tax time or planning for growth. MYOB in Claude for Small Business helps ensure the insights and actions businesses receive are grounded in the financial and operational records they already rely on every day. The result is AI that can provide more relevant guidance and practical support for Australian and New Zealand businesses.”
Built for trust
Half the owners we surveyed on the spring tour named data security as their biggest hesitation about using AI. Here's how controls work:
- By default, you decide what runs, and when. Every workflow starts in approval mode. Claude drafts the work and stages it, then waits for your OK. Once you’re comfortable with a workflow, you can let it run on its own. You make that choice one workflow at a time and can switch it back whenever you want.
- Some workflows stop short of the last step. For instance, Claude stages payroll in Gusto for you to submit.
- Your existing software permissions hold. If an employee can’t see something in Intuit QuickBooks or Google Drive today, they can’t see it through Claude.
- By default, we don’t train on your business data on Team and Enterprise plans.
Full details are in our Trust Center.
New opportunities for training and enablement
Starting this week, the Claude SMB Tour is back with our partner Tenex, running free half-day workshops in Boston, Pittsburgh, Detroit, Minneapolis, Phoenix, Memphis, Savannah, Bentonville, Tampa, and Raleigh. Learn more and register for a workshop, here.
"Lucky to be able to be sitting in that room. The most invested hours of my time that I have had in the last couple of years." — Paola Alvarado, President, CORE Boiler & Mechanical Services, Prairieville, Louisiana
We have also begun identifying SMB-focused consulting partners and system integrators in our Claude Partner Network, beginning with A.team, AnswerRocket, Bold Tech, Caylent, First Line Software, Grid Dynamics, LightCI, Loka, Praecipio, Rosetree Solutions, and The Agile Monkeys, and plan to add more.
In the coming weeks, we’ll be announcing community-run Claude workshops hosted by Approved Claude SMB Trainers, who were trained via dedicated, Tenex and Anthropic-hosted “Train the Trainer” events in San Francisco and New York City this summer.
This fall, the companies behind our integrations will also teach small business owners how to use Claude with the tools they already run on. In the Claude for Small Business partner webinar series, 14 technology partners will each host a free, live webinar on their connector from late September through November. Each session covers what the connector can do inside Claude, how your data moves between the tool and Claude, and a workflow you'll run live before the session ends.
Register here: Notion (Sept. 25), RingCentral (Oct. 1), Zoom (Oct. 8), monday.com (Oct. 12), Expensify (Oct. 13), Apollo (Oct. 15), HubSpot (Oct. 20), Gusto (Oct. 21), Zapier (Oct. 22) Xero (Oct. 27), Clay (Oct. 28), TikTok (Oct. 29), Alignable (Nov. 5), and Atlassian (Nov. 17). We'll add more in the coming weeks, here.
Partnering with the community
We believe AI adoption among small businesses could have significant public benefit through economic growth and employment. That’s why our Beneficial Deployments team works with organizations that support small business owners and entrepreneurs.
We're partnering with Goldman Sachs 10,000 Small Businesses, the widely recognized leader in practical education for small business owners, which has helped more than 19,000 entrepreneurs across the United States grow their businesses and create jobs. Together, we're creating a new learning series on applied AI for small businesses. Globally, we're a founding partner of IncuVersity, a new Program from The DO that aims to help 20,000 early-career entrepreneurs build businesses with Claude over the coming years. And we are partnering with Echoing Green, which backs early-stage social entrepreneurs around the world, as they incorporate Claude into their new AI-focused programming.
Getting started
Install Claude for Small Business from, say “set me up,” and connect a tool or two. It’s available on every paid Claude plan, and we recommend the Team plan for businesses with more than one person. A step-by-step install guide and workflows list is on Claude Academy.