Claude for Teachers, now available for U.S. K-12 schools and districts

Starting today, Claude for Teachers is available for U.S. K-12 schools and districts as a free Enterprise offering. This includes premium Claude capabilities like teaching skills grounded in learning science and a direct connection to academic standards in all 50 states. Claude for Teachers is free for qualifying organizations through July 30, 2028.

  • ProductClaude apps
  • DateAugust 28, 2026
  • Reading time5 min
  • Share

In July, we introduced Claude for Teachers, which brought free access to premium Claude capabilities to verified U.S. K-12 educators, including teaching skills grounded in learning science and a direct connection to academic standards in all 50 states, with high-quality curricula mapped to them.

Starting today, Claude for Teachers is available to schools and districts as a free Enterprise offering. School and district leaders can now bring educators and staff into one centrally managed organization under a single set of K-12 Terms, with enterprise features like single sign on, role-based access controls, and domain claiming.

How it works

A school or district administrator gets verified, accepts the K-12 terms and student data privacy agreement, and connects their email domain and single sign-on. From there:

  • Educators and school staff get free access to Claude for Teachers. This includes Claude capabilities for K-12 educators like teaching skills, state standards and the high-quality curricula beneath them, and connections to the K-12 tools teachers already use.‍
  • Usage limits match individual Claude for Teachers accounts, at no cost. Overage billing is turned off by default unless administrators opt in. ‍
  • The school or district administrators manage the accounts. Qualified schools and districts receive our suite of Enterprise features, like role-based access control and single sign-on. Admins add and remove staff, set policies, and see adoption across schools. ‍
  • Through domain capture, teachers who already verified on the school or district's domain move into the centrally managed account. ‍
  • The school or district holds the terms and privacy agreement. Anthropic provides school and district-level K-12 Terms and Data Processing Agreement, so one set of FERPA-aligned commitments applies across your entire organization. Claude for Teachers data is not used for model training purposes, and student information is protected by our K-12 Data Processing Agreement. You can read more about K-12 privacy in Claude for Teachers here.

New for back-to-school

We’re also adding new and improved resources for educators heading back to school, including:

  • Two new teaching skills, co-developed with Learning Commons.
    • Lesson preparation: Claude helps you plan for the key moments of an upcoming lesson, so you're prepared and confident.
    • Check for understanding: Build short standards-aligned checks for understanding that surface what students are thinking, so you know what to teach next. Available for math at launch.
  • Improvements across existing skills. We’ve made accessibility upgrades to student-facing materials and incorporated a lesson preparation step into our lesson planning skill.
  • Updated Claude for K-12 Academy. Free AI fluency content including courses, guides, and classroom workflows for K-12 teachers, coaches, and district teams.

This is part of Anthropic's broader efforts in education, focused on supporting teachers and improving learning outcomes for students. Through our Beneficial Deployments mission, we continue to publish teaching skills as public goods for the community of developers building for teachers. This fall, we are also piloting an evaluation of Claude for Teachers in the Detroit Public Schools Community District, working closely with teachers to study the impact on educator wellbeing and practice.

Getting started

U.S. K-12 school and district leaders can verify their district and get started today. Claude for Teachers is free for qualifying organizations through July 30, 2028.

Transform how your organization operates with Claude

Get the developer newsletter

Product updates, how-tos, community spotlights, and more. Delivered monthly to your inbox.

Please provide your email address if you'd like to receive our monthly developer newsletter. You can unsubscribe at any time.