Claude for the legal industry

Update: Claude for Legal now includes ready-to-use artifacts for legal work.

Earlier this year we released our first legal plugin, and in the months since, legal professionals have become the most engaged Claude Cowork users of any knowledge-work function. We’re now building on that with a much larger set of tools.

Legal work runs on a specific technology stack: contract lifecycle systems, research platforms, document management, e-discovery, data rooms, firm-specific precedents, and much more. Claude now connects to all of it through several key building blocks. First, MCP connectors bring your legal work (the documents, communications, and records tied to specific matters) into Claude. Secondly, practice-area plugins package the tasks that lawyers run most often. And finally, because both are built on open protocols, firms and in-house teams can customize Claude to match the way they actually practice. See how Anthropic's own legal team works with Claude

Today we’re introducing 20+ new MCP connectors that link Claude to the software the legal industry already relies on, and 12 new plugins tailored to specific legal work and practice areas. And finally, we're partnering with the Free Law Project, the Justice Technology Association, and others working to put legal help within reach of people who can’t currently access it.

‍

Claude meets legal teams where they are, working directly inside Microsoft Word, Outlook, Excel, and PowerPoint while carrying context across all four apps. A redline finished in Word doesn’t need to be re-explained when it becomes a cover note in Outlook, a closing checklist in Excel, or a board summary in PowerPoint.

In Word, Claude skills—reusable instructions that encode a team's playbooks and standards—handle drafting, redlining, and clause-by-clause comparisons against those playbooks, tracking every change and explaining the reasoning behind it. They also take on the rote work in between every turn: scrubbing internal comments before a draft goes to the counterparty, running a final formatting check on an execution copy, and pulling fallback language from approved playbooks.

In Outlook, Claude triages incoming matter work: flagging contract requests, drafting responses and cover notes, and scheduling follow-ups so nothing pile ups.

In Claude Cowork, the same connectors and plugins are available for work that spans many documents: triaging a batch of contracts, clearing a product feature for launch, and drafting a note on regulatory developments for the board. Scheduled tasks can automate recurring work such as weekly regulatory update sweeps or intake triage.

And with Projects, matter teams get a persistent workspace where precedents and prior drafts are retained across every conversation.

New MCP connectors let Claude interact with the systems that legal teams already rely on.

Contract lifecycle and drafting

  • Definely, which gives live, deterministic access to contract structure for review: resolve definitions, validate cross-references, map dependencies, and run structural diffs to see how edits propagate across an agreement;‍
  • Docusign, which connects Claude to your agreement data so you can quickly surface key terms like renewal dates and obligations, and orchestrate agreement workflows across the contract lifecycle, from drafting through signature and post signature management;
  • Ironclad, which lets Claude access your contract repository and workflows and ask questions about contracts in plain language, with results automatically scoped to each user's permissions.

Deal rooms and transaction documents:

  • Box, which connects Claude to content stored in Box to search and access files, query documents, create or update content, and extract metadata fields, while enforcing existing Box security and access policies;
  • Datasite, which connects Claude to your Datasite virtual data room—the secure workspace where thousands of M&A deals are facilitated annually—to set up folder structures, invite users, search documents, track buyer Q&A, and audit data room readiness.

Document management:

  • iManage, a knowledge work platform, gives Claude permission-bound, auditable access to governed iManage content, including matter history, documents, and institutional knowledge, eliminating the need for bulk exports or custom integrations;‍
  • NetDocuments, which lets Claude search and retrieve documents from your NetDocuments repository and draft new documents based on your precedents, with full respect for your organization's permissions and governance policies.

Expert networks and skills:

  • Lawve AI, which offers a curated library of legal AI skills written by practicing lawyers, in-house counsel, and legal technologists, searchable from inside Claude;
  • The L Suite, which offers two MCP connectors from their leading in-house counsel community: (1) Lloyd, which allows The L Suite members to connect Claude with the Braintrust member platform; and (2) TopCounsel, which helps any in-house counsel find the right outside counsel for a specific matter based on The L Suite's proprietary dataset and ranking algorithm.

E-discovery and review:

  • Consilio, which puts a client’s own live matters and Consilio’s Aurora Legal AI at Claude's fingertips, with every response scoped to what the user is already entitled to see;
  • Everlaw, which provides a litigation platform, lets Claude search, organize, and retrieve documents from Everlaw projects using metadata, keywords, and document types, with direct review links;
  • Relativity, which lets Claude stand up matters, shape workspace schema, govern access, and analyze usage in its AI platform for legal data intelligence, RelativityOne.

Fiduciary-grade workflows:

  • Thomson Reuters, which connects Claude to CoCounsel Legal, a fiduciary-grade system for end-to-end drafting, research, review, and validation across all major practice areas, serving as an AI assistant for high-stakes legal work, grounded in Westlaw primary law, Practical Law guidance, KeyCite, and your own documents, with transparent and verifiable outputs.

Legal research and case law:

  • Legal Data Hunter, which gives Claude access to the world's fastest growing legal corpus: 31M+ documents from 160+ jurisdictions, including EU consolidated law, case law from supreme and constitutional courts, and official doctrine;
  • Midpage, which connects Claude to a database of case law for complex legal research, opinion review, and work product, with everything hyperlinked to real sources for easy verification;
  • Trellis, which gives Claude direct access to the largest state trial-court dataset in the US, including dockets, rulings, verdicts, and filings, for judge and opposing-counsel analytics and motion drafting.

Legal AI assistants:

  • Harvey, which brings Harvey's legal intelligence into Claude, supporting general legal inquiries, analysis over Vault projects, and research questions for select knowledge sources;
  • Solve Intelligence, which connects Claude to patent and non-patent literature, legal texts, SEP technical standards, and the open web for prior-art search, claim mapping, and patent drafting.

Public service

  • BoardWise, which guides licensed professionals facing state board matters: helping them understand deadlines, navigate their situation, and draft structured response letters tailored to their jurisdiction;
  • Courtroom5, which provides legal guidance to the roughly 80% of civil litigants who appear in court without an attorney, with jurisdiction-aware case intake, deadline calculation, and next-step guidance across all 50 states;
  • Descrybe, which gives Claude legal-research tools for working with primary law: search cases by concept or citation, check treatment status, find citing authorities, and verify quoted language;
  • Free Law Project, which connects Claude to CourtListener's millions of US court opinions, PACER dockets, judge profiles, oral arguments, and citation data.

Practice-area plugins

Legal work looks different depending on the seat you're in. We're releasing 12 practice-area plugins (download them from the Legal Marketplace, here), each built around a specific legal role. Every plugin starts with a short setup interview that learns your practice: your playbook, your escalation chain, your risk calibration, your house style, so Claude’s answers are not generic but rather tailored for your team. These include:

  • Commercial Legal reviews vendor agreements and NDAs against your playbooks and routes escalations with a plain-language summary for business stakeholders.
  • Corporate Legal handles M&A: diligence across the data room, disclosure schedules, board consents, and the closing checklist. It can be configured for board work, public-company governance, or entity compliance.
  • Employment Legal covers hires, terminations, worker classification, leave deadlines, and investigations, and drafts policies with state-specific rules built in.
  • Privacy Legal reviews DPAs against your playbook, triages PIAs and DPIAs, prepares DSAR responses within statutory timelines, and flags gaps between written policy and actual practice.
  • Product Legal runs launch reviews against your internal framework, checks marketing claims for substantiation, and answers risk questions from teams across the business.
  • Regulatory Legal monitors regulatory developments, filters them to your materiality threshold, compares new rules against your policy library, and tracks gaps and comment deadlines.
  • AI Governance Legal triages AI use cases against your governance tiers, runs impact assessments, reviews vendor AI terms, and can draft a starting AI policy.
  • IP Legal conducts trademark clearance and freedom-to-operate triage, drafts and responds to cease-and-desist letters, handles DMCA takedowns and open-source compliance, and screens invention disclosures.
  • Litigation Legal manages matter intake and portfolio tracking, legal holds, demand letters, subpoena triage, chronologies, deposition preparation, privilege logs, and brief drafting.
  • Law Student provides Socratic drilling, case briefs, IRAC grading, and bar preparation with jurisdiction-specific distinctions.
  • Legal Clinic manages client intake, deadline tracking, case memos, and the supervisor review queue.
  • Legal Builder Hub finds and installs community-built legal skills from public registries, running a security review, license check, and freshness check on every install and update.

Each agent template can be installed in Cowork or Claude Code with a click, and produces outputs that match institutional drafting standards. A subset of these (Commercial Legal, Corporate Legal, Litigation Legal, Product Legal, Litigation Legal) are also available as cookbooks that can be deployed as Managed Agents in the Claude Platform for programmatic use. Teams can layer on their own precedents and playbooks to customize the skills.

Every legal organization works differently, and no single set of plugins can cover every practice. The plugin and skill ecosystem are open protocols, and early contributors including Box, Legal Quants, Lawve AI, and Thomson Reuters have already shipped skills, plugins, and style conventions of their own. Any partner can submit connectors and skills through the Directory.

Legal services are out of reach for many people and small businesses, and the gap is widening. We’re working with the Free Law Project, Justice Technology Association and other legal aid and Public Service organizations to help make legal services more affordable and available.

Qualifying legal aid clinics, public defenders, and nonprofit legal services organizations can gain access to significantly discounted pricing through the Claude for Nonprofits program. Free and low-cost tools from BoardWise, Courtroom5, Descrybe, and Free Law Project are available to Claude users via MCP connectors as well.

“"Most people don't know they have legal rights until it's too late to use them. Claude can now meet them where they are — in the moment they're scared and searching for answers."  - Sonja Ebron, CEO & Co-Founder, Courtroom5”

Firms and in-house teams have moved from testing Claude to running their practice on it — and the legal tools they rely on are increasingly built on Claude too. At our Briefing: Enterprise Agents in February, Thomson Reuters showcased CoCounsel rebuilt on the Claude Agent SDK; with today's release, that integration runs both ways. Harvey, Solve Intelligence, and others below are doing the same.

These updates build on Claude Opus 4.7, our most capable publicly available model for legal reasoning and long-document work.

Here’s what legal teams and ecosystem partners have told us about working with Claude:

Getting started

The new connectors and practice-area plugins are open source and available in Claude Cowork. Enterprise admins can enable them in your workspace settings. Learn more here or contact our sales team.

Register for our launch webinar to see the new features in action – we'll share live product walkthroughs, and cover how law firms and in-house teams can get the most out of Claude and the connected ecosystem. Builders can also explore community-maintained skills via Legal Quants and Lawvable.

For legal aid and access-to-justice organizations who are interested in partnering, get in touch via our Nonprofits program.

‍

Transform how your organization operates with Claude

Get the developer newsletter

Product updates, how-tos, community spotlights, and more. Delivered monthly to your inbox.

Please provide your email address if you'd like to receive our monthly developer newsletter. You can unsubscribe at any time.