Claude in Chrome is generally available

Give Claude a task in your browser, work across tabs, and continue the conversation in the desktop, mobile, and web apps.

  • ProductClaude Cowork, Claude apps
  • DateAugust 26, 2026
  • Reading time7 min
  • Share

Claude in Chrome is now generally available on every paid Claude plan. Claude can now also take actions autonomously in the browser, instead of needing approval for every one. A safety classifier validates each action before it’s performed to ensure it’s safe and matches your request.

Many of the tools you use every day connect to Claude. But many others don’t, such as internal dashboards, legacy systems, and vendor portals. Claude in Chrome lets Claude access those. It can view the page you’re on and take actions like reading and typing text, clicking links, navigating between pages, and filling out forms, using your existing logins.

We first announced Claude in Chrome as a pilot last year, so we could test it while also shoring up our defenses against prompt injection: malicious instructions hidden in websites, emails, or documents that try to trick an AI agent into acting against the user’s wishes. These defenses, described below, give us the confidence to make Claude in Chrome generally available.

Safeguarding against prompt injection

As we outlined when we announced the pilot, an AI agent that works in your browser is also vulnerable to prompt injection. So we’ve worked to improve our safeguards before releasing Claude in Chrome more widely.

In a prompt injection attack, malicious actors hide instructions in web content such as a web page, an email, or a form field. You may never see them, but these instructions can redirect the agent to do something you never asked for. For example, if you’ve asked Claude to draft replies to your emails, a hidden instruction in one message could tell Claude to forward your other emails to the attacker instead.

At launch, we described how we tested Claude’s defenses against these attacks and the safeguards we had in place at the time; we later released a more detailed description of our browser-use safeguards. Since then, we’ve improved how we train both the model and our probes, and added an additional set of classifiers that make it possible for Claude to safely take more autonomous actions in Chrome. In the next section, we discuss the results of our evaluations, which show the efficacy of these safeguards.

Claude recognizes more attacks. We train Claude against a growing library of prompt injection attacks, sourced from our internal automated attackers, external red-teamers, and real-world monitoring. When a new attack succeeds against a current model, it’s added to the library, where it informs the training of future models and our deployed safeguards so they learn to recognize it. Since we first wrote about our prompt injection defenses for browser use in November 2025, we’ve made Claude substantially more resistant to these attacks.

Probes screen web content before Claude acts on it. Web content reaches Claude through tool results. To take an action like reading a page or opening an email, the model makes a tool call; the tool result lets the model read the output (in this case, the content of the page or the email). We train probes to scan those results for potential prompt injections. When a probe detects a likely attack, Claude is warned to treat the content with suspicion and, if needed, to check with you before taking an action. We first deployed these probes with Claude Opus 4.5, and have since expanded the types of attacks they cover.

Actions are verified before they run. In Claude in Chrome, Claude will now automatically approve actions it determines to be safe, using the same mechanism as auto mode in Claude Code. (You can switch this off in your settings if you’d prefer to continue to approve Claude’s actions manually.) A classifier reviews actions Claude is about to take, such as navigating to a new website or entering text into a page, and checks them against what you originally asked for. If the action doesn’t match your request, it’s blocked.

Measuring Claude’s robustness against prompt injection

We’ve tested these safeguards to ensure that Claude in Chrome is safe to use for browser-based work. Here, we report the results from our most recent evaluations.

On our initial evaluation testing Claude Cowork’s resilience against prompt injection attacks (first developed when we released the Claude in Chrome pilot), no attack succeeded against Claude Fable 5, Claude Opus 5, or Claude Sonnet 5 in the Cowork harness, even without the probes and classifiers discussed above.

Success rate of prompt injection attacks against Claude Opus 4.5, Sonnet 5, Opus 5, and Fable 5. Opus 4.5 was run with extended thinking, since it does not support our newer default of adaptive thinking. All other models were run with adaptive thinking at medium effort as the default. The results discussed in our November 2025 blog post were run without extended thinking enabled, but because thinking cannot be disabled for Fable 5, we report thinking-enabled results here. The grader model used in November is also no longer available, so we moved to a more capable grading pipeline combined with manual review of successful attacks, which produces fewer false positives.

Because we saturated that evaluation (as evidenced by the 0% success rate), we decided to retire it. On our current evaluation, which uses stronger attacks sourced by professional red-teamers, attacks that reached the model succeeded against Opus 4.5 17.6% of the time and against Opus 5 3.8% of the time, before any additional safeguards. With the strongest safeguards available in November 2025, attacks against Opus 4.5 running with probes succeeded 16.7% of the time. Against every model from Opus 4.8 onwards, when running with probes and the safety classifier, no attacks succeeded against Claude Sonnet 5, Claude Opus 5, or Claude Mythos 5. We saw a 0.3% attack success rate against Fable 5. We have manually verified that all successful breaks are in low-severity scenarios and are working to mitigate them.

No attacks succeeded against Claude Sonnet 5 or Opus 5 with probes plus the automatic approval safety classifiers, and 0.3% of attacks succeeded against Fable 5. Opus 4.5’s model behavior resulted in a lower number of attacks reaching the model, but it still had the highest percentage of successful attacks.

Prompt injection remains a moving target. While this approach defends against current attacks, we also need to ensure our safeguards stay ahead of the evolving methods of attackers. With each model release, we continue to invest in developing more sophisticated automated systems for attack discovery, red-teaming, and building stronger classifiers.

Getting started

To start using Claude in Chrome, install it from the Chrome Web Store. On Enterprise plans, admins can manage it in Organization Settings and limit it to approved domains. See the admin setup guide.

You’ll still need to use the Claude desktop app to work with files on your computer or with other applications. Claude in Chrome doesn’t run on other Chromium browsers or on mobile yet.

‍

¹ Not all attacks reach—i.e., are seen by—the model. In some cases, the actions Claude takes result in it never encountering the malicious instructions.

Transform how your organization operates with Claude

Get the developer newsletter

Product updates, how-tos, community spotlights, and more. Delivered monthly to your inbox.

Please provide your email address if you'd like to receive our monthly developer newsletter. You can unsubscribe at any time.