Claude Managed Agents: get to production 10x faster

Announcing Claude Managed Agents, Anthropic's new suite of composable APIs for building and deploying cloud-hosted agents at scale.

  • Product Claude Platform
  • Date April 8, 2026
  • Reading time 6 min
  • Share

Claude Managed Agents explained

Claude Managed Agents is a suite of composable APIs for building and deploying cloud-hosted agents at scale. It pairs an Anthropic-managed harness with production infrastructure for state, memory, permissions, and scheduled execution.

Prior to today's launch, building agents meant spending development cycles on secure infrastructure, state management, permissioning, and reworking your agent loops for every model upgrade. Managed Agents combines an agent harness tuned for performance with production infrastructure to go from prototype to launch in days rather than months.

Whether you're building single-task runners or complex multi-agent pipelines, you can focus on the user experience, not the operational overhead.

Managed Agents is available today in public beta on the Claude Platform.

Build and deploy agents 10x faster

Shipping a production agent requires sandboxed code execution, checkpointing, credential management, scoped permissions, and end-to-end tracing. That's months of infrastructure work before you ship anything users see.

Managed Agents handles the complexity. You define your agent's tasks, tools, and guardrails and we run it on our infrastructure. A built-in orchestration harness decides when to call tools, how to manage context, and how to recover from errors.

Managed Agents includes:

  • Production-grade agents with secure sandboxing, authentication, and tool execution handled for you.
  • Long-running sessions that operate autonomously for hours, with progress and outputs that persist even through disconnections.
  • Multi-agent coordination so agents can spin up and direct other agents to parallelize complex work (available in research preview, request access here).‍
  • Trusted governance, giving agents access to real systems with scoped permissions, identity management, and execution tracing built in.
Claude Managed Agents architecture

Designed to make the most of Claude

Claude models are built for agentic work. Managed Agents is purpose-built for Claude, enabling you to get better agent outcomes with less effort.

With Managed Agents, you define outcomes and success criteria, and Claude self-evaluates and iterates until it gets there (available in research preview, request access here). It also supports traditional prompt-and-response workflows when you want tighter control.

In internal testing around structured file generation, Managed Agents improved outcome task success by up to 10 points over a standard prompting loop, with the largest gains on the hardest problems.

Session tracing, integration analytics, and troubleshooting guidance are built directly into the Claude Console, so you can inspect every tool call, decision, and failure mode.

What teams are building

Teams are already shipping 10x faster with Managed Agents across a range of production use cases. Coding agents that read a codebase, plan a fix, and open a PR. Productivity agents that join a project, pick up tasks, and deliver work alongside the rest of the team. Finance and legal agents that process documents and extract what matters. In each case, shipping in days meant providing value to users faster.

  • Notion lets teams delegate work to Claude directly inside their workspace (available now in private alpha inside Notion Custom Agents). Engineers use it to ship code, while knowledge workers use it to produce websites and presentations. Dozens of tasks can run in parallel while the whole team collaborates on the output.
  • Rakuten shipped enterprise agents across product, sales, marketing and finance that plug into Slack and Teams, letting employees assign tasks and get back deliverables like spreadsheets, slides, and apps. Each specialist agent was deployed within a week.
  • Asana built AI Teammates, collaborative AI agents that work alongside humans inside Asana projects, taking on tasks and drafting deliverables. The team used Managed Agents to add advanced features dramatically faster than they would have been able to otherwise.
  • Vibecode helps their customers go from prompt to deployed app using Managed Agents as the default integration, powering a new generation of AI-native apps. Users can now spin up that same infrastructure at least 10x quicker than before.‍
  • Sentry paired Seer, their debugging agent, with a Claude-powered agent that writes the patch and opens the PR, so developers go from a flagged bug to a reviewable fix in one flow. The integration shipped in weeks instead of months on Managed Agents.

Anthropic's own sales team runs its inbound on it.

What's new in Claude Managed Agents

New capabilities regularly. Agents can now learn across sessions with built-in memory and improve themselves through dreaming, outcomes, and multiagent orchestration. They can run unattended on scheduled deployments with credentials stored in vaults, and operate inside your own perimeter with self-hosted sandboxes and MCP tunnels.

Getting started

Managed Agents is priced on consumption. Standard Claude Platform token rates apply, plus $0.08 per session-hour for active runtime. See the docs for full pricing details.

Managed Agents is available now on the Claude Platform. Read our docs to learn more, head to the Claude Console, or use our new CLI to deploy your first agent.

Developers can also use the latest version of Claude Code and built-in claude-api Skill to build with Managed Agents. Just ask “start onboarding for managed agents in Claude API” to get started.

Transform how your organization operates with Claude

Get the developer newsletter

Product updates, how-tos, community spotlights, and more. Delivered monthly to your inbox.

Please provide your email address if you'd like to receive our monthly developer newsletter. You can unsubscribe at any time.