Claude Managed Agents for Amazon Bedrock is now available in public preview
Build and deploy agents with Claude under the AWS governance controls you already use on Bedrock.
Claude Managed Agents for Amazon Bedrock is now available in public preview. Bedrock customers can build autonomous agents with the infrastructure and data processing managed by AWS.
This release gives AWS customers another way to build with Claude Managed Agents, alongside Claude Platform on AWS (opens in new tab).
Building agents with Claude on Amazon Bedrock
Claude Managed Agents (opens in new tab) is a suite of composable APIs for building and deploying agents at scale, with the harness, security controls, and infrastructure to get long-running agents into production. The harness is tuned to Claude, so tool calls, context handling, and retries match how the model behaves. Teams on Amazon Bedrock can now build with Claude Managed Agents under the governance and infrastructure they already use.
Bedrock governance
AWS operates Claude Managed Agents for Amazon Bedrock. Your prompts, outputs, agent memory, and session history stay within AWS, and the tools and environment your agents use to run code stay in your own AWS account. Security and compliance teams can govern agents through their usual Bedrock reviews and policies. Encryption at rest, IAM policies, and CloudTrail are included.
AWS infrastructure
Claude Managed Agents for Amazon Bedrock inherits the same AWS primitives your teams build on today, enabling them to add agents to existing workflows:
- Agent tools run in AgentCore Runtime sandboxes in your own AWS account, with one container per session.
- Agents can use files mounted from your Amazon S3 bucket, and reach MCP tools and internal systems through AgentCore Gateway, which holds credentials and applies the IAM roles you define.
Ways to use Claude Managed Agents for Amazon Bedrock
Claude Managed Agents is ideal for long-running, complex work that spans many systems.
Developers can build agents to:
- Rewrite codebases in a new language, refactor logic, or replace outdated APIs to modernize legacy systems.
- Manage incidents, patch vulnerabilities, and write detection rules to protect against threats.
- Run experiments, analyze the results, and iterate until they reach the target to speed up research.
- Gather evidence, test controls, and report what needs to be fixed when running audits.
While Claude Managed Agents for Amazon Bedrock can serve any industry, public sector teams in particular will find it effective at putting agents to work on tasks like preparing benefits cases for staff review, document processing, or IT modernization, all under the AWS security controls they already run.
Early access customers include Above Security, Ripple, Nomura Research Institute, and KnowBe4, and they have been building and testing agents for complex, long-running work, including tasks with approval steps.
“We moved Discovery, one of our most demanding agents, onto Claude Managed Agents for Amazon Bedrock in a few days. We were able to keep every tool we have already built on AWS, and matched its accuracy at 41% lower model cost with every session leaving a trail in AWS CloudTrail.”
“Claude Managed Agents for Amazon Bedrock lets us run an advanced agent platform inside the AWS controls we already rely on, such as IAM roles, VPC endpoints, and endpoint policies. In our evaluation, agents ran in a closed VPC with no internet access, and asynchronous business workflows with human approval resumed correctly after waiting overnight. For industries where both data location and where inference runs matter, we expect this service to have a major impact.”
“At Ripple, we’re integrating AI agents into our engineering workflows to accelerate software development while maintaining control over security and approvals. With Claude Managed Agents for Amazon Bedrock, we were able to move from initial testing to running scheduled release and post-deployment review agents in a matter of days.”
“Security is what KnowBe4 sells, so our agents have to meet the same bar. With Claude Managed Agents for Amazon Bedrock, Amazon Bedrock operates the agent loop and our agents’ tools stay in our own AWS account, all of it with the IAM, VPC, and audit controls we already use. In early testing, we saw measurable improvements to our software factory without building the orchestration ourselves.”
Choosing the right deployment option for your business
AWS customers can run Claude Managed Agents two ways. The difference is who operates the service and processes the data.
Claude Managed Agents for Amazon Bedrock is the right fit for enterprises that need AWS as their data processor or want inference kept in a supported geography. AWS operates the service.
Claude Managed Agents on Claude Platform on AWS is the right fit for teams that want the full Claude Platform, with new features typically available the day they launch. Anthropic operates the service and processes the data. Access and billing run through your AWS account, and usage counts toward your AWS commitments.
Claude Managed Agents is also available on the native Claude Platform, with Anthropic running the infrastructure. You can also run agents in your own environment with self-hosted Claude Managed Agents, in private beta.
Getting started
There's no additional charge for Claude Managed Agents. You pay existing Amazon Bedrock pricing for Claude model usage, including your agents' usage, and existing pricing for the AWS resources your agents use, all billed through your AWS account.
To learn more and deploy your first agent, read the Claude Managed Agents documentation (opens in new tab) or the Amazon Bedrock documentation (opens in new tab).