Built-in memory for Claude Managed Agents
Memory on Claude Managed Agents is available today in public beta. Your agents can now learn from every session, using an intelligence-optimized memory layer that balances performance with flexibility. Because memories are stored as files, developers can export them, manage them via the API, and keep full control over what agents retain.

How memory works in Claude Manged Agents
Memory for Claude Managed Agents is a built-in, intelligence-optimized memory layer that lets agents learn from every session. Memory is optimized against internal benchmarks for long-running agents that improve across sessions and share what they've learned with each other.
We've found that agents are most effective with memory when it builds on the tools they already use. Memory on Claude Managed Agents mounts directly onto a filesystem, so Claude can rely on the same bash and code execution capabilities that make it effective at agentic tasks. With filesystem-based memory, our latest models save more comprehensive, well-organized memories and are more discerning about what to remember for a given task.
Portable memories for production-grade agents
Memory is built for enterprise deployments, with scoped permissions, audit logs, and full programmatic control. Stores can be shared across multiple agents with different access scopes. For example, an org-wide store might be read-only, while per-user stores allow reads and writes. Multiple agents can work concurrently against the same store without overwriting each other.
Memories are files that can be exported and independently managed via the API, giving developers full control. All changes are tracked with a detailed audit log, so you can tell which agent and session a memory came from. You can roll back to an earlier version or redact content from history. Updates also surface in the Claude Console as session events, so developers can trace what an agent learned and where it came from.
What teams are building
Teams have been using memory to close feedback loops, speed up verification, and replace custom retrieval infrastructure:
- Netflix agents carry context across sessions, including insights that took multiple turns to uncover and corrections from a human mid-conversation, instead of manually updating prompts and skills.
- Rakuten's task-based long-running agents use memory to learn from every session and avoid repeating past mistakes, cutting first-pass errors by 97%, all within workspace-scoped, observable boundaries.
- Wisedocs built their document verification pipeline on Managed Agents, using cross-session memory to spot and remember recurring document issues, speeding up verification by 30%.
- Ando is building their workplace messaging platform on Managed Agents, capturing how each organization interacts instead of building memory infrastructure themselves.
“Memory in Claude Managed Agents lets us put continuous learning into production at scale. Our agents distill lessons from every session, delivering 97% fewer first-pass errors at 27% lower cost and 34% lower latency, so users spend less time nudging agents to fix mistakes the system has already learned to avoid. And because memory is workspace-scoped and observable, continuous learning stays under our control.”
“A lot of our work at Ando is making sense of fast-moving, messy conversations between teams and their agents. Memory lets us stop building memory infra and focus on the product itself.”
“A good memory API gets rid of many infrastructure headaches, especially when building across agents and sessions. In our document verification pipeline on Claude Managed Agents, we used cross-session memory to let our agents identify and remember common issues — including ones we didn't think about. It's sped verification up 30%.”
Getting started
Memory on Managed Agents is now available in public beta on the Claude Platform. Visit the Claude Console or use our new CLI to deploy your first agent with memory. Explore the documentation to learn more.