New in Claude Managed Agents: self-hosted sandboxes and MCP tunnels

  • Product Claude Platform
  • Date May 19, 2026
  • Reading time 5 min
  • Share

Starting today, Claude Managed Agents can operate in a sandbox you control and connect to your private Model Context Protocol (MCP) servers. Both the sandbox where an agent executes tools and the services it reaches run within the established boundaries of your enterprise, under your security and runtime controls.

The sandbox runs on your own infrastructure, or with managed providers like Cloudflare, Daytona, Modal, or Vercel to handle the compute and isolation for you.

On the Claude Platform, self-hosted sandboxes is available in public beta and MCP tunnels in research preview (request access).

Self-hosted sandboxes: keep agent execution within your perimeter

A self-hosted sandbox lets a Claude Managed Agent execute tools on infrastructure you control or with a managed sandbox provider. Code execution, sensitive files, packages, services, and data stay within your enterprise perimeter, under your security and runtime controls.

With self-hosted sandboxes, you keep sensitive files, packages, and services in your own infrastructure or with a managed sandbox provider. The agent loop that handles orchestration, context management, and error recovery stays on Anthropic’s infrastructure, while tool execution moves to your own configured environment.

Inside your perimeter, network policies, audit logging, and security tooling are already in place, and files and repositories don't leave. You also control the compute: resource sizing and the runtime image are set on your side, so agents running compute-heavy work such as long builds or image generation get the CPU, memory, and capacity the task needs.

Choose your sandbox client

Bring any sandbox client you want, or start with one of our supported providers:

  • Cloudflare runs sandboxes at scale using microVMs and lighter weight isolates. Outbound network requests are in your control with zero-trust secrets injection, customizable proxies to audit, reroute, or modify egress, and the ability to connect to internal services over Cloudflare's network. Amplitude is building Design Agent, an internal tool for on-brand production UI and marketing design, on Managed Agents and Cloudflare for tighter observability and control.
  • Daytona sandboxes are full composable computers, long-running and stateful. The same primitive runs a quick burst or an agent that works for hours. The sandbox stays accessible while a session runs over SSH or an authenticated preview URL, or can be paused and restored with full state preserved. Clay’s GTM engineering agent, Sculptor, builds, tests, and monitors workflows autonomously on Managed Agents and Daytona.
  • Modal is a cloud platform built for AI workloads, where sandboxes share the same foundation as Modal's functions, storage, and networking primitives, giving you everything you need to build production AI systems. Modal's custom container runtime delivers sub-second startup on any image, scales to hundreds of thousands of concurrent sandboxes, and gives you CPU and GPU resources on demand.
  • Vercel sandboxes combine VM security, VPC peering, and bring your own cloud with millisecond startup time. Managed Agents handles the model, tools, and session state, while the Vercel Sandbox firewall injects credentials at the network boundary so they never enter the sandbox. Rogo, an AI platform for institutional finance, is building an analyst agent on Managed Agents and Vercel Sandbox to handle their proprietary data securely.

MCP tunnels: Connect to services within your private network

MCP tunnels connect Claude Managed Agents to Model Context Protocol (MCP) servers inside your private network without exposing them to the public internet. Internal databases, private APIs, knowledge bases, and ticketing systems become tools your agents can call. A lightweight gateway you deploy makes a single outbound connection, no inbound firewall rules, no public endpoints, and traffic encrypted end to end.

MCP tunnels is supported in Managed Agents and the Messages API. MCP tunnels is managed from workspace settings within the Claude Console by organization admins.

Getting started

Both self-hosted sandboxes and MCP tunnels work within the same core primitives supported by Managed Agents. Self-hosted sandboxes is available in public beta and MCP tunnels in research preview. To get started with MCP tunnels, request access.

Explore our docs to learn more, follow our cookbooks to set up your sandbox provider, or deploy your first agent in the Claude Console.

Transform how your organization operates with Claude

Get the developer newsletter

Product updates, how-tos, community spotlights, and more. Delivered monthly to your inbox.

Please provide your email address if you'd like to receive our monthly developer newsletter. You can unsubscribe at any time.