Claude Marketplace: one place to discover plugins, agents, and services from our partners

Find the tools and services to do more with Claude, or list what you've built to grow alongside Claude customers.

  • Product Claude Platform
  • Date September 23, 2026
  • Reading time 3 min
  • Share

Starting today, the Claude Marketplace brings plugins and connectors, agents and products, and service partners into one place. For customers, it provides a single destination to find the right tools and services. For builders and partners, it offers an easier way to reach teams using Claude.

For customers: discover tools and services to help you do more with Claude

The Claude Marketplace is where teams find what they need to expand how they use Claude. You can:

  • Add connectors and plugins. Choose from more than 2,000 available today, including Atlassian, Google, Microsoft, Notion, Salesforce, and more.
  • Buy agents and products. Use a portion of your committed Anthropic spend on Claude-powered software from companies like CrowdStrike, Cursor, Harvey, Legora, Lovable, and Snowflake.
  • Scale with service partners. Connect with a consulting partner or system integrator from the Claude Partner Network, such as Accenture, Boston Consulting Group, or Deloitte, to build your AI strategy and roll Claude out across your organization.

For builders and partners: get discovered by teams using Claude

Companies that build tools, products, or services for Claude customers can be listed in the Claude Marketplace. Pick the path that fits what you offer:

  • Building for teams that use Claude? Create a connector or plugin using the Model Context Protocol (MCP) and Agent Skills, the open standards pioneered by Anthropic.
  • Selling a Claude-powered agent or product? Apply to list it on the marketplace. Teams can then use a portion of their committed Anthropic spend to buy it.
  • Offering consulting or systems integration? Join the Claude Partner Network to appear in the marketplace, where Claude customers can find and connect with you.

Customer spotlight

Using Claude Marketplace, CodeRabbit put part of its Anthropic commitment toward Vercel, where its coding agents run, and Power Digital and ThoughtSpot did the same with Snowflake, where their data lives. Read how they did it here.
‍

Getting started

Claude Marketplace is live today. Explore the tools, agents, and services that can help your teams do more with Claude. For partners, see the ways to join the marketplace and grow alongside Claude customers.

Transform how your organization operates with Claude

Get the developer newsletter

Product updates, how-tos, community spotlights, and more. Delivered monthly to your inbox.

Please provide your email address if you'd like to receive our monthly developer newsletter. By submitting, you acknowledge the Anthropic Privacy Policy(opens in new tab) and can unsubscribe at any time.