Introducing Claude Meetings

Add Claude to your video call and get the work started while you talk

  • Date November 12, 2026
  • Reading time 5 min
  • Share

Claude can now join your video calls as a visible participant, follow the conversation and start on work during the meeting. Claude Meetings is now in beta.

Your team can ask Claude questions during the meeting, out loud or in chat. By default, Claude answers in writing, and it can use your connected tools with your permission.

screenshot off a meeting with Claude as a participant

Claude also works with you live to build docs, whiteboards (opens in new tab), or other artifacts, while teammates on the invite refine them. Claude writes the notes and action items, so no one on the call has to.

Claude Meetings is starting to roll out in beta on Team and Enterprise plans. Support for other video conferencing platforms is coming soon.

What it looks like

Say your team is planning a customer event, and Claude is on the call. You say, “Claude, start a doc for this plan.” Claude writes up what the team has said so far, and teammates on the invite can edit the plan while you keep talking.

When you start discussing the budget, someone asks Claude what last year’s event cost. Claude asks for their approval to look it up, posts it in the meeting chat, and compares it to the current plan. When you start discussing timelines, someone asks Claude to put it on a whiteboard, and the team works on the schedule alongside the doc.

Screenshot showing a meeting with customer plan

Before the meeting ends, someone asks Claude to share a recap with the team. After the call, any notes, action items, plan, and whiteboard are on the meeting’s page in claude.ai (opens in new tab).

Screenshot showing a meetings document in progress

Later, you can go back to meetings you were part of and ask Claude about them, or add Claude to the next one from your calendar in claude.ai.

We’re working with partners like Gong, Attention, Granola, Fireflies.ai, Otter, and Plaud, so you’ll soon be able to send a meeting’s transcript to the tools your team already uses.

Security and privacy

Claude adds a separate page for each meeting in claude.ai (opens in new tab) with the notes, transcript, and anything it built. People from your organization on the invite can see it and edit what Claude made, and it can be shared with others in your organization from the page.

On Team plans, Claude can join calls with outside guests by default, and an admin can turn this off. On Enterprise plans, Claude stays out of those calls, and leaves if someone from outside joins partway through, until an admin allows it. On those calls, Claude posts its notice in the call’s chat but doesn’t reply there, and what guests say is included in the notes and transcript.

Claude uses each person’s connected tools with that person’s permission. It asks the first time, and a yes applies going forward. For now, when someone asks out loud, Claude asks each time to confirm who’s speaking. An answer posted in the call’s chat is visible to everyone on the call.

When Claude joins, it appears as a participant and posts a notice in the call’s chat. It saves a transcript, summary, and screen descriptions, not audio.

Before you add Claude or turn on auto-join, make sure everyone on your calls is OK with being transcribed.

Getting started

Claude joins when someone adds it or has auto-join on. Support is currently available for Google Meet, with other platforms coming soon. On Team plans, inviting Claude to your meetings is available by default, and an admin can turn it off. On Enterprise plans, an admin turns it on for all or part of the organization. While it’s in beta, it isn’t available to some organizations, including those with zero data retention (ZDR), HIPAA-ready configuration, or customer-managed encryption keys (CMEK).

During the beta, Claude’s notes and transcripts are free on Team and Enterprise plans. So are its answers in your calls, unless an answer uses one of your connected tools, which counts toward your plan’s usage. The docs, whiteboards, (opens in new tab) and other artifacts Claude makes in a call are free through February 10, 2027.

Setup steps are in the Help Center.

Transform how your organization operates with Claude

Get the developer newsletter

Product updates, how-tos, community spotlights, and more. Delivered monthly to your inbox.

Please provide your email address if you'd like to receive our monthly developer newsletter. By submitting, you acknowledge the Anthropic Privacy Policy(opens in new tab) and can unsubscribe at any time.