Choosing a Claude model and effort level in Claude Code

  • Product Claude Code
  • Author Lydia Hallie
  • Date July 7, 2026
  • Reading time 3 min
  • Share

Key takeaways:

  • Claude model selection chooses the set of fixed weights, or the overall capability range of the model. While models can be provided context or steered, the model’s overall knowledge base and capabilities are set.
  • Effort means more than "thinking time.” It controls how much work Claude does on your request overall including the number of files read, tools used, and how many steps it takes before it checks back in with you.
  • Choose smaller models for more routine tasks and larger models for more complex or ambiguous tasks. Start with default effort levels for each model and tune as a general preference based on the type of work you do rather than task-by-task.
  • If Claude has all the pertinent context, clearly tried, and still got it wrong, that's a signal to pick a more capable model. If Claude got it wrong by skipping a file, not running the tests, or bailing on a refactor partway through, pick a higher effort level.

Claude Code effort level and model selection

Claude Code gives you two settings that appear to "make the answer better": the model setting and the effort level. You may expect that larger models like Claude Fable 5 provide a smarter output than Claude Sonnet, and a higher effort level means Claude thinks longer before it answers.

The first assumption is accurate. Our largest models are more capable, according to industry-standard benchmarks.

But effort means more than just "thinking time." Effort level controls how much work Claude does on your request overall. This does include how long the model thinks, but also:

  • How many files it reads;
  • How much it verifies; and
  • How far it pushes through a multi-step task before checking in with you.

At a higher effort, Claude will take more of those actions (for example, read files, run tests, and double-check) before it comes back to you. At lower effort, it would rather ask you for more context than spend tokens figuring something out on its own.

How model selection works

When you press enter, Claude Code assembles your message together with the system prompt, tool definitions, your CLAUDE.md, the conversation history, and any files in context. All of this is sent as one request to the API.

Everything Claude Code has gets packed into one API request. On the server, the text is tokenized before it ever reaches the model.

The model never sees that as plain text, though. The first thing that happens on the server is tokenization; the text is split into pieces, and each piece is mapped to an integer from a fixed vocabulary the model was trained with. const might map to 1978, await might map to 4293. From here on, your prompt is an array of integers.

The tokenizer splits your text into pieces and maps each piece to an integer in a fixed vocabulary. Each chunk in the top row becomes its token ID (bottom row); IDs shown are illustrative.

The model's job is to take that array and predict which token comes next. It does this by computing a probability for every token in its vocabulary and picking from the top. After const x = await, a well-trained model puts high probability on fetch (very likely) and near-zero on banana (not likely at all).

The model’s prediction is a probability for every token in its vocabulary. The gap between the top guess and an unrelated one is enormous.

What turns your input tokens into those probabilities is the weights (also called parameters). These are billions of numbers organized into large matrices. To predict one token, the model runs your input through those matrices, a long chain of matrix multiplications, and reads the probabilities at the end. The weights are where everything the model "knows" lives.

The weights of each model are set during training, and by the time you're sending requests they're read-only. Nothing in your prompt, your CLAUDE.md, or your context changes them. (If you've run into the word inference, that's all it means: using the model after training is done, with the weights fixed.)

Your prompt goes in, probabilities come out. The weights in the middle don’t change.

Everything Claude knows about TypeScript, popular frameworks, idiomatic Go, or any other general programming knowledge, was encoded into those weights at training time.

Your prompt and context can still steer the prediction (putting your real code in front of Claude is steering, and it works really well), but they don't add anything to the weights themselves.

If a library didn't exist when the model was trained, it isn't in the weights. You can put the docs in context and Claude will use them, but that's steering, not teaching. Claude’s response will only be influenced for that request; the underlying model hasn’t retained the information.

So when Claude confidently calls an API that doesn't exist (a hallucination), that's the weights producing a token sequence that looks plausible from training patterns, not a failed lookup.

So what does changing the model actually do? It swaps which set of frozen weights handles your request.

The model doesn't generate a whole answer at once. It predicts one token, appends it to the sequence, and runs the whole computation again to get the next one. A 200-token response is 200 separate passes through the weights. This loop is where most of your wait time and your output cost come from.

The sequence grows by exactly one token per step. The model re-reads the whole array each time to predict what comes next.

So the model setting decides which weights handle your request, and it also decides what each output token costs.

What it doesn't decide is how many tokens get generated. That number can vary a lot for the same prompt, depending on how much work Claude decides to do.

This is what effort level controls: how much work Claude decides to do for each turn.

How Claude Code effort level works

When Claude Code is working on a task, the tokens it generates fall into a few categories:

  • Thinking: the reasoning you see streaming before and between actions.
  • Tool calls: structured blocks naming a tool like Read or Edit and its arguments, which Claude Code then parses and executes.
  • Text to you: the plan, progress updates, the summary at the end.

These are all ordinary output tokens from the same loop, billed at the same rate. For example, thinking tokens are generated exactly like the other output tokens and stay in context for the rest of that turn.

When Claude moves on to writing code, its earlier reasoning is part of the input just like a file it’s read.

All of Claude’s output is tokens. Thinking, tool calls, and text to you are all generated from the same loop.

How does effort change any of this? The effort level is sent to the model as part of the request, right alongside your prompt. The model was trained to understand how to behave at each effort level and that learned behavior is baked into the frozen weights.

When your request arrives, effort level is one more input the model responds to, the same way it responds to your prompt text. This sets Claude’s behavior for how thorough and certain it needs to be before it considers the task done.

This is considered on every turn and results in more tokens to produce higher confidence answers.

Same prompt, two effort levels. The high effort path generates roughly 7x more tokens to reach a higher confidence answer.

At higher effort levels, Claude often starts with creating a plan and the level of effort influences the depth and breadth of that plan. However, the plan is not frozen in place. As Claude receives results from its actions, it updates the progress that has been made and how certain it is of the accumulated result.

So when step 1 of a three-hypothesis debugging plan finds the bug, "investigate hypotheses 2 and 3" may no longer be necessary actions. Claude will typically say this explicitly, "the first check found it, so the remaining checks aren't needed" and skip ahead. You see this happen in Claude Code when task lists get revised mid-run.

Claude will be more predisposed to double-checking additional hypotheses or verifying correctness at higher effort levels, but it generally won’t artificially inflate usage for simple tasks at higher effort levels. In fact, our team pays close attention to “overthinking” during model training as it degrades effectiveness.

Picking an effort level

Our guidance is that for most tasks you should use the model’s default effort level. The default is the level where Claude will scale its token usage according to what most people would want to spend on a task.

Think of effort as a manual override to scale how hard and long Claude works. Choose it deliberately when you have a strong preference for thoroughness or speed based on your domain or the type of work you do. Consider this more as a general preference than a task-by-task decision.

Some practical insight that may help guide you following the launch of Claude Opus 4.8: in our testing we found when you use the default effort setting for Opus 4.8, it will produce better results for about the same number of tokens when compared to using the default effort setting of Opus 4.7 for the same task.

What to change when Claude gets it wrong

When Claude gets something wrong, your first instinct shouldn’t be to adjust a knob, but to examine the context you have provided. Is your prompt too vague? Is Claude connected to the right tools? Equipped with the right skills?

If you're increasing effort on a task that shouldn't need it, the fix is often upstream, in your context, your CLAUDE.md, or how the task is scoped.

But assuming you have provided clear context and Claude still gets something wrong, the question to ask yourself is: did it not try hard enough, or did it not know enough?

Two questions, one fallback. Use the heuristic to pick a starting point, not a hard rule.

Model: The problem was too hard

Pick a larger model when the problem is genuinely hard. For example, problems like subtle bugs, unfamiliar domains, or architecture decisions. A larger model is helpful for situations where the smaller model is confidently wrong no matter how much context you give it.

Larger models are also better at handling ambiguity, whereas specific instructions directing execution are a better recipe for success on the smaller models.

Pick a smaller model when the work is routine. For example, edits you can describe precisely, mechanical changes, or questions about code that's already in context. There's no reason to pay for capability the task doesn't need.

If Claude has all the pertinent context and clearly tried and still got it wrong, that's a signal to pick a larger model. If you're on the larger model and the work has been routine for a while, dropping down will increase speed and typically reduce cost without impacting the quality of the output.

Effort: Claude didn’t try hard enough

Pick a higher effort level if Claude got it wrong by skipping a file, not running the tests, or not double-checking its work. This is most relevant if you selected an effort level below the model’s default.

Fable vs. Opus vs. Sonnet: The specialist, the expert, and the generalist

One way I like to think about how the two settings relate: Fable is a specialist who's seen problems almost no one else has, Opus is the expert, and Sonnet is a really good generalist. The effort level decides how much time any of them spends on your task.

Opus at low effort is like getting five minutes with an expert who has deep experience with problems like yours. They bring knowledge that isn't anywhere in your codebase: patterns they've seen before, gotchas they know to check for, the kind of thing you only get from having solved a lot of similar problems. But just giving them five minutes means a quick read of your code, not a careful one.

Sonnet at high effort is like giving a really good generalist the whole afternoon. They'll read everything, run things, double-check their work, and end up understanding your specific code thoroughly. What they bring less of is that "I've seen exactly this before" recognition.

Fable, even at low effort, is that specialist glancing at the problem everyone else is stuck on and still spotting the thing no one else would. That recognition is what you're paying the most for, so it's worth saving for the tasks that genuinely need it.

None of these is universally better. The model setting is roughly how capable; the effort setting is roughly how thorough. Most real tasks need some of both.

Effort, model, and token consumption

So how do model selection, effort, and token consumption all interact? It depends on the task.

On routine work at the same effort level, both models generally will get it right. The larger model consumes more tokens with extra verification steps at a higher per-token price. That's why dropping to the smaller model for routine stretches saves real money at no quality cost.

Curves are for illustration purposes only, shown for a single task simple enough to be accomplished quickly by both models. They do not represent real benchmark data.

On harder, multi-step work, the equation is different. The smaller model has to grind toward the limit of its ability, burning iterations, while the larger model reaches the same quality bar in fewer steps.

You're paying more per token for the larger model, but on tasks that genuinely stretch the smaller one, the total cost per task can come out lower. Also, more importantly, the larger model can accomplish tasks the smaller one cannot even at the highest effort settings.

This is most pronounced with Fable. On long, multi-step work it pulls furthest ahead. In our testing, it finished jobs Opus and Sonnet can't reach at any effort level. It also costs the most per token, which is the other reason to save it for the work that needs it.

Curves are for illustration purposes only, shown for a single task hard enough to stretch both models. They do not represent real benchmark data.

The key point in the graphs above is that effort level picks how far Claude is willing to travel along the curve, but again, that doesn’t mean Claude will need to travel that far to complete the task.

Another nuance to this: effort shapes token consumption but doesn't limit it. The only hard cap in the system is max_tokens, which truncates a response mid-stream when hit. It’s a blunt instrument, mostly relevant to API developers. Softer controls, like task budgets or asking Claude to keep it brief in your prompt, are more helpful tools. They serve as guidance the model is trained to follow-it will look to conclude its tasks if it gets near the limit–rather than a wall it runs into.

Start with the defaults, then reach for the dials

Most of the time, you shouldn't be thinking about either setting. When a result misses the mark, ask, “did Claude not know enough or did it not try hard enough?” and adjust as needed.

For the full set of techniques to increase efficiency specifically, see maximizing the value of your Claude Code sessions.

This article was written by Lydia Hallie, member of technical staff on the Claude Code team.

Transform how your organization operates with Claude

Get the developer newsletter

Product updates, how-tos, community spotlights, and more. Delivered monthly to your inbox.

Please provide your email address if you'd like to receive our monthly developer newsletter. You can unsubscribe at any time.