Claude models explained: choosing the best model for your use case

  • ProductClaude Code, Claude Cowork, Claude Design, Claude Enterprise, Claude Platform
  • AuthorMichael Segner
  • DateJuly 24, 2026
  • Reading time8 min
  • Share

Our advice: start smart

One of the most frequent questions we hear is “what model should I choose for this workload?” As we have released more model classes and versions, the answer has become more nuanced.

This article covers those details including a description of each model class, the top questions to ask when selecting a model, and other best practices.

But to put aside the nuance for a moment, our default recommendation is to start with the most intelligent generally available model and use effort level to dial in performance and cost.

Cost-per-task is often lower for more intelligent models, especially at lower effort levels, even if the price-per-token is higher. This is because more capable models often take fewer turns and less thinking time to get most tasks right. Starting with a smaller model can also make it harder to distinguish between model failures and setup failures.

Of course, as use cases arise that are more latency or cost-sensitive, you can test lower tier models until you find your ideal fit.

Some organizations may also choose to start with the most cost effective model and move up classes until the quality bar is met. We include both directional approaches in our documentation on model selection.

The Claude model family

The Claude model family is Anthropic's lineup of AI models — Fable, Opus, Sonnet, and Haiku — each balancing intelligence, speed, and cost differently. Choosing well means matching the model to the job.

Mythos / Fable

Mythos is Anthropic’s most capable model class, with frontier capabilities across domains. This model class is especially capable at coding, long-running agent tasks, and solving problems AI has not reliably handled before.

The Mythos class ships in two packages of the same underlying model. Claude Mythos is for trusted organizations handling dual-use cybersecurity and biology work while Claude Fable is packaged with additional safeguards that make the model safe for use by the general public. Both require limited data retention so they can be used safely.

Opus

Opus is our powerful model class for reasoning-intensive enterprise tasks. Opus models consistently rank among leading models on key industry benchmarks such as GDPval-AA for knowledge work and Terminal-Bench 2.1 for agentic coding.

The choice between Opus and Fable may not seem clear on the surface, as both excel at coding, long-running agents, and knowledge work. In real-world situations, larger models such as Fable tend to have more wisdom, creativity, and writing skills despite having similar benchmark scores to models such as Opus.

The general rule of thumb is if your evals or internal testing show Opus struggling on some tasks, then Fable is the answer. If Opus already clears the quality bar, then its speed and price profile may make it the better choice.

Sonnet

Sonnet is our versatile model class for everyday tasks. Sonnet provides a balance of performance, cost, and speed for the widest set of general purpose use cases, including high-volume sub-agents in multi-agent orchestration setups.

Haiku

Haiku is our lowest cost and fastest model class. Haiku models are designed for high-frequency workloads where latency and cost matter.

How to choose which Claude model is best for your workload

Our model classes don’t specialize in one type of work. We don’t recommend one model class for finance and another for science. Every Claude model is trained to excel in areas like coding, agentic tasks, and knowledge work.

The main difference across model classes is in how hard a problem they can reliably carry, and what that capability costs in price and speed. When choosing a model, ask:

How hard is this task? If it typically takes a lot of time, involves multiple steps, or is previously unsolved then a more capable model class is appropriate.

What are the latency needs? If the model is involved in high-frequency customer facing workloads, then Sonnet is often the best choice.

What are the access constraints? Mythos is only available to organizations under Project Glasswing. Not all organizations make all model classes available to all roles.

What are the unit economics? Higher volumes of production may be more appropriate for lower classes of models, particularly if evaluations show those tasks are completed satisfactorily. Models are priced differently per token and will have different price-per-task costs based on their capabilities and effort level.

Effort level also impacts the balance of quality, speed, and cost. Higher-class models at higher efforts offer the best possible performance, and higher-class models at lower efforts can sometimes be more efficient than smaller models.

Curves are illustrative and not plotted from benchmark data.
Curves are illustrative and not plotted from benchmark data.

To learn more read Choosing a Claude model and effort level in Claude Code.

Combining models’ strengths with the advisor strategy

The advisor strategy allows faster, lower-cost worker models to call more intelligent models to check their plan and evaluate their work, leading to improved performance.

This method, where the executor model is coached only when needed, improves performance by a substantial amount. For example, on SWE-bench Pro Sonnet 5 with a Fable 5 advisor is within 10% of Fable 5’s score at 63% of the price of using Fable 5 for the whole task.

How evals and benchmarks help with model choice

Two common ways to see if model capabilities are sufficient for your needs are to use standard benchmarks and custom evaluations.

Benchmarks are a set of pre-determined tasks or scenarios, often for a specific domain, with known solutions. These can be helpful directional guides for evaluating capabilities across model classes and providers. The challenge arises when evaluating powerful models, such as Opus and Fable, which can solve almost all of the questions on the test (often referred to as saturation).

In these cases, we recommend organizations use the models on real workloads or test them with their own evaluations to make a decision on which model is the right choice. Typically, evaluations are a curated set of problems drawn from production — including difficult tasks where your current tools fall short, with success criteria your team defines.

This is where the capability and creativity of frontier models start to separate from the pack and from one another. We’ve written extensively on the best practices for developing custom agent evaluations.

Making the smart choice

There is no one-size-fits-all approach to AI model selection, which is why we make multiple model classes available. Ultimately, the best way to select a model is to understand the basics of each model class and understand your use case in-depth. That means building, maintaining, and deploying strong evaluations.

Transform how your organization operates with Claude

Get the developer newsletter

Product updates, how-tos, community spotlights, and more. Delivered monthly to your inbox.

Please provide your email address if you'd like to receive our monthly developer newsletter. You can unsubscribe at any time.