The full Claude Platform, available on Google Cloud

Use Claude Models on Google Cloud (Anthropic managed) to access Claude Platform features with Google Cloud authentication, billing, and commitment retirement.

  • Product Claude Platform
  • Date October 22, 2026
  • Reading time 2 min
  • Share

Claude Models on Google Cloud (Anthropic managed) is now generally available, giving Google Cloud customers the full set of Claude Platform features, with Google Cloud IAM credentials, billing, and commitment retirement. Claude also remains available via the Google managed offering, where Google is the data processor.

Access the complete Claude Platform on Google Cloud

With the Anthropic managed offering, Google Cloud customers now receive the full set of Claude API features, with new features and betas shipping the same day they go live on the native Claude Platform.

The Anthropic managed offering works with existing Google Cloud IAM credentials, so teams can stay within the tools and permissions they already manage. Billing is through a single Google Cloud invoice and Claude usage draws down your existing Google Cloud commitment.

Claude Models on Google Cloud (Anthropic managed) is currently available with US and Global endpoints.

What’s included

Google Cloud customers using the Anthropic managed offering get the full set of Claude Platform features, so they can:

Build and deploy agents with:

Connect to systems and knowledge with:

Manage cost and performance with:

Fast Mode on Claude Opus 5.5 is also generally available for customers using Claude Models on Google Cloud (Anthropic managed). Fast mode prioritizes speed, offering up to 2.5x faster output token generation, for rapid iteration, live debugging, and interactive agents where output speed results in a better user experience. Input and output tokens are $8 and $40 per million.

See the full list of features available on Claude Models on Google Cloud in our documentation (opens in new tab).

Customers using the Anthropic managed offering also get access to the Claude Console, Anthropic’s development environment for observing and managing agents with Claude. The Console includes tools to write prompts and configure agents, run them on hosted environments, monitor usage and costs, and manage access and security per workspace.

Claude Fable 5.1, Opus 5.5, Sonnet 5.5, and Haiku 5.5 are available, with new models shipping on the Anthropic managed offering as they launch.

Two paths to build with Claude

There are two ways to build with Claude on Google Cloud.

Claude Models on Google Cloud (Anthropic managed) is built for customers who want day zero access to all beta and generally available Claude Platform features. It’s best for customers who want full Claude Platform feature parity, accessed through Google Cloud. Anthropic operates the service and acts as the data processor.

Claude Models on Google Cloud (Google managed) remains the best choice for customers who need Google Cloud as the data processor, have strict regional data residency requirements, or want native Google Cloud integrations like Model Armor or Agent Engine.

Get started

The Anthropic managed offering is generally available today. To get started, open Claude Models on Google Cloud (Anthropic managed) (opens in new tab) or explore the documentation (opens in new tab).

If you have an existing discount, please contact your Anthropic or Google Cloud account executive before getting started with the Anthropic managed offering, to ensure your discounts are applied correctly. Discounts cannot be applied retroactively to usage.

Transform how your organization operates with Claude

Get the developer newsletter

Product updates, how-tos, community spotlights, and more. Delivered monthly to your inbox.

Please provide your email address if you'd like to receive our monthly developer newsletter. You can unsubscribe at any time.