Verified U.S. public sector cyber defenders can now find and fix hidden vulnerabilities with Claude Mythos in AWS GovCloud

Verified U.S. public sector security teams can now use Claude Mythos 5.2, Opus 5.5, and Sonnet 5.5 for cyber defense, available in AWS GovCloud (US).

  • ProductClaude Platform
  • DateNovember 30, 2026
  • Reading time5 min
  • Share

Verified U.S. public sector security teams can now use Claude Mythos 5.2, Opus 5.5, and Sonnet 5.5 for cyber defense through Amazon Bedrock in AWS GovCloud (US).

This is the first time Claude Mythos, Anthropic’s most advanced cybersecurity model, is available in AWS GovCloud (US). It’s also the first region where approved customers can use Mythos with workloads subject to ITAR.

Account owners and admins can apply to give their security teams access through Anthropic’s Cyber Verification Program.

Finding hidden vulnerabilities beneath the surface

Agencies must protect the services they provide from being disrupted by cyber attacks. This includes critical services that support benefit payments, emergency response, and public health.

When code is checked one service at a time, serious vulnerabilities can remain hidden. This includes vulnerabilities stemming from how systems connect and work together. Several weaknesses that look minor on their own can be linked into an exploit chain that allows attackers to access sensitive information, gain control of systems, or disrupt key services.

Claude helps teams know where they are vulnerable and what to fix first. Mythos 5.2 catches more vulnerabilities than our previous models, and is better at reproducing and fixing them.

“Government security teams have told us they want frontier AI for cyber defense without giving up the controls their missions require. With Claude Mythos 5.2 in AWS GovCloud (US), verified defenders can find and fix vulnerabilities faster, on infrastructure built for ITAR workloads and operated by U.S. citizens,” said Alex Martinez, Director of Global Government Solutions Architecture at AWS.

What cyber defenders have found with Mythos models

A subset of organizations in our earlier limited-access program reported they uncovered at least 129,000 verified software vulnerabilities between April and July 2026.

Booz Allen took part in the program. Using Claude Mythos Preview, one analyst reviewed eight production systems across 138 repositories in twelve days. Booz Allen says a review at that scale would otherwise have taken several months with a larger team.

“To ensure U.S. advantage against adversaries, it’s critical that the government can use cyber models to proactively harden against rapidly evolving threats,” said Brad Medairy, president of national cybersecurity at Booz Allen. “Our research shows that vulnerability discovery remains a clear U.S. advantage over other global models — an important differentiator to maintain.”

Increasing validation and remediation capacity

Mythos can find vulnerabilities and draft fixes, but it takes people who know their systems to verify those findings, decide what matters most, and approve each fix.

As the volume of findings grows, so does that work. Validation is the new bottleneck. IT leaders should plan to increase validation and remediation capacity as they speed up discovery.

Cyber Verification Program now available in AWS GovCloud (US)

To keep advanced capabilities in the hands of defenders, access to Mythos 5.2 in AWS GovCloud (US) is limited to verified organizations through the Cyber Verification Program (“CVP”) and additional eligibility requirements. Not every applicant will qualify.

CVP also covers Claude Opus 5.5 and Sonnet 5.5. These models are already generally available in AWS GovCloud (US), and CVP verification adjusts their cyber safeguards so defenders can do more security work.

Claude Mythos 5.2 is available to verified organizations through Amazon Bedrock in AWS GovCloud (US).

Learn more about Anthropic’s solutions for government or read the AWS announcement.

Transform how your organization operates with Claude

Get the developer newsletter

Product updates, how-tos, community spotlights, and more. Delivered monthly to your inbox.

Please provide your email address if you'd like to receive our monthly developer newsletter. You can unsubscribe at any time.