Claude is now available in Microsoft 365 Copilot

  • ProductClaude apps
  • DateSeptember 24, 2025
  • Reading time4 min
  • Share

Today, Microsoft announced that Claude models are now available in Microsoft 365 Copilot, bringing Claude to millions of enterprise users through Microsoft's productivity platform.

Starting with Microsoft's Researcher agent and Copilot Studio, enterprise customers can now choose Claude Sonnet 4 and Opus 4.1 alongside existing model options, giving organizations greater flexibility to select the right AI for their specific business needs.

The addition of Claude Sonnet 4 and Claude Opus 4.1 help Microsoft bring the best AI innovation from across the industry to Microsoft 365 Copilot, tuned for work and tailored to your business needs.

How Anthropic models now show up in Microsoft 365 Copilot:

  • Researcher agent: Microsoft’s reasoning agent can now be powered by Claude Opus 4.1. Whether you’re building a detailed go-to-market strategy, analyzing emerging product trends, or creating a comprehensive quarterly report, you can now select your preferred model to power in-depth work. Researcher helps you tackle complex, multistep research—reasoning over not only the web and trusted third-party data, but all of your work content across your emails, chats, meetings, files, and more to deliver highly-skilled expertise on demand—and now you have model choice.
  • Copilot Studio: Claude Sonnet 4 and Claude Opus 4.1 models are now available as model options in Copilot Studio, enabling you to easily create and customize enterprise-grade agents. With this launch, you can build, orchestrate, and manage agents powered by Anthropic models for deep reasoning, workflow automation, and flexible agentic tasks. With multiagent systems and prompt tools in Copilot Studio, you can choose Claude for specialized tasks as you see fit.

Once you opt-in, you’ll be able to choose Claude in Researcher with ease.

Claude in Researcher allows organizations to select the right AI for their specific business needs.
Claude Opus 4.1 is now available in Microsoft's Researcher agent, allowing teams to tackle complex, multi-step research powered by Anthropic's industry-leading AI.

Getting started

Claude in Researcher is rolling out today via Microsoft’s Frontier Program to Microsoft 365 Copilot licensed customers who opt in. To build agents, users can also opt in to try Claude in Copilot Studio through the Frontier Program. Anthropic models are hosted outside Microsoft-managed environments and subject to Anthropic’s Terms and Conditions. To get started, an organization’s admin can enable access to Anthropic models in the Microsoft 365 admin center. Learn more here.

Stay tuned for additional Claude experiences within the Microsoft 365 ecosystem, and learn more about Claude's enterprise capabilities and our commitment to safe, trusted AI at anthropic.com/enterprise. Additional details are available in Microsoft’s launch blog.

Transform how your organization operates with Claude

Get the developer newsletter

Product updates, how-tos, community spotlights, and more. Delivered monthly to your inbox.

Please provide your email address if you'd like to receive our monthly developer newsletter. You can unsubscribe at any time.