Claude now works with Google Docs, Sheets, and Slides

Teams that run on Google Workspace can now bring Claude into their files or work on their files directly from Claude, with our new add-on and Google Docs, Sheets, and Slides connectors (in beta).

  • Product Claude Enterprise
  • Date October 6, 2026
  • Reading time 5 min
  • Share

Claude for Google Workspace™ is now in public beta on all paid Claude plans. It adds Claude to Google Docs, Sheets, and Slides, so that you can work with Claude directly in your open files. Additionally, we are releasing new Google Docs, Sheets, and Slides connectors (beta) that Claude uses to create and edit Google files directly from Claude.

Claude works where you work

With the add-on, Claude opens in a sidebar next to your file, so you don’t need to switch between apps or browser tabs when you work. Claude can read the doc, sheet, or deck you have open, see which text, cells, or slides you’ve selected, and make changes directly in the file.

In Docs, for example, Claude can fix a sentence or restyle a heading in place without touching the surrounding formatting. For bigger rewrites, it can propose edits as suggestion cards in the sidebar. Each card highlights the passage it would change, and you can apply or dismiss it. You can ask Claude to tighten the executive summary of a product requirements document and turn the next steps into a table, and Claude will do both directly in the doc.

In Sheets, Claude can write formulas, build pivot tables and native Sheets charts, and add new tabs. For joins or data cleaning, it can pull a range into Python and write the results back into the sheet. You can start from an empty sheet, attach your source files, ask for a Q3 budget vs. actuals report with a tab for each team and a summary chart, and Claude can flag anything that’s over the budget.

In Slides, Claude can build new slides from your deck’s layouts and themes, so they match the rest of the deck. Then it can check its work and flag elements that overlap or run off the slide, or text that’s hard to read.

You decide how much Claude does on its own. In the default “Ask before edits” mode, each change appears as an approval card with a summary and Claude waits for your approval to make the edit. In “Accept all edits” mode, Claude works through the task and applies changes without stopping.

Your connectors, skills, and enterprise controls come with you

When you are signed in with your Claude account, the sidebar has the same models, connectors (opens in new tab), and skills (opens in new tab) you use in Claude. For example, if you ask for a quarterly business review (QBR) deck for your customer, Claude can pull the account history from Salesforce and recent call notes through your Google Drive connector. If you save the QBR format as a skill, your team can build the next deck following the same format and steps.

On Enterprise plans, controls such as the Compliance API, customer-managed encryption keys (CMEK), and OpenTelemetry audit export apply to the add-on too.

Edit Google files from Claude

With the Google Docs, Sheets, and Slides connectors (opens in new tab), also in beta, you can start in Claude and it will create and edit your Google files from the chat. Paste a Google file link or ask for a Google doc, sheet, or deck, and on supported setups it will open in a pane beside your conversation. Starting from Claude makes most sense when you need a new file or your work spans several files. Claude’s access matches your existing Google sharing permissions.

Getting started

Claude for Google Workspace (opens in new tab) is in beta on all paid plans.

Install it from the Google Workspace Marketplace (opens in new tab), then open a file and go to Extensions > Claude > Open Claude. Admins can deploy it to their domain or selected groups from the Google Admin console. The Help Center guide covers setup (opens in new tab).

To edit Google files from Claude, turn on the Google Docs, Sheets, and Slides connectors (opens in new tab). On Team and Enterprise plans, an owner or primary owner needs to enable the connectors first.

Transform how your organization operates with Claude

Get the developer newsletter

Product updates, how-tos, community spotlights, and more. Delivered monthly to your inbox.

Please provide your email address if you'd like to receive our monthly developer newsletter. By submitting, you acknowledge the Anthropic Privacy Policy(opens in new tab) and can unsubscribe at any time.