Claude on Google Cloud’s Vertex AI: FedRAMP High and IL2 Authorized

Claude is now authorized for FedRAMP High and IL2 workloads on Google Cloud's Vertex AI, enabling federal agencies and defense organizations to use our models while meeting strict compliance requirements.

  • ProductClaude Platform
  • DateApril 2, 2025
  • Reading time3 min
  • Share

Today, we're announcing that Claude models are now authorized for FedRAMP High and IL-2 workloads through Google Cloud's Vertex AI platform.

With these authorizations, federal civilian agencies and defense organizations can use Claude while meeting their strict regulatory compliance requirements, helping balance innovation and security.

Expanding government access to Claude

The Federal Risk and Authorization Management Program (FedRAMP) provides a standardized approach to security assessment for federal cloud services. With Vertex AI, Federal agencies can use Claude in environments authorized up to FedRAMP High across healthcare, law enforcement, finance, and emergency services while maintaining compliance requirements for sensitive unclassified data.

Similarly, Defense contractors and agencies can use Claude within environments authorized up to DoD Impact Level 2 (IL2) when working with non-controlled unclassified information, enabling a broader range of defense use cases.

With Claude, federal agencies can now:

  • Build AI applications and workflows while maintaining compliance with stringent security standards
  • Access the complete Claude model family, including Claude 3.7 Sonnet–our most intelligent model to date
  • Support digital transformation initiatives with frontier AI capabilities

Clearing the way for government AI innovation

Claude on Vertex AI offers fully managed and serverless models as APIs, eliminating the need for agencies to provision or manage infrastructure while implementing AI solutions that meet their technical and security needs.

Claude's FedRAMP High and IL2 availability marks significant progress for government customers and lays groundwork toward future IL5 compatibility, which will enable use with more sensitive Department of Defense workloads.

Getting started

Federal agency employees and contractors can access Claude models on Vertex AI through Google Cloud's Assured Workloads. Assured Workloads provides enhanced security and compliance controls designed for government workloads.

To get started with Claude in a FedRAMP High or IL2 environment:

  1. Set up a Google Cloud environment with Assured Workloads configured for FedRAMP High or IL2
  2. Access Claude models through the Vertex AI Model Garden
  3. Begin building with Claude using the Vertex AI API endpoints

Contact our team for expert guidance on integrating Claude into federal client applications while ensuring full compliance with FedRAMP and DoD security requirements.

Transform how your organization operates with Claude

Get the developer newsletter

Product updates, how-tos, community spotlights, and more. Delivered monthly to your inbox.

Please provide your email address if you'd like to receive our monthly developer newsletter. You can unsubscribe at any time.