Coding sessions are longer and use more context. Claude Opus 5.5 is built with that in mind.

Our latest Opus model is priced and trained to optimize costs for how developers code now.

We estimate Claude Opus 5.5 costs about 40% less to run than Opus 5 for typical workloads billed by token. For developers, exactly how those savings stack up matters.

If you pay by the token, you will see the greatest cost difference for longer-running, higher context sessions–the exact type of Claude Code sessions that have become more prevalent in the last six months.

This post will dive into the mechanics of what makes Opus 5.5 cost effective for how developers are coding today (and likely tomorrow).

We've pulled aggregate data on how developers have been using Claude Code from March to September 2026. As model capabilities improve, developers have been deploying agents in increasingly sophisticated ways. The number of prompts per session has been steady, but we found some interesting behaviors:

  • Claude works 3.3x longer on each prompt with more than 40% more model calls per prompt. There are 68% fewer interruptions.
  • Developers are about twice as likely to have a tool server connected or use a skill and a third less likely to paste text into a prompt.
  • Context per request has grown 2.6x. The input to output token ratio moved from 189:1 to 324:1.

All of this points to developers aiming a harder working, better informed Claude toward bigger, more open-ended tasks. For these types of sessions, the economic impact of context engineering is compounded.

Simply put, Claude reads more tokens. You need to make sure all the context you are providing is necessary, and that as much of that context as possible is reading from cache.

What makes Opus 5.5 cost effective for long, context heavy sessions

There are three changes that make long-running, context-heavy sessions more cost effective: changes to pricing, model behavior, and the Claude Code harness. Let’s look at each.

Cache is cheap

For usage billed by the token, we reduced the cost of input and output tokens 20%, and we dropped the price of reading a cached token 60%. The latter reduction is significant because cache reads make up the majority of agentic and coding work costs.

And as we just discussed, context per request has increased roughly 2.6x in six months, which means savings are trending in the right direction. The same price change for those billed by token saves more on today's Claude Code traffic than it would have six months ago, because more of the bill is now re-read context.

As of the publication date, a cached token on Opus 5.5 costs a fifth of what it does compared to competing models while outperforming them.

Claude Code is better at using the cache

This is less specific to Opus 5.5, and more the result of many of the Claude Code features we’ve added in the last six months. Given the coding session trends we just discussed, you would expect a higher rate of cache misses, but the opposite is true. Input that misses the cache decreased by more than 50%.

For example, we made it harder to unintentionally break your cache with smaller papercuts like refreshing a login. We also made it harder to break with larger actions, like adding instructions mid-conversation or loading tools on demand. For newer models like Opus 5.5 and Fable 5.1, you can now change effort levels during your sessions without resetting your cache.

We also made the cache more useful for longer-running and delegated sessions. Developers on API keys and cloud providers can now set a one-hour cache lifetime (which subscribers already had) and forked subagents start from the parent's cache instead of paying for the same context again.

The same task, but with fewer turns

Opus 5.5 can need fewer turns than other models to accomplish the same task. Zeta Labs saw fewer turns and tool calls per task than Opus 5, but at nearly half the cost and twice as many of their hardest tasks completed.

This won't hold for every task. In The cost of a task on Opus 5.5, Addy wrote, "On a well-scoped task, both models finish in about the same number of turns, and the price cut is all you get. The gap should be biggest on open-ended tasks, where a model can spend many turns on the wrong idea. No single number holds for every codebase, so measure it."

In other words, simple, short, and mechanical tasks will take the same amount of turns while longer, harder tasks have more potential for Opus 5.5 to avoid burning tokens on the wrong approach. A reduced turn is even more cost efficient than a cached token.

Also worth noting, especially as Claude works longer unattended or uninterrupted, is that Opus 5.5 generates output more than 30% faster than Opus 5. While this doesn’t increase cache hit rate or use less tokens, it means waiting less on long runs.

Protect your cached reads

As agentic coding has matured, organizations have shifted from asking developers to scale at all costs to asking developers to scale efficiently. Run /usage in Claude Code to see how much of your usage is cached reads. Then protect that number:

  • Pick your model at the start of a session rather than switching midway,
  • Compact before you step away rather than after, and
  • If you're on an API key or cloud provider, set the one-hour cache lifetime for long sessions.

Point Opus 5.5 at the open-ended, context-heavy work where those habits compound, and see What a task costs on Opus 5.5 for the worked numbers.

Transform how your organization operates with Claude

Get the developer newsletter

Product updates, how-tos, community spotlights, and more. Delivered monthly to your inbox.

Please provide your email address if you'd like to receive our monthly developer newsletter. You can unsubscribe at any time.