Audit Claude Platform activity with the Compliance API

The Compliance API gives admins programmatic access to audit logs across their Claude Platform organization.

  • ProductClaude Platform
  • DateMarch 30, 2026
  • Reading time3 min
  • Share

Audit Claude Platform activity with the Compliance API

The Compliance API is now available on the Claude Platform, giving admins programmatic access to audit logs across their organization. Security and compliance teams can track user activity, monitor configuration changes, and integrate Claude usage data into their existing compliance infrastructure.

Audit logging for your organization

Organizations in regulated industries—like financial services, healthcare, legal—need detailed records of who accessed what, when, and what changed. Without programmatic access to this data, compliance teams need to rely on manual exports and periodic reviews, which don't scale.

The Compliance API provides an activity feed that logs security-relevant events across your organization. Admins can fetch activity logs filtered by time range, specific users, or API keys.

The API currently tracks two categories of activity:

  • Admin and system activities: Actions that modify access or configuration of resources, like adding a member to a workspace, creating an API key, updating account settings, or modifying entity access.
  • Resource activities: User-driven actions that create or modify resource data, such as creating a file, downloading a file, or deleting a skill. These cover actions that may affect data or allow resources to access sensitive information, excluding direct interactions with the model.

Together, these cover user login and logout events, account setting updates, workspace changes, and other organizational audit events. The API does not log inference activities, such as user interactions with the model or model activities.

Getting started

Contact your account team to enable the Compliance API for your organization. Once enabled, create an admin API key and use it to query the activity feed endpoint. Note that logging begins once the API is enabled—historical activities prior to that point aren't available.

Organizations that already use the Compliance API for Claude Enterprise can add their Claude API organization to the same parent organization and filter activity across both from a single feed.

Read the documentation on the Anthropic Trust Center to learn more.

Transform how your organization operates with Claude

Get the developer newsletter

Product updates, how-tos, community spotlights, and more. Delivered monthly to your inbox.

Please provide your email address if you'd like to receive our monthly developer newsletter. You can unsubscribe at any time.