Introducing the Claude Platform on AWS

  • Product Claude Platform
  • Date May 11, 2026
  • Reading time 2 min
  • Share

The Claude Platform on AWS is now generally available, offering a new way for AWS customers to access the full set of Claude Platform features with AWS authentication, billing, and commitment retirement. Claude also remains available on Amazon Bedrock, where AWS is the data processor.

Starting today, Claude Platform on AWS customers can deploy agents at scale with Claude Managed Agents and build with tools like code execution, skills, the advisor strategy, and more.

Access the complete Claude Platform via AWS

The Claude Platform on AWS brings the full set of Claude API features to AWS customers for the first time, with all new features and betas shipping the same day they go live on the native Claude API.

Authentication runs through AWS IAM, audit logging through CloudTrail, and billing through a single AWS invoice that fully retires against existing commitments. Customers use their existing AWS credentials and IAM policies, so teams stay within the tools and permissions they already manage.

Claude Platform on AWS will be available in most AWS commercial regions and support global and U.S. inference geographies.

What's included

The Claude Platform on AWS includes native platform features, like:

Claude Platform on AWS customers also get access to the Claude Console, Anthropic's development environment for building and testing with Claude. The Console includes management for agents, skills, environments, vaults, observability tools, and more.

Claude Opus 4.7, Sonnet 4.6, and Haiku 4.5 are available, with new models shipping on the Claude Platform on AWS as they launch.

Choosing the right path for developers

Both the Claude Platform on AWS and Claude on Amazon Bedrock enable AWS customers to build on Claude models. The difference is in who operates the service and which features are available.

The Claude Platform on AWS is a first of its kind offering for Anthropic, giving you all native Claude API features from day one. Anthropic operates the service and data is processed outside the AWS boundary. This is a good option for companies that want the full Claude Platform experience.

Claude on Amazon Bedrock keeps AWS as the data processor and operates within the AWS boundary. This is a good fit for companies that have strict regional data residency requirements or need their data processed exclusively within AWS's infrastructure.

Getting started

The Claude Platform on AWS is available today. To get started, visit the Claude Platform on AWS or explore the documentation.

If you have an existing Bedrock private offer, please contact your Anthropic or AWS account executive before getting started with Claude Platform on AWS to ensure your discounts are applied correctly. Discounts cannot be applied retroactively to usage incurred before a Claude Platform private offer is accepted.

Transform how your organization operates with Claude

Get the developer newsletter

Product updates, how-tos, community spotlights, and more. Delivered monthly to your inbox.

Please provide your email address if you'd like to receive our monthly developer newsletter. You can unsubscribe at any time.