Build and share AI-powered apps with Claude

Build and share AI-powered apps directly in Claude.

‍

  • Product Claude apps
  • Date July 25, 2025
  • Reading time 3 min
  • Share

Update: Now available on Team and Enterprise plans. (July 31, 2025)

Update: Upload PDFs, images, and more into your artifact. (July 17, 2025)

‍

Today, we’re introducing the ability to build, host, and share interactive AI-powered apps directly in the Claude app. Now developers can iterate faster on their AI apps without worrying about the complexity and cost of scaling for a growing audience.

Build and host Claude-powered apps

Here’s what we built: Claude can now create artifacts that interact with Claude through an API— turning these artifacts into AI-powered apps, where the economics actually work for sharing.

When someone uses your Claude-powered app:

  • They authenticate with their existing Claude account
  • Their API usage counts against their subscription, not yours
  • You pay nothing for their usage
  • No one needs to manage API keys

Claude writes real code that orchestrates complex AI functionality. You can see it, modify it, and share it freely.

Community ideas

Early users have already used interactive artifacts to build:

  • AI-powered games with NPCs that remember conversations and adapt to player choices
  • Learning tools that adjust to individual skill levels and provide personalized tutoring
  • Data analysis apps where users upload CSVs and ask follow-up questions in natural language
  • Writing assistants that help with everything from scripts to technical documentation
  • Agent workflows that orchestrate multiple Claude calls for complex tasks

Getting started

Start building in the Claude app by enabling this new interactive capability. Simply describe what you want to create, and Claude will write the code for you.

As you work together, Claude can debug and improve its own code based on your feedback. Once your app is ready, you can share it instantly through a link—no deployment process needed. Claude takes care of the technical details like prompt engineering, error handling, and orchestration logic, allowing you to focus entirely on bringing your idea to life.

What you can do:

  • Use a Claude API within your artifacts
  • Process files and create rich UIs with React
  • See, fork, and customize any artifact

Current limitations:

  • No external API calls (yet)
  • No persistent storage
  • Limited to a text-based completion API

This capability is available in beta to Free, Pro, Max, and Ultra plan users.

Transform how your organization operates with Claude

Get the developer newsletter

Product updates, how-tos, community spotlights, and more. Delivered monthly to your inbox.

Please provide your email address if you'd like to receive our monthly developer newsletter. You can unsubscribe at any time.