Claude projects are now in beta on Team and Enterprise plans

Start one conversation, and Claude runs the work in parallel threads.

  • Date November 30, 2026
  • Reading time 5 min
  • Share

We're bringing the redesigned projects experience (opens in new tab) to Team and Enterprise plans. Each project gives you one conversation for work that would otherwise take several chats, from research and documents to code.

Send Claude every ask and fix as it comes to you, and it sorts each one into its own thread (opens in new tab) and runs them in parallel. New work builds on what the project already knows, so decisions you've made carry forward. You see what's finished and what needs you in one place.

Claude projects work on the web and in the desktop and mobile apps, so you can steer any thread from your computer or phone.

Claude replies to one launch ask by starting three threads in a project

What changes for Team and Enterprise members

Until now, projects were folders that grouped your chats with files and instructions, and you started each chat yourself. Now each new project has a main chat, called the coordinator, where you describe the work and Claude helps manage and guide it to completion by creating threads.

You can follow progress in that chat or open any thread to direct the details. Every new thread gets a head start from the project's instructions, and cloud threads also draw on its memory, so they already know what you've decided and keep working after you close your laptop. Each new project opens from both the Chat and Code tabs and isn't shared with other members.

Your existing projects are now called classic projects and keep working as they do today, so members can still create them and see both kinds in one list.

Upgrading a classic project is optional and only the member who created it can do so, though shared projects and some others can't be upgraded, and organizations with custom data retention can't upgrade at launch. An upgrade archives the original, which you can restore later, though work done in the new project doesn't move back to it.

What you can do with a project

A project fits any job you'd otherwise split across several chats. A few ways to use one:

  • Get ready for a launch: ask Claude to prepare for a launch, and it builds the launch page, writes the support FAQ, and drafts the announcement email in separate threads.
  • Find patterns in support tickets: upload a ticket export and ask for the 10 most common integration mistakes, and Claude writes them up in the project so later threads can build on them.
  • Change every repository at once: ask Claude to bring every service up to a new lint config, and it runs a thread for each repository, each with its own pull request.
  • Work through a migration: ask Claude to move an app off a deprecated library, and it splits the work into threads that follow the project's instructions, while new bugs go into the same conversation.

What admins control

Projects aren't available to some organizations, including those with the HIPAA-ready configuration, zero data retention (Claude Code included), customer-managed encryption keys, some custom data retention settings, or access through a third-party provider, such as Amazon Bedrock.

As the Project coordinator setting rolls out, Owners can turn on projects in Organization settings > Projects (opens in new tab).

A project uses plan limits faster than a single chat does. Use is billed by where the project was created (as Cowork from the Chat tab or as Claude Code from the Code tab), and prices don't change on either plan. On Enterprise, project tags (in beta), like cost codes, can be added to new projects by the member who created them, with some limits, and projects upgraded after November 30 keep their tags.

Getting started

Once an Owner turns projects on (opens in new tab) for your organization, open Projects in the sidebar on the web or in the Claude desktop or mobile app, and select New project. The Projects documentation (opens in new tab) covers setup and limits.

Transform how your organization operates with Claude

Get the developer newsletter

Product updates, how-tos, community spotlights, and more. Delivered monthly to your inbox.

Please provide your email address if you'd like to receive our monthly developer newsletter. By submitting, you acknowledge the Anthropic Privacy Policy(opens in new tab) and can unsubscribe at any time.