Making Claude Science easier to use and share

Researchers can now use Claude Science alongside their other projects and tools in Claude.

  • Product Claude Science
  • Date December 15, 2026
  • Reading time 4 min
  • Share

Claude Science is moving from a standalone app into Claude on web and desktop, and its core features come with it. Search scientific databases, run hours-long analyses and GPU jobs on your own computing clusters, and turn raw data into reproducible figures. Every figure comes with the code that made it, so you can check how you got there.

Moving into Claude also makes Claude Science (opens in new tab) easier to use. On Team and Enterprise plans, you can now share your work so colleagues can pick up where you left off. There’s no separate software to install, and once you’re set up, you can check in on long-running analyses from another computer or the Claude mobile app.

Claude Science has been used across fields such as astrophysics, chemistry, and physics:

  • Astrophysics (opens in new tab): Built the first full-sky ultraviolet map by combining and calibrating surveys that each cover only part of the sky, then predicting the roughly one-third that had never been observed. It took several days, compared with weeks by hand.
  • Chemistry (opens in new tab): Processed and interpreted raw data files from a routine quality-control sample in under 25 minutes. Its results matched the lab's own processing, with purity measured at 96.4% versus the lab's 96.33%.
  • Physics (opens in new tab): Computed a nine-loop scattering amplitude from a simple prompt, one loop past the previous record. A physicist who helped set that record verified the result.

We’ll keep adding new capabilities built specifically for scientific research. As we shared with app users and admins earlier this month, the standalone Claude Science app will be available until December 16, 2026, on Pro, Max, Ultra, and Team plans, and until January 8, 2027, on Enterprise plans.

How to move existing work

Your Claude Science app work won’t be deleted when access to the app ends. This work is saved on the computer or server where the Claude Science app is installed, not in your Claude account, so Anthropic can’t move it automatically. To move your projects, chats, files, and project memory into Claude, go to claude.ai/move-claude-science (opens in new tab) on the computer where you used the app.

  • Pro, Max, and Ultra plans: You can move your work at any time.
  • Team and Enterprise plans: Your admin may need to allow moving your work first.

If you connected lab machines or clusters, you’ll need to set them up again (opens in new tab).

Availability

Claude Science is in beta and included in paid plans, with no change to pricing.

For life sciences research

Add the life sciences plugins (opens in new tab) to connect Claude to databases like PubMed, UniProt, and GEO. Organizations that do biology research can also apply (opens in new tab) to our Life Sciences Verification Program (opens in new tab), which adjusts the safeguards Claude uses so their teams can do a wider range of work.

Transform how your organization operates with Claude

Get the developer newsletter

Product updates, how-tos, community spotlights, and more. Delivered monthly to your inbox.

Please provide your email address if you'd like to receive our monthly developer newsletter. By submitting, you acknowledge the Anthropic Privacy Policy(opens in new tab) and can unsubscribe at any time.