Claude Security now scans continuously and tracks fixes

Claude Security now keeps up with your repositories as code changes, tracks findings until they’re fixed, learns from the context your team adds, and connects to your tools through an API and MCP. Available in public beta for Claude Enterprise customers.

  • Product Claude Security
  • Date October 21, 2026
  • Reading time 5 min
  • Share

Since Claude Security entered public beta in April, thousands of organizations have used it to find over a million vulnerabilities.

Instead of waiting for someone to start a scan, Claude Security now keeps up with your repositories as your code changes, keeps track of which findings get fixed, and uses what your team tells it about your environment to decide what matters. Claude Security is powered by our full family of models, including Claude Mythos, with no Cyber Verification Program access required.

The latest version of Claude Security is available today in public beta for Claude Enterprise customers. Organizations receive $25,000 in free usage credits each month, for two months. The offer applies to usage through December 31, 2026. You can view full terms in the Help Center.

Continuous monitoring keeps up with your code

A scan captures one moment, and code changes every day. Teams told us they wanted coverage that stays current without anyone having to schedule it.

Create a project, connect your repositories through the Claude GitHub app (including GitHub Enterprise Server) or with an access token from GitLab and other Git providers, and choose the branch and scope for each. Claude runs a deep baseline scan, then scans changes regularly based upon their risk and complexity, so your list of findings stays close to the current state of your code.

A project can hold multiple repositories, so Claude can catch issues that live between services, like a backend that trusts input a client was supposed to validate.

Claude Security UI

Findings are marked fixed when the fix ships

Most fixes happen outside the tool that found the issue. Claude Security checks open findings against the code that changed and marks them fixed when the fix lands, whether your team fixed it in Claude Code or in a separate process. If Claude Security finds the issue again later, the finding reopens automatically.

Claude Security UI

Your team’s knowledge shapes the scan

Every environment has controls a scanner can’t see from the code alone. Teams wanted a way to tell Claude Security about those controls, and to look across services that depend on each other. Now, each project has a knowledge base where you can describe how your code is deployed, which security policies apply, and anything a new security engineer on your team would need to know.

Claude Security UI

Claude Security also generates a threat model from your code that your team can review and edit. Subsequent scans use those threat models to decide what’s worth flagging. Added context also helps Claude Security skip risks your environment already handles.

Severity and exploit paths for every finding

Each finding comes with a severity rating, judged against your project’s threat model, and an explanation of how an attacker could reach the vulnerable code, so teams can fix what’s actually reachable first. Findings can include a diagram of the attack path.

Claude Security UI

Findings reach your tools, with controls for larger rollouts

The new API lets you integrate Claude Security into your existing workflows. You can list and read projects and findings, resolve or reopen findings, and create and manage projects and their repositories. Users can create a personal access token in Claude Security settings, and it can only see and change what the user can. Webhooks can also notify your systems when a new finding lands.

Claude Security is also available as an MCP connector in Claude.ai and Claude Code. An engineer can pull up a finding, ask Claude about it, start the fix, and mark it resolved in the same session.

New role-based access controls let admins decide who can view projects, triage findings, and create projects. Organizations can open Claude Security to more teams that own the code without giving everyone access to create projects.

Getting started

The latest version of Claude Security is available in public beta for Claude Enterprise customers starting today. Admins can enable it in the admin console and set who on their team can access it.

Use the Getting Started Guide to set up your first project, and visit the Help Center for more details.

Organizations receive $25,000 in free usage credits each month, for two months. The offer applies to usage through December 31, 2026. You can view full terms in the Help Center.

Claude Security now keeps up with your repositories as code changes, tracks findings until they’re fixed, learns from the context your team adds, and connects to your tools through an API and MCP. Available in public beta for Claude Enterprise customers.

Transform how your organization operates with Claude

Get the developer newsletter

Product updates, how-tos, community spotlights, and more. Delivered monthly to your inbox.

Please provide your email address if you'd like to receive our monthly developer newsletter. You can unsubscribe at any time.