Claude Security is now in public beta
Claude Security is now in public beta for Claude Enterprise customers. Scan code for vulnerabilities and generate proposed fixes with Opus 4.7, on the Claude Platform, or through technology and services partners building with Claude.
Claude Security is now available in public beta to Claude Enterprise customers.
AI cybersecurity capabilities are advancing fast. Today’s models are already highly effective at finding flaws in software code; the next generation will be more capable still, and will be particularly effective at autonomously exploiting these flaws. Now is the time for organizations to act to improve their security, preparing for a world in which working software exploits are much easier to discover.
Recently, we made Claude Mythos Preview—which can match or surpass even elite human experts at both finding and exploiting software vulnerabilities—available to a number of partners as part of Project Glasswing.
But our cybersecurity efforts go beyond Glasswing: with Claude Security, a much wider set of organizations can put our most powerful generally-available model, Claude Opus 4.7, to work across their codebases. Opus 4.7 is among the strongest models available for finding and patching software vulnerabilities, and for discovering complex, context-dependent issues that might otherwise be missed.
Claude Security—previously known as Claude Code Security—has already been tested by hundreds of organizations of all sizes in limited research preview, helping teams scan their codebases for vulnerabilities and generate targeted patches. Their feedback has shaped today’s release, which makes Claude Security available to all Enterprise customers. It comes with scheduled and targeted scans, easier integration with audit systems, and improved tracking of triaged findings. No API integration or custom agent build is required: if your organization uses Claude, you can start scanning today.
Opus 4.7’s capabilities are also being brought to cyber defenders through Claude’s integration into software tools that many enterprises already use. Our technology partners, including CrowdStrike, Microsoft Security, Palo Alto Networks, SentinelOne, TrendAI, and Wiz are embedding Opus 4.7 into their tools; in addition, services partners like Accenture, BCG, Deloitte, Infosys and PwC are now helping organizations deploy Claude-integrated security solutions.
We are entering a pivotal time for cybersecurity. AI is compressing the timeline between vulnerability discovery and exploitation. We believe the right response is to make sure defenders have access to frontier capabilities in the ways most accessible to them, through Claude directly and through our partners.
How Claude Security works
Claude Security can be accessed directly from the Claude.ai sidebar, or at claude.ai/security. To begin, select one of your repositories (or scope to a specific directory or branch), then start a scan.
While scanning, Claude reasons about code much like a security researcher. Rather than finding vulnerabilities by searching for known patterns, Claude seeks to understand how components interact across files and modules, traces data flows, and reads the source code.
Once complete, Claude provides a detailed explanation of each of its findings, including its confidence that the vulnerability is real, how severe it is, its likely impact, and how it can be reproduced. It also generates instructions for a targeted patch, which users can open in Claude Code on the Web to work through the fix in context.
What we've learned since our initial preview
Over the past two months, we’ve refined Claude Security in line with what we learned from its use in production across hundreds of enterprises. Specifically, we’ve seen that:
Detection quality is paramount. Teams have told us that high-confidence findings are what really accelerate security work. Claude Security's multi-stage validation pipeline independently examines each finding before it reaches an analyst, which drives down false positives, and Claude attaches a confidence rating to every result. This means that the signal that reaches the team is worth acting on.
Time from scan to fix is the metric that matters. Early users pointed to this consistently, with several teams going from scan to applied patch in a single sitting, instead of days of back-and-forth between security and engineering teams.
Teams want ongoing coverage, not one-off audits. We've added the option to schedule scans, so teams can set a regular cadence around reviewing and acting on findings.
With this release, we've also added the ability to target a scan at a particular directory within a repository, dismiss findings with documented reasons (so that future reviewers can trust prior triage decisions), export findings as CSV or Markdown for existing tracking and audit systems, and send scan results to Slack, Jira, or other tools via webhooks.
Here, organizations who’ve used Claude Security describe their experience:
“We are adapting our proactive security efforts through our Anthropic partnership. Claude Security helps us accelerate how we generate and secure new code at the scale and speed of DoorDash— it surfaces deep vulnerabilities accurately, and pipes findings right into our workflows so engineers can act on them in context.”
“Claude Security surfaced novel, high-quality findings during our early testing of the research preview that helped us identify and address potential security issues before they could affect our environment or our customers. We see strong potential as we expand its use.”

“Claude Security grasps the actual business logic behind our code. Our security team can now go from scan to fixes in a few clicks within our trusted tooling.”
“The scan quality is why we're working to plug Claude Security directly into our vulnerability management program—so real issues reach engineering faster, with less triage overhead in between.”
“Given the increasing pace of vulnerability discovery, the strongest signal for us is how quickly a finding turns into a PR we can actually merge, not a ticket. We've used patches built with Claude Security to close real vulnerabilities in minutes, not days.”
We're still in the early days of AI-powered security. As our models improve and as we learn from the teams using Claude Security in production, we'll continue to expand what these tools can do.
Meeting defenders where they work
Claude Security is one part of our broader push to put frontier capabilities in defenders' hands. Much of its reach comes through the platforms and services partners teams rely on today.
CrowdStrike, Microsoft Security, Palo Alto Networks, SentinelOne, TrendAI, and Wiz are integrating Opus 4.7’s capabilities into the security platforms that enterprises already run on today.
Accenture, BCG, Deloitte, Infosys, and PwC are working alongside enterprise security organizations to deploy Claude-integrated security solutions for vulnerability management, secure code review, and incident response programs.
Together, this means organizations can adopt these capabilities through whichever path fits how they already operate: directly in Claude Security, embedded in a platform they trust, or with a services team guiding the rollout.

Getting started
Claude Security is available in public beta starting today for Claude Enterprise customers. Access for Claude Team and Max customers is coming soon.
Admins can enable Claude Security in the admin console. For a full walkthrough, see our Getting Started Guide.
¹Claude Opus 4.7 uses new cyber safeguards that automatically detect and block requests that are suggestive of prohibited or high-risk cybersecurity uses. However, organizations conducting work that may trigger these safeguards can become a part of our Cyber Verification Program, which is part of our effort to make frontier capabilities available to defenders while keeping them out of the wrong hands.