Claude Tag now reads even more of the room

Claude has more context to decide when to proactively collaborate in Slack (and when not to)

  • Product Claude Tag
  • Date August 13, 2026
  • Reading time 5 min
  • Share

Claude Tag lets you add Claude to a Slack channel, where it works alongside your team. Claude responds when you @-mention it, or proactively when it thinks it can be helpful.

Before, Claude only saw one message at a time, so it made decisions to act proactively based on what was in front of it, but not the wider context of what was around it.

Now, Claude uses context from across the channel, as well as its memory and the standing instructions you have given it, to determine when to contribute to the conversation.

As a result, Claude is now roughly 30% better at determining when, and when not, to proactively respond.

This update comes at no additional cost today. While holding more context does increase Claude Tag’s usage, the additional context Claude Tag holds does not count toward usage or spend limits on any plan.

From passive responder to active participant

Previously a lightweight classifier decided when Claude should act. It looked at each new message on its own and made one yes-or-no call.

For example, here are two engineers chasing the same bug from opposite ends. Neither has a free hour to run it down, and neither message asks for anything.

Priya has a theory. Devon has the evidence. Neither message is for Claude, and neither asks for anything.

Read one at a time, neither message is for Claude, so the classifier correctly does nothing, twice. Read together, there's an obvious piece of work sitting there. One engineer has a theory, the other has the evidence for it, and nobody has time to check.

With the classifier removed, Claude uses context across the channel to make one of four moves:

  • Reply inline, when the answer is short, verifiable, and something the channel doesn't already know.
  • Start deeper work in a thread, when a message deserves real time.
  • Route the message to work it has in flight, when it adds to a workstream Claude already has open.
  • Say nothing, when nothing is called for.

Here's the same conversation with Claude Tag using additional context. Claude picks the second move, even without being @-mentioned. It sees Priya's hypothesis and Devon's evidence, opens a thread with the investigation already running, and pulls both engineers in. It acts within the boundaries of the permissions, tools, and scope you have configured.

Same thread, two minutes later. Claude reads the two messages together and starts the work. No @-mention.

The conversations aren't walled off from each other. So when Devon posts an update, it lands in the right workstream. When two investigations turn out to be the same bug, that connection gets made.

Claude now looks at all messages to understand the full context of the channel, to more accurately determine if it should participate in a conversation unprompted.

How Claude decides when not to speak

An annoying agent is worse than an unhelpful one. We built Claude Tag to speak up only when it's useful, and in most channels, on most messages, that means saying nothing.

We do this by grading Claude’s channel-by-channel choices against a rubric based on principles like how useful the comment is, how confident Claude is in the response, and whether there is a person better suited to respond.

Claude also knows when to stop paying attention, similar to how people navigate Slack. It follows a few channels closely while paying less attention to others until someone tags it in. In a channel where, message after message, Claude keeps concluding it has nothing to add, it goes to sleep. A @-mention wakes it instantly.

You can also steer its response behavior in plain language: "Never respond here unless someone tags you," or "Feel free to jump in on anything about the deploy pipeline."

And if you'd rather Claude only spoke in a channel when someone tags it, any member can switch ‘Respond automatically’ off.

The first reply is faster

The additional context also allows Claude to respond more quickly. It acknowledges you in seconds instead of operating silently while it starts up. The work itself takes as long as it always did; what's gone is the silent first minute when you couldn't tell whether it heard you.

Live today

This update is now available across Claude Tag, available for Claude Teams and Enterprise customers. You can get started here. Claude now acts as a more effective collaborator, one that can follow the conversation, decide for itself when to act, and when to stay out of the way.

Add Claude to one channel and watch what it adds to your conversations. Learn more about Claude Tag.

Transform how your organization operates with Claude

Get the developer newsletter

Product updates, how-tos, community spotlights, and more. Delivered monthly to your inbox.

Please provide your email address if you'd like to receive our monthly developer newsletter. You can unsubscribe at any time.