Claude Tag now supports personal connectors in channels

Claude Tag can now use your connectors for requests you make in a channel. Nobody else can use them, and you're in control of how to present the output.

  • ProductClaude Tag
  • DateSeptember 24, 2026
  • Reading time5 min
  • Share

Claude Tag (beta) lets you add Claude to a Slack channel, where it works alongside your team. Until now, Claude could only use the connectors an admin attached to the channel, and most organizations keep that list short on purpose: they want access to follow the person, not the channel.

Now Claude can use your own connectors for a request you make in a channel. For example, your calendar, your drive, your assigned accounts on the CRM, or your staging deploys. If you have connected it to your Claude account, you can access it in the channel.

You decide how information is surfaced when you ask Claude to access your connectors. You can review each response before it posts. Alternatively, you can use auto mode to post automatically unless Claude determines there is sensitive content that needs your review. On Enterprise plans, admins will be able to require review for everyone.

Personal connectors provide admins more governance options. They can provide access to a shared set of tools under an agent identity, have channel members only use personal connectors to rely on existing role-based access, or decide tool by tool.

Personal connectors in Claude Tag are rolling out now on Team plans, with Enterprise to follow.

Using personal connectors

Most of what people need in a channel sits behind their own login: a time that works on your calendar, your open deals, a plan only you can open. Now you can ask for those in the channel too.

For example, here's Priya in #checkout-migration, a channel connected to GitHub. She asks: "@Claude check my Google Drive doc 'Checkout migration, Q3' against what we've shipped. What's still open?"

Priya asks Claude in #checkout-migration to check her plan against what shipped. The channel reaches GitHub. Only Priya can open the doc.

Claude reads the merged pull requests through the channel's GitHub connector. The doc is one only Priya can open. Before, Claude would have stopped there.

Now Claude reads the doc through Priya's Google Drive connector, separately from the channel's work, and posts what shipped and what's left. Priya's plan isn't sensitive, so she uses auto mode and Claude screens the comparison before it posts. For a document she'd rather check first, she can switch to review mode and see the response before the channel does.

The same thread. Claude's reply with the comparison, and the review prompt showing what will post before it does.

Everything Claude does through your connector appears in that tool's own log under your account, the way your direct-message work does today. The channel's own work stays under its service account, the one your security team already follows.

You decide what Claude reaches and what the channel sees, the same as when you use your connectors in a direct message, and you can disconnect a connector at any time.

Where the channel's own connectors still matter

Personal connectors don't run unattended. Scheduled routines, and anything Claude starts on its own, use the connectors an admin attached to the channel. Tools that are needed for unattended actions, or actions the entire channel relies on, should use shared connectors.

For example, you may want to add Claude to your #on-call channel to help with CI triage and response. Claude can identify and help remediate issues (even after work hours) if you set up shared connectors to your runbook, monitoring tools, and deployment history.

A channel that solely relies on personal connectors suits closely supervised work. For example, collaboratively drafting an RFP response may require pulling data from pricing or other sensitive sources that are not provisioned to the entire channel. Anything Claude posts is visible to everyone in the channel.

What's next

There's nothing to install. When a request of yours needs one of your connectors, Claude asks you the first time, then uses it in the thread.

Ask @Claude in a channel for what only you can reach. Learn more about Claude Tag.

Transform how your organization operates with Claude

Get the developer newsletter

Product updates, how-tos, community spotlights, and more. Delivered monthly to your inbox.

Please provide your email address if you'd like to receive our monthly developer newsletter. You can unsubscribe at any time.