Updates to Claude Team

  • ProductClaude apps
  • DateJanuary 28, 2026
  • Reading time2 min
  • Share

Today, we're making the Claude Team plan more accessible for growing teams. We’re lowering prices and introducing an annual discount for premium seats.

Lower pricing

  • Standard seats are now $20 per month with annual discount, or $25 per month billed monthly
  • Premium seats are now $100 per month with a new annual discount, or $125 per month billed monthly

Every Team seat includes more usage than the Pro plan, and premium seats include five times the usage of standard seats. If power users need even more, admins can purchase additional capacity for their team.

Built for how teams work

The Team plan gives your teammates a shared workspace where everyone can collaborate with Claude on projects and access internal knowledge through connectors. Claude Code is included with every seat—whether you're a developer shipping features or a product manager automating workflows.

Centralized admin controls and billing make it easy to manage your team. Your data stays private—we don't train Claude on your content by default.

Getting started

These changes are available now. Get started with the Team plan and visit our Help Center for more information.

Transform how your organization operates with Claude

Get the developer newsletter

Product updates, how-tos, community spotlights, and more. Delivered monthly to your inbox.

Please provide your email address if you'd like to receive our monthly developer newsletter. You can unsubscribe at any time.