Claude's memory works everywhere, and you decide what's in it

  • Product Claude Cowork
  • Date August 25, 2026
  • Reading time 5 min
  • Share

Update: Memory is now on by default for members of most Team and Enterprise organizations created on or after October 31, 2026 (Pacific Time). If a member previously turned memory off using the same account, it stays off. Nothing changes for organizations created before that date. Owners can still turn memory off for their organization in Organization settings.

Starting today, the memory you use in chat is the same as in Claude Cowork. Now, wherever you work with Claude, it starts from what it already knows about you. You can see everything Claude remembers, topic by topic, and edit or delete any of it. Claude does not store subjects considered sensitive, like health or beliefs, to memory by default, but if those are the topics you're tired of re-explaining, you can turn them on in Memory settings.

One memory across Claude Cowork and chat

Cowork now has memory, and it’s the same one you use in chat, leading to less re-explaining and more picking up where you left off. When Cowork runs a task in the cloud, what Claude remembers from your chats is there, and vice versa. The context you've built up across months of conversations—for instance, your Q3 priorities and the status of your projects—is there the moment you hand Cowork a task, and what comes up in Cowork carries back to chat.

Ask Cowork to draft an update for your manager, and it already knows who that is and how she likes updates written. Brainstorm the agenda in chat for a conference you’re organizing; when Cowork builds the budget and logistics doc, it knows the headcount, the city, and the speakers. Explain once in chat how your team defines its metrics, and every quarterly business review deck Cowork builds after that uses them, with no rebriefing.

Memory updates as you chat

Claude now adds topics to memory as you chat, instead of summarizing conversations after they end. Mention that your project deadline moved to September, and your next conversation already knows without you having to say "remember this." You can pause memory or reset it at any time.

See and edit your saved memories

Everything Claude remembers is in a list of files under Topics in Memory settings, where you can read, edit, or delete each one. The files are short, and a fix pays off everywhere: correct your company's old name in one file and every conversation from then on gets it right.

Decide if you want Claude to remember sensitive topics

By default, Claude does not store topics related to personal or sensitive subject matter, like your health, race, ethnicity, religious beliefs, politics, gender identity, and other similar areas.

But what some consider sensitive, others may consider useful for Claude to remember. If you choose to turn on “include sensitive topics in memory,” Claude will remember things like your gluten allergy when suggesting recipes for weekly meal prep.

With the setting turned on, each time Claude saves something on one of these topics to memory, you’ll see a notice. Claude saves sensitive topics going forward. Anything from before you turned it on isn't saved retroactively. You can turn off this setting at any time.

To protect your safety and privacy, there are some topics that Claude does not store even when you have sensitive topics in memory turned on. This includes sensitive identification numbers (SSN, government ID numbers, etc), criminal history, immigration status, or anything that violates our Acceptable Use Policy (AUP) in its memory. Claude will inform you when it's unable to update memory to include any of this information. Visit the Help Center to learn more.

Getting started

Memory is on by default on Free, Pro, Max, and Ultra plans across web, desktop, and mobile. Note that saving sensitive topics in memory is off by default. On iOS and Android, update to the latest version of the mobile app to get the most recent updates. For Team and Enterprise, admins control availability for their organization, and memory is off for individual users until they turn it on.

Visit Settings > Memory to turn memory on and control what Claude remembers.

Transform how your organization operates with Claude

Get the developer newsletter

Product updates, how-tos, community spotlights, and more. Delivered monthly to your inbox.

Please provide your email address if you'd like to receive our monthly developer newsletter. You can unsubscribe at any time.