Bringing Code Review to Claude Code

Code Review sends a team of agents to every pull request to find, verify, and rank bugs before they reach production.

  • Product Claude Code
  • Date March 9, 2026
  • Reading time 5 min
  • Share

Update: Code Review is now generally available.

Today we're introducing Code Review, which dispatches a team of agents on every PR to catch the bugs that skims miss, built for depth, not speed. It's the system we run on nearly every PR at Anthropic. Now generally available for Team and Enterprise.

Managing the review bottleneck

Code output per Anthropic engineer has grown 200% in the last year. Code review has become a bottleneck, and we hear the same from customers every week. They tell us developers are stretched thin, and many PRs get skims rather than deep reads.

We needed a reviewer we could trust on every PR. Code Review is the result: deep, multi-agent reviews that catch bugs human reviewers often miss themselves. It's a more thorough (and more expensive) option than our existing Claude Code GitHub Action, which remains open source and available.

We run Code Review on nearly every PR at Anthropic. Before, 16% of PRs got substantive review comments. Now 54% do. It won't approve PRs — that's still a human call — but it closes the gap so reviewers can actually cover what's shipping.

How it works

When a PR is opened, Code Review dispatches a team of agents. The agents look for bugs in parallel, verify bugs to filter out false positives, and rank bugs by severity. The result lands on the PR as a single high-signal overview comment, plus in-line comments for specific bugs.

Reviews scale with the PR. Large or complex changes get more agents and a deeper read; trivial ones get a lightweight pass. Based on our testing, the average review takes around 20 minutes.

Code Review in action

We've been running Code Review internally for months: on large PRs (over 1,000 lines changed), 84% get findings, averaging 7.5 issues. On small PRs under 50 lines, that drops to 31%, averaging 0.5 issues. Engineers largely agree with what it surfaces: less than 1% of findings are marked incorrect.

In one case, a one-line change to a production service looked routine and was the kind of diff that normally gets a quick approval. But Code Review flagged it as critical. The change would have broken authentication for the service, a failure mode that’s easy to read past in the diff but obvious once pointed out. It was fixed before merge, and the engineer shared afterwards that they wouldn't have caught it on their own.

Early access customers have seen similar patterns. On a ZFS encryption refactor in TrueNAS's open-source middleware, Code Review surfaced a pre-existing bug in adjacent code: a type mismatch that was silently wiping the encryption key cache on every sync. It was a latent issue in code the PR happened to touch, the kind of thing a human reviewer scanning the changeset wouldn't immediately go looking for.

Cost and control

Code Review optimizes for depth and is more expensive than lighter-weight solutions like the Claude Code GitHub Action. Reviews are billed on token usage and generally average $15–25, scaling with PR size and complexity.

Admins have many ways to control spend and usage:

  • Monthly organization caps: Define total monthly spend across all reviews
  • Repository-level control: Enable reviews only on the repositories you choose
  • Analytics dashboard: Track PRs reviewed, acceptance rate, and total review costs

Getting started

Code Review is now generally available for Team and Enterprise plans.

  • For admins: Enable Code Review in your Claude Code settings, install the GitHub App, and select repositories you’d like to run reviews on.
  • For developers: Once enabled, reviews run automatically on new PRs. No configuration needed.

Explore the docs for more information.

Transform how your organization operates with Claude

Get the developer newsletter

Product updates, how-tos, community spotlights, and more. Delivered monthly to your inbox.

Please provide your email address if you'd like to receive our monthly developer newsletter. By submitting, you acknowledge the Anthropic Privacy Policy(opens in new tab) and can unsubscribe at any time.