Code Review is now generally available

Catch more bugs before they reach production.

  • Product Claude Code
  • Date October 15, 2026
  • Reading time 3 min
  • Share

Code Review is out of research preview and available to Claude Team and Enterprise organizations.

Eligible Claude Enterprise organizations can claim at least $10,000 in Code Review credits by January 15, 2027. Credits expire 30 days after you claim them. Terms apply.

What's new in Code Review

Coding agents keep increasing the pace at which teams write code, and the review bottleneck hasn't eased. For general availability, we made Code Review faster, better at finding the bugs that matter, and easier to tune to each of your repositories.

Since we released the research preview, Code Review has gotten sharper, catching more of the bugs that would otherwise reach production. We also run Code Review on pull requests at Anthropic, which shows us where reviews slow our own engineers down. Teams using Code Review during the preview told us the rest: it was catching real issues before a human reviewer looked at the PR, but they wanted reviews that were quieter, sized to each change, and faster. Here’s what we shipped:

  • Speed: Most reviews now finish about 3x faster (~20 minutes down to 6-10 minutes) compared to during preview.
  • Quality: Find more of the bugs that matter, with clear, concise findings that state the problem, what triggers it, and the fix in a few sentences.
  • Flexibility: Admins choose Quick, Standard (default), or Deep for each repository, so routine codebases get a quick pass and the most critical ones get a deep review. Every level delivers high-quality reviews.

Get started

Code Review is now generally available for Team and Enterprise plans.

  • For admins: Enable Code Review in your Claude Code settings, install the GitHub App, and select repositories you’d like to run reviews on.
  • For developers: Once enabled, reviews run automatically on new PRs. No configuration needed.

Explore the docs for more information.

Transform how your organization operates with Claude

Get the developer newsletter

Product updates, how-tos, community spotlights, and more. Delivered monthly to your inbox.

Please provide your email address if you'd like to receive our monthly developer newsletter. By submitting, you acknowledge the Anthropic Privacy Policy(opens in new tab) and can unsubscribe at any time.