Code w/ Claude London 2026: Rethinking how we build

Couldn't make it to London? Keynotes and breakout sessions are now live.

  • ProductClaude Code, Claude Platform
  • DateMay 26, 2026
  • Reading time4 min
  • Share

This week in London, we brought Code w/ Claude to Europe. The event brought together builders, developers, and founders for two days of keynotes, breakout sessions, and workshops with the teams building Claude.

Cat Wu, Head of Product, Claude Code, chats with an attendee between sessions.

Boris Cherny, Head of Claude Code, kicked off the keynote by describing the first time he felt the “magic” of coding. In secondary school, he wrote TI-83 programs that solved his math homework and tests, and taught himself HTML to make his eBay listings for Pokémon cards sell better. He learned by tinkering, and when something ran, it was exciting.

Somewhere along the way, he suggested, programming got complicated. Compilers, typecheckers, build systems, and each layer pushed the distance between "I have an idea" and "it runs" a little further out. With agents, that distance is collapsing again: you describe a problem, and the program shows up. It's the calculator feeling, except the calculator can write a distributed system.

From workshops highlighting how to go beyond the basics with Claude Code to optimizing thinking budgets and effort levels across our models, we demonstrated how Anthropic and customers like Spotify, Base44, and Legora are already recapturing this experience.

What was announced

Katelyn Lesse, Head of Engineering, Claude Developer Platform, and Angela Jiang, Head of Product, Claude Developer Platform, demo some of our new Claude Managed Agents features during Code w/ Claude London.

Announced at the conference, Claude Managed Agents can now operate in a sandbox you control and connect to your private Model Context Protocol (MCP) servers. Now both the environment where an agent executes tools and the services it reaches run within the established boundaries of your enterprise. These two new capabilities are available on the Claude Platform:

  • Self-hosted sandboxes (public beta). Tool execution moves to an environment you configure—your own infrastructure or a managed provider like Cloudflare, Daytona, Modal, or Vercel—while the agent loop that handles orchestration, context management, and error recovery stays on Anthropic's infrastructure. Your network policies, audit logging, and security tooling apply, files and repositories don't leave your perimeter, and you control compute sizing and the runtime image for compute-heavy work.
  • MCP tunnels (research preview). Your agents reach MCP servers inside your private network without exposing them to the public internet. A lightweight gateway you deploy makes a single outbound connection: no inbound firewall rules, no public endpoints, and traffic encrypted end to end. MCP tunnels are supported in Managed Agents and the Messages API, and are managed from the Claude Console by organization admins.

Teams including Amplitude, Clay, and Rogo are already building on Managed Agents with self-hosted sandboxes. To get started, explore the docs, follow our cookbooks, or request access to MCP tunnels.

In case you missed it

Lisa Crofoot, Research Product Manager, presents during the Code w/ Claude London keynote.

If you missed the livestream, check our keynote and breakout session recordings.

Code w/ Claude heads to Tokyo next (June 5–6). All Day 1 keynotes and breakout sessions will be streamed live.

Stay tuned for technical tutorials, guides, and customer stories inspired by our talks.

Transform how your organization operates with Claude

Get the developer newsletter

Product updates, how-tos, community spotlights, and more. Delivered monthly to your inbox.

Please provide your email address if you'd like to receive our monthly developer newsletter. You can unsubscribe at any time.