Code w/ Claude SF 2026 recap: Building on the AI exponential

Missed our SF Code w/ Claude developer conference? Keynotes and breakout sessions are now on YouTube.

  • ProductClaude Code, Claude Platform
  • DateMay 12, 2026
  • Reading time4 min
  • Share

This week in San Francisco, we hosted Code w/ Claude, our annual developer conference. The event brought together developers, engineers, and founders for two days of keynotes, breakout sessions, and workshops with the teams building Claude.

From prompting and model selection to architecting skills and scaling AI-native engineering teams, every session circled the same shift: the distance between an idea and production software is narrowing, and the teams getting the most leverage are designing for the AI exponential—not reacting to it.

We demonstrated this through live coding sessions, customer deep-dives, and hands-on tutorials highlighting what this looks like today.

Daniela Amodei, Co-founder and President, and Dario Amodei, Co-founder and CEO, participate in a fireside chat moderated by Ami Vora, CPO.

What we announced

Announced at the conference, we doubled rate limits on Claude Code and raised API limits for Claude Opus so developers, startups, and enterprises can build more reliably at scale. Both changes are now live.

We also introduced new capabilities to Claude Managed Agents on the Claude Platform aimed at helping teams build and deploy cloud-hosted agents at scale. Four new features are now available to all developers:

  • Dreaming. A scheduled process that reviews past agent sessions, surfaces patterns, and curates memory, so agents improve between runs. Recurring mistakes, shared workflows, and team preferences get pulled into a more useful memory store.
  • Multiagent orchestration. A lead agent can delegate to specialist subagents working in parallel on a shared filesystem, each with its own model, prompt, and tools. The whole flow is traceable in the Claude Console.
  • Outcomes. Developers define a rubric for what a good output looks like. A separate grader evaluates each result in its own context window and sends the agent back to revise until it meets the bar. On our internal benchmarks, outcomes lifted task success by up to 10 points on the hardest problems.
  • Webhooks: Once you’ve defined an outcome, you can let the agent run, and get notified by a webhook when it's done.

In case you missed it

Boris Cherny, creator of Claude Code, presents during Code w/ Claude 2026 in San Francisco.

If you missed the livestream, check out our keynote and breakout session recordings, here.

Our talks go behind the scenes of building Claude with Anthropic teams and share how customers like Asana, Cursor, GitHub, Replit, and Vercel about how they’re designing production-ready agents and pushing the boundaries of agentic development.

We’ll be taking Code w/ Claude to London (May 20-21) and Tokyo (June 5-6). All Day 1 keynotes and breakout sessions will be streamed live.

Stay tuned for technical tutorials, guides, and customer stories inspired by our talks.

‍

Transform how your organization operates with Claude

Get the developer newsletter

Product updates, how-tos, community spotlights, and more. Delivered monthly to your inbox.

Please provide your email address if you'd like to receive our monthly developer newsletter. You can unsubscribe at any time.