Code with Claude comes to San Francisco, London, and Tokyo

Technical sessions, live demos of new capabilities, and office hours with Anthropic engineers—watch live or apply to attend.

  • ProductClaude Code
  • DateMarch 18, 2026
  • Reading time2 min
  • Share

Anthropic’s developer conference, Code with Claude, expands to three cities this spring. After launching in San Francisco last year, we’re also bringing Code with Claude to London and Tokyo for the first time.

It’s a full day built for developers and founders with live workshops, demos of the latest capabilities, and 1:1 office hours with the teams behind Claude.

This year’s agenda includes an expanded lineup of technical sessions and talks from Anthropic engineers and developers at startups and enterprises shipping with Claude. Check back in early April for a preview of the full agenda.

Dates

  • San Francisco: May 6, 2026
  • London: May 19, 2026‍
  • Tokyo: June 10, 2026

In-person space is limited across all three cities. Applications open today, attendees will be selected by random drawing and applicants will be notified in early April. Livestream access as well as recordings of sessions will be available to all.

Register for the livestream or apply for an in-person seat here.

Transform how your organization operates with Claude

Get the developer newsletter

Product updates, how-tos, community spotlights, and more. Delivered monthly to your inbox.

Please provide your email address if you'd like to receive our monthly developer newsletter. You can unsubscribe at any time.