Collaborate with Claude across Excel, PowerPoint, Word and Outlook
One conversation that carries context across all four apps
Starting today, Claude for Excel, PowerPoint, and Word are generally available, and Claude for Outlook is now in public beta for all paid plans. As Claude moves between tasks in your Microsoft apps, it keeps the full context of your conversation.
One conversation across four apps
Most work doesn't live in one application, so Claude moves between them as you do. Triage an email in Outlook, open the attachment in Word to draft a memo in your team's template, build the supporting analysis in Excel, and turn it into a deck in PowerPoint — all without re-explaining what you're working on. Adjust an assumption in Excel and the chart in PowerPoint and the number in your Word memo automatically update, too.
Claude works across open files, so keep the spreadsheet, deck, and memo open side by side and changes will flow between them.
Conversations persist with each file, so you can close the sidebar, reopen it the next day, and pick up where you left off using your keyboard or your voice.
Claude for Outlook
Claude for Outlook brings Claude into your inbox. Ask Claude to triage your inbox and it sorts messages by what needs your response, what it can draft for you, and what's noise. Replies land as drafts in Outlook's compose pane with recipients, subject, and body filled in. Calendar invites check attendee availability and open in Outlook's native event form.
Open an attachment in Word or Excel and Claude already knows what the sender asked for. You review every reply and calendar invite before it goes out, and nothing goes out until you click send.
Deploying Claude for Microsoft 365 across your organization
Claude for Excel, PowerPoint, and Word are now generally available, with the controls IT admins and organizations need. One AppSource listing covers Excel, PowerPoint, and Word, and a separate listing adds Outlook in beta. Admins can deploy both from the Microsoft admin center.
Enterprise admins can configure OpenTelemetry to stream prompts, tool calls, and document references to their own collector, so security teams see exactly what Claude does across every app. The Analytics API breaks out activity per user, per app, per day.
Organizations can access all four add-ins with a Claude account, or route traffic through an existing LLM gateway to Claude models running on Amazon Bedrock, Google Cloud’s Vertex AI, or Microsoft Foundry.
Microsoft 365 Copilot customers can also work with Claude AI models directly within Excel and PowerPoint.
How organizations use Claude for Microsoft 365
“We can instruct Claude to build a style guide from an executive's prior written communications so our EAs can draft their emails in their voice. That's high-leverage work the team would never have time to set up by hand.”
“Claude for M365 is being rapidly adopted by ServiceNow. Claude does the work in Excel itself, instead of asking us to move content between tools, driving step change in productivity.”
“Our investment professionals live in data and analytical models, and Claude for Excel meets them there. Analysts are using it to build and update coverage models, separate signal from noise, and pressure-test their work — all with a step-change in efficiency.”
“Claude in Excel allows my teams to build an initial version of complex models faster, enabling them to focus on refining the model, pressure testing inputs and assumptions, and exploring more scenarios and trade-offs. This helps us have richer and deeper discussions with our clients earlier.”
“Claude enables a seamless transition from rough ideas to polished, branded deliverables across presentation, document and spreadsheet applications without disrupting the workflow. That end-to-end consistency has been a significant time-saver, especially when quality, formatting, and speed all matter.”
Getting started
All Mac and Windows users on paid plans can access Claude for Microsoft 365. Claude for Outlook is available in beta on all paid plans. Admins can deploy these add-ins from Microsoft AppSource through the Microsoft admin center.