Compliance API coverage extends to Claude Cowork and Claude Code

  • ProductClaude Enterprise, Claude apps, Claude Code, Claude Cowork
  • DateAugust 11, 2026
  • Reading time3 min
  • Share

Update: Compliance API: Cowork (desktop, web, and mobile) and Claude Code (CLI and desktop) coverage are now generally available; Microsoft 365 add-ins (Excel, Word, PowerPoint, and Outlook) and Claude Science coverage are in beta (August 26, 2026)

Claude's Compliance API now covers Cowork across the desktop app, web, and mobile, as well as Claude Code in the CLI and desktop app. Coverage is in beta for Claude Enterprise customers. Compliance and security teams can pull session content and metadata from both products through the same Compliance API interface they already use for Claude chats.

The new endpoints are additive: nothing changes about the data you already pull from the Compliance API today.

Security and compliance teams rely on the Compliance API to see how Claude is used across their organization — for audits and eDiscovery — without deploying separate logging infrastructure for each surface. Extending coverage to Cowork and Claude Code closes a gap: those sessions now show up alongside Claude chats.

How it works

The new session endpoints return a consolidated, server-hosted transcript for each Cowork and Claude Code session, so prompts, responses, and tool activity come back together in a single session record.

Each session record carries two kinds of data:

  • Session content: prompts and responses, tool calls content (web and MCP), and skills and artifacts content captured as transcript text.
  • Session metadata: verified user ID and email address, organization ID, session and per-message IDs, and timestamps.

This beta doesn't include Claude Code on the web, Claude Code accessed through the Claude Platform, or sessions run on Amazon Bedrock, Google Cloud's Vertex AI, or Microsoft Foundry.

Organizations already exporting OpenTelemetry data can keep it running: the Compliance API can work alongside it with no infrastructure required on your side.

Getting started

Coverage for Cowork and Claude Code is available today and included with the Compliance API using your existing Compliance Access Key – there’s no separate integration to build. If it's already enabled for your organization, query the new session endpoints directly. If not, review the Compliance API documentation to enable it.

Transform how your organization operates with Claude

Get the developer newsletter

Product updates, how-tos, community spotlights, and more. Delivered monthly to your inbox.

Please provide your email address if you'd like to receive our monthly developer newsletter. You can unsubscribe at any time.