Claude now works with more security and compliance tools

  • ProductClaude Enterprise, Claude Platform
  • DateMay 21, 2026
  • Reading time4 min
  • Share

Update: We've expanded to over 100+ security and compliance partner integrations, see the full list in our Help Center.

‍

Today we're introducing 28 integrations with notable security and compliance tools. Now IT and security teams can govern Claude across our platform and suite of products, the same way they govern other applications in their stack.

How it works

All of these new integrations are powered by the Claude Compliance API, which gives enterprise security and compliance teams programmatic access to two types of data:

  • Conversation content from Claude Enterprise — including chats, uploaded files, and projects — so admin teams can apply the same security, monitoring and DLP policies to Claude that they already use for other workplace applications.
  • Activity events across both Claude Enterprise and the Claude Platform — user logins, admin actions, and configuration changes — so security teams get a unified view of how Claude is used across the organization.

Claude Compliance API integrations

Integrations are available now from over 100 security and compliance providers across the categories enterprises rely on — spanning DLP, SASE, data security, SIEM and security operations, identity, eDiscovery, AI security posture management, and AI observability and telemetry infrastructure.

New integrations include: Above Security, Air, Airia, aizome, Akeyless Security, Akto, Alignmt AI, Apiiro, Artemis Security, Axonius, Bay, Beacon Security, BigID, Bloom Security, Bluebear Security, Bold Security, Brava Security, C1.ai, Capsule Security, Cato Networks, Check Point, CloudEagle.ai, Cloudflare, Clover Security, Concentric AI, Cribl, CrowdStrike, Cyberhaven, Cyera, Dash Security, Datadog, Daylight Security, Elastic, Eon, eSentire, Evoke Security, Exaforce, ForceAI Security, Forcepoint, Fortinet, Geordie AI, Glow, Grip Security, Hadrius, Harmonic Security, IBM Guardium, Island, KnowBe4, Lasso Security, Linx Security, Microsoft Purview, Mimecast, Mind Security, Mint Security, Netskope, Nightfall AI, Noma Security, Obsidian Security, Okta, Onyx Security, Opal Security, Opsin, Orca Security, Origin, Palo Alto Networks, Pi Security, Pluto Security, Proofpoint, Reco, RelativityOne, ReliaQuest, Reva.ai, Rubrik, Safeguard, SailPoint, Salt Security, Saviynt, SentinelOne, Sentra, Shield, Silverfort, Smarsh, Snyk, Sola Security, Splunk, Strac, Straiker, Sumo Logic, Surf AI, Sysdig, Tenable, Theta Lake, Token Security, Torch Security, Trellix, TrendAI, Twine Security, Valence Security, Vanta, Varonis, Vega, Vero Security, Willow, WithWings, Wiz, Zenity, and Zscaler.

For organizations already using one of these security and compliance platforms, enabling coverage over your Claude usage is straightforward: connect and configure your Claude instance, and the data flows into the same dashboards and alerting workflows you use for everything else.

Getting started

For Claude customers: To connect your Claude instance to a supported partner platform, visit our Help Center and review the Compliance API documentation for Claude Enterprise and the Claude Platform.

For security partners: If you're a security, compliance, or IT platform that has built a Compliance API integration, apply here to join the network.

Transform how your organization operates with Claude

Get the developer newsletter

Product updates, how-tos, community spotlights, and more. Delivered monthly to your inbox.

Please provide your email address if you'd like to receive our monthly developer newsletter. You can unsubscribe at any time.