Build production agents with computer use, the Skills API, and the Files API
Computer use, the Skills API, and the Files API are generally available on the Claude Platform today. Computer use also adds a new browser use tool for agents that work in web applications. Together they let you build agents that operate software, apply your team's expertise, and return finished files.
Building agents on the Claude Platform
Computer use lets you build agents that operate software they can see. Given a screenshot, the agent clicks, types, and scrolls the way someone at the keyboard would. That lets it work in applications that were never built for automation. The new browser use tool extends this to the web. Alongside the screenshot, the agent reads the structure of the page and acts on a specific field or button rather than a position on screen.
The Skills API and the Files API let you give that agent your expertise and your documents. A skill is a folder of instructions, scripts, and templates that Claude loads only when a task calls for it. With the Skills API you upload and version your own skills, then attach them to any request. They run in Claude's code execution sandbox, so there is nothing for you to host. The Files API is storage for the documents an agent reads and writes: upload a PDF or spreadsheet once, reference it by ID in later requests instead of re-sending it, and download the files the agent creates.
Say you're building a claims agent. It reads the intake document from the Files API, follows a skill that encodes the team's filing procedure, completes the submission in an insurer's web portal with the browser use tool, and saves the confirmation back as a file. Code execution and web search, already generally available, fit into the same loop.
What's new with general availability
- Computer use: the updated computer use tool lets Claude take several actions per turn instead of one per model call, so tasks finish in fewer calls and less time. Computer use is also now eligible for HIPAA-regulated workloads under our BAA.
- Browser use tool: new in computer use today. It uses the same multi-action turns and adds page structure, so agents target web elements more reliably than with pixels alone.
- Skills API: a simpler API for uploading and versioning your own skills.
- Files API: automatic file expiration, 5x higher rate limits, and 1 TB of storage per organization.
“Our agents work inside healthcare and insurance systems that have no API. On the new computer use tool, our longest claims workflow went from 32 minutes to 13, cost per task fell about 30% across every workflow we tested, and completion hit 100%, with no changes to our prompts.”
“The Skills API gave us a straightforward way to build specialized document creation into Box Agent. For a bank, a skill captures the firm's credit methodology and approved memo format; Box Agent applies it to the financial statements and deal documents already in Box and produces a source-grounded credit memo for analyst review. Banks get agents for complex workflows without building each one from scratch.”
Getting started
The computer use tool, the browser use tool, the Skills API, and the Files API are now available on the Claude Platform. The Skills API and the Files API are also available through Microsoft Foundry, and the updated computer use and browser use tools are coming soon to Google Cloud's Vertex AI. Existing beta integrations keep working while you migrate. See the documentation for computer use, the browser use tool, the Skills API, and the Files API to get started.