Let users sign up and connect to your plugin with their Claude account

Developers can now add Claude as a sign in option for their plugin. Available today in beta.

  • Product Claude apps
  • Date December 16, 2026
  • Reading time 3 min
  • Share

Starting today, users can sign up or sign in to supported plugins with their Claude account. Plugins connect Claude to apps and tools. When Claude suggests relevant ones in chat, like a research database for citing sources, new users often need an account first. Now, they can use their Claude account to create one, making it easier to add plugins with fewer logins to manage.

Sign in with Claude for plugins

For plugin developers: reach more Claude users

Claude can suggest a plugin to users at the moment they need it. If they’re new to the product, the sign up step can often be where potential new users fall off. To make that step simpler, developers can now add Claude as a sign in option from their plugin’s MCP server.

This helps developers:

  • Acquire new users. Reduce drop-offs at sign up by making it easier for Claude users to try a product for the first time.
  • Get more existing users connected. Users who already have an account with a plugin can link to it with their Claude account.

In addition to plugins, developers can add Claude as a sign in option on the login page of their own app or website. If their customers use Claude Platform, developers can also let eligible organizations link their billing.

Signing in with Claude works alongside auto-connect, which lets Team and Enterprise admins connect plugins for everyone in their organization. Supporting both gives a plugin more reach by making it easier for individuals and organizations to connect.

For Claude users: manage fewer logins

Whether users are signing up for a new app or connecting a plugin, signing in with Claude gives them one less login to manage. Users can now sign in with Claude to plugins from Airtable, Apollo, Clerk, Consensus, Descript, Evernote, Harvest, HyperFrames, Lucid, monday.com, Netlify, Runway, Sentry, Supabase, Supermetrics, Vercel, vidIQ, Webflow, Wix, WordPress.com, Zapier and Zoho, with HubSpot and Plaud coming soon.

Sign in with Claude is available on supported plugins

Getting started

The beta is available on Free, Pro, Max, Ultra and Team plans. Signing in with Claude is for account creation and login only and doesn’t include Claude credits or usage from a Claude plan.

Developers can add support for signing in with Claude by creating an app in Claude Console and following the steps in the docs.

Transform how your organization operates with Claude

Get the developer newsletter

Product updates, how-tos, community spotlights, and more. Delivered monthly to your inbox.

Please provide your email address if you'd like to receive our monthly developer newsletter. You can unsubscribe at any time.