Discover tools that work with Claude

Browse and connect Claude to your favorite apps and tools with one click.

‍

  • Product Claude apps
  • Date July 14, 2025
  • Reading time 3 min
  • Share

Today, we are introducing a new directory of tools that connect to Claude, which you can explore and try with a single click. We are also featuring new connectors, built by our partners, to remote services like Notion, Canva, and Stripe and local desktop applications like Figma, Socket, and Prisma.

Now Claude can have access to the same tools, data, and context that you do—transforming it from a helpful assistant into an informed AI collaborator that gives you more relevant responses and can work with you directly in your tools.

Context changes everything

Most AI interactions start with you explaining everything. Your project details, your deadlines, your tools—over and over again. It's like starting from scratch every time.

You might ask Claude to "write release notes for our latest features" and get a helpful template. By connecting Claude to tools like Linear, you could instead ask Claude to "write release notes for our latest sprint from Linear" and it pulls your actual Linear tickets and generates professional release notes—ready to publish.

Here are some ways you could use Claude with connected tools:

  • Ship faster: Turn Claude discussions into organized Notion roadmaps
  • Create designs: Transform creative briefs into Canva social media posts
  • Improved design to code: Turn Figma files into production-ready code
  • Manage payments: Access Stripe customer data and payment information

Getting started

You can explore our directory of recommended tools at claude.ai/directory. Click "Connect" to authenticate (or “Install” for desktop extensions), and Claude gains access to your work context. You can also browse featured tools at anthropic.com/partners/mcp.

Screenshot of a connectors dialog box in Claude app, showing various tools and services users can explore and connect to Claude.

The directory is available now to all Claude users on web and desktop. Local desktop extensions are available through the Claude Desktop app. Connectors to remote apps and services are available to paid plan users only.

Transform how your organization operates with Claude

Get the developer newsletter

Product updates, how-tos, community spotlights, and more. Delivered monthly to your inbox.

Please provide your email address if you'd like to receive our monthly developer newsletter. You can unsubscribe at any time.