New connectors in Claude for everyday life

  • ProductClaude apps
  • DateApril 23, 2026
  • Reading time4 min
  • Share

Today we’re expanding what you can connect to Claude. Alongside the work tools you already use, you can now connect the apps you use throughout your week, including AllTrails, Instacart, Audible, Tripadvisor, Intuit TurboTax, and more.

How people have been using connectors

Since launching in July 2025, the Claude directory has grown to over 200 connectors, spanning popular apps for design, finance, productivity, and health used by millions of people every day. We’ve found that people often connect multiple apps and use them together in a single conversation with Claude. For example, a product manager will pull a query from Amplitude, turn it into a Canva deck, and drop the link into Asana for the team, all without leaving the conversation.

This expansion extends that functionality to more of the tools you use outside of work. Starting today, Claude connects to AllTrails, Audible, Booking.com, Instacart, Intuit Credit Karma, Intuit TurboTax, Resy, Spotify, StubHub, Taskrabbit, Thumbtack, Tripadvisor, Uber, Uber Eats, and Viator, with more on the way.

Connectors dynamically show up in conversations

We’ve also changed how connectors show up in conversations. Claude now suggests the right app for what you’re doing, like finding a reservation, adding to a grocery cart, or identifying a flight. It’s working from what you’ve told it: your preferences, your context, your conversation.

This all happens inside your conversation. Ask Claude to recommend a weekend hike, and AllTrails will surface trails nearby that match your preferences. You can then refine the recommendations by asking for something shorter, more scenic, or dog-friendly without leaving the thread. When more than one connected app could help answer your question, Claude shows them all and lets you choose.

You control what you see and share

Claude is ad-free and will stay that way. There are no paid placements or sponsored answers in conversations with Claude. When two connectors could help, you see both, ranked by what’s most useful to you.

Connecting a service gives Claude access to it on your behalf. Your data from that app isn’t used to train our models, and the app doesn’t see your other conversations with Claude. You can also disconnect it at any time.

Claude suggests connectors and makes recommendations. But you stay in control of its actions: before it books or purchases something on your behalf, it’s designed to check with you first.

Getting started

The more apps you connect, the more Claude can do. Claude suggests relevant connectors as you work, which you can install with a click on desktop or a few taps on mobile. Once connected, the service is available in every conversation.

Connectors are available on all plans, with mobile in beta. See the full list at claude.ai/directory/connectors. If you build a product that would be useful in Claude, submit it to our directory here.

For more information on getting started with connectors, along with security and privacy best practices when connecting data sources to Claude, visit our Help Center.

Transform how your organization operates with Claude

Get the developer newsletter

Product updates, how-tos, community spotlights, and more. Delivered monthly to your inbox.

Please provide your email address if you'd like to receive our monthly developer newsletter. You can unsubscribe at any time.