Managing context on the Claude Developer Platform

Introducing context editing and the memory tool to help developers build more effective agents that handle long-running tasks.

  • ProductClaude Platform
  • DateSeptember 29, 2025
  • Reading time5 min
  • Share

Today, we’re introducing new capabilities for managing your agents’ context on the Claude Developer Platform: context editing and the memory tool.

With our latest model, Claude Sonnet 4.5, these capabilities enable developers to build AI agents capable of handling long-running tasks at higher performance and without hitting context limits or losing critical information.

Context windows have limits, but real work doesn’t

As production agents handle more complex tasks and generate more tool results, they often exhaust their effective context windows—leaving developers stuck choosing between cutting agent transcripts or degrading performance. Context management solves this in two ways, helping developers ensure only relevant data stays in context and valuable insights get preserved across sessions.

Context editing automatically clears stale tool calls and results from within the context window when approaching token limits. As your agent executes tasks and accumulates tool results, context editing removes stale content while preserving the conversation flow, effectively extending how long agents can run without manual intervention. This also increases the effective model performance as Claude focuses only on relevant context.

The memory tool enables Claude to store and consult information outside the context window through a file-based system. Claude can create, read, update, and delete files in a dedicated memory directory stored in your infrastructure that persists across conversations. This allows agents to build up knowledge bases over time, maintain project state across sessions, and reference previous learnings without having to keep everything in context.

The memory tool operates entirely client-side through tool calls. Developers manage the storage backend, giving them complete control over where the data is stored and how it’s persisted.

Claude Sonnet 4.5 enhances both capabilities with built-in context awareness—tracking available tokens throughout conversations to manage context more effectively.

Together, these updates create a system that improves agent performance:

  • Enable longer conversations by automatically removing stale tool results from context
  • Boost accuracy by saving critical information to memory—and bring that learning across successive agentic sessions

Building long-running agents

Claude Sonnet 4.5 is the best model in the world for building agents. These features unlock new possibilities for long-running agents—processing entire codebases, analyzing hundreds of documents, or maintaining extensive tool interaction histories. Context management builds on this foundation, ensuring agents can leverage this expanded capacity efficiently while still handling workflows that extend beyond any fixed limit. Use cases include:

  • Coding: Context editing clears old file reads and test results while memory preserves debugging insights and architectural decisions, enabling agents to work on large codebases without losing progress.
  • Research: Memory stores key findings while context editing removes old search results, building knowledge bases that improve performance over time.
  • Data processing: Agents store intermediate results in memory while context editing clears raw data, handling workflows that would otherwise exceed token limits.

Performance improvements with context management

On an internal evaluation set for agentic search, we tested how context management improves agent performance on complex, multi-step tasks. The results demonstrate significant gains: combining the memory tool with context editing improved performance by 39% over baseline. Context editing alone delivered a 29% improvement.

In a 100-turn web search evaluation, context editing enabled agents to complete workflows that would otherwise fail due to context exhaustion—while reducing token consumption by 84%.

Getting started

These capabilities are available today in public beta on the Claude Developer Platform, natively and in Amazon Bedrock and Google Cloud’s Vertex AI. Explore the documentation for context editing and the memory tool, or visit our cookbook to learn more.

Anthropic is not affiliated with, endorsed by, or sponsored by CATAN GmbH or CATAN Studio. The CATAN trademark and game are the property of CATAN GmbH.

Transform how your organization operates with Claude

Get the developer newsletter

Product updates, how-tos, community spotlights, and more. Delivered monthly to your inbox.

Please provide your email address if you'd like to receive our monthly developer newsletter. You can unsubscribe at any time.

Managing context on the Claude Developer Platform | Claude by Anthropic