Understand Claude Code’s impact with contribution metrics

  • Product Claude Code
  • Date January 29, 2026
  • Reading time 3 min
  • Share

Today, we're introducing contribution metrics in Claude Code, available in public beta. Engineering teams can now measure how Claude Code impacts their team’s velocity, tracking PRs shipped and code committed with Claude's help.

How we're shipping at Anthropic

Engineering teams at Anthropic use Claude Code extensively, and contribution data has helped us quantify its impact. As Claude Code adoption has increased internally, we've seen a 67% increase in PRs merged per engineer per day. Across teams, 70–90% of code is now being written with Claude Code assistance.

While pull requests alone are an incomplete measure of developer velocity, we’ve found them to be a close proxy for what engineering teams care about: shipping features, fixing bugs, and delighting users faster.

The new contribution metrics in Claude Code help you measure this impact in your own organization.

Measure velocity with Claude Code

By integrating with GitHub, contribution metrics surface the following data points:

  • Pull requests merged: Track PRs created with and without Claude Code assistance
  • Code committed: See lines of code committed to your repositories with and without Claude Code assistance
  • Per-user contribution data: Identify adoption patterns across your team

Contribution data is calculated by matching Claude Code session activity with GitHub commits and PRs. We calculate this conservatively, and only code where we have high confidence in Claude Code's involvement is counted as assisted.

The metrics appear in your existing Claude Code analytics dashboard, accessible to workspace admins and owners. No external tools or data pipelines are required. Simply install our GitHub App and authenticate to your organization’s GitHub account, and metrics will automatically populate on the dashboard.

Contribution metrics are designed to complement your existing engineering KPIs. Use them alongside DORA metrics, sprint velocity, or other measures to understand directional changes from bringing Claude Code to your team.

Getting started

Code contribution metrics are available now in beta for Claude Team and Enterprise customers. To enable them:

  1. Install the Claude GitHub App for your organization
  2. Navigate to Admin settings > Claude Code and toggle on GitHub Analytics
  3. Authenticate to your GitHub organization

Metrics begin populating automatically as your team uses Claude Code. View the documentation for detailed setup instructions and guidance on interpreting your metrics.

Transform how your organization operates with Claude

Get the developer newsletter

Product updates, how-tos, community spotlights, and more. Delivered monthly to your inbox.

Please provide your email address if you'd like to receive our monthly developer newsletter. You can unsubscribe at any time.