Claude gets its own browser in Cowork

Claude opens its own browser to navigate sites, read pages, and fill forms, inside the desktop app.

  • Product Claude Cowork, Claude apps
  • Date August 26, 2026
  • Reading time 4 min
  • Share

Claude now has a browser built into Claude Cowork on the desktop app. When a task needs to use a website, a browser opens in the side panel and Claude navigates webpages, reads them, clicks, and types. You can now hand off the web part of the task and stay where you are: Claude can fill in a form, pull numbers from a dashboard, or work through a portal that has no connector. No extension, no setup, and nothing shared from your own browser unless you choose to.

Until now, giving Claude the ability to use the web in Cowork meant giving it access to your browser through the Claude in Chrome extension. When the work is on a page you already have open, that's still the right choice. But a lot of web tasks don't need your browser, just a browser, and now Claude has one.

It's rolling out this week to Pro, Max, Ultra, and Team plans in the Claude desktop app. Enterprise admins can turn it on for their organization starting today.

Which browser, when

It's Claude's browser, not yours. The built-in browser is separate from your own. Claude never sees your tabs, bookmarks, or passwords. To stay signed in to your sites, you can bring your logins over site by site, from Chrome, Edge, or Firefox on macOS and from Firefox on Windows and Linux. Banking, email, and single sign-on sites are left out unless you choose to include them.

That's also the difference between the two ways Claude can use the web. The built-in browser is for handing web tasks to Claude while you keep working: gathering research for a report, or collecting this month’s invoices from a vendor portal. Claude in Chrome is for the page you already have open, with the accounts you're already signed in to, such as updating your CRM, working through your inbox, or editing the doc in front of you.

If you already use Claude in Chrome, it keeps working and stays your default; otherwise Claude uses the built-in browser. Switch anytime in Settings → Cowork → Preferred browser.

Staying in control

The built-in browser carries the same prompt injection risks as any AI agent that acts in a browser, where instructions hidden in a page try to redirect Claude. It runs the same safeguards as Claude in Chrome, including the checks that review Claude's actions against what you asked for. We describe them on the Claude in Chrome blog post. Those measures meaningfully reduce the risk but can't eliminate it, so we recommend starting on sites you trust. Read our safety guide for more.

Getting started

The built-in browser is rolling out over the coming week to Pro, Max, Ultra, and Team plans in the Claude desktop app on macOS, Windows, and Linux (in beta). Once it reaches you, it's on by default: give Claude a task that involves a website and the browser opens on its own. On Enterprise plans, it's available now and admins can manage it in Organization settings → Cowork → Built-in browser.

The built-in browser lives in the desktop app. From the web or your phone, Claude can still drive it as long as your desktop app is open and online. On the web without the desktop app, Claude in Chrome remains the way to give Claude a browser.

Transform how your organization operates with Claude

Get the developer newsletter

Product updates, how-tos, community spotlights, and more. Delivered monthly to your inbox.

Please provide your email address if you'd like to receive our monthly developer newsletter. You can unsubscribe at any time.