The Claude in Chrome side panel is now Claude Cowork

Give Claude a task in your browser, work across tabs, and continue the conversation in the desktop, mobile, and web apps.

  • ProductClaude Cowork, Claude apps
  • DateAugust 12, 2026
  • Reading time4 min
  • Share

The Claude in Chrome side panel is now a Claude Cowork session. Conversations are saved to your history, your skills and connectors work in the browser, and a task you start in a tab can be finished on the Claude desktop, web, and mobile apps. It’s available on Max and Team plans today, and is rolling out to Pro users over the coming weeks.

Claude in Chrome is a browser extension that lets Claude see the page you're on and take actions in it, including clicking links, typing text, navigating between pages, and filling out forms, using your existing logins.

Many of the tools you use every day connect directly to Claude, but others don't, such as internal dashboards, legacy systems, and vendor portals. With Claude in Chrome, Claude can work in these apps through the browser.

Until now, a session in the side panel was separate from those in the Claude apps, so context and conversations didn't carry between them. Now, the side panel runs the same Claude Cowork session you use on desktop, web, and mobile for longer, multi-step work. Because sessions live with your account rather than a single device, you can start work in a browser and pick it up later somewhere else.

As an example, say you're putting together a budget spreadsheet and need to pull in invoices from several vendor portals. Now, you can ask Claude in Chrome to collect the amounts and dates, and it will open the tabs, read each invoice, and build the spreadsheet. Then, you can pick the session up in the desktop app to add files from your computer, or import last month's budget and ask what's changed, allowing you to maintain context across surfaces as you work.

Understanding the risks

Claude in Chrome carries the same risks as any AI agent that acts in a browser, chiefly prompt injection. Malicious actors hide instructions in web content, such as a web page, an email, or a document. These instructions may not be visible to you, but they can redirect Claude to take actions you never intended.

Since the pilot, we’ve added a check on Claude’s own actions. Use “automatically approve” and Claude works through a task without stopping for permission at every step. Before anything consequential, like submitting a form, sending a message, or downloading a file, a separate check reviews the action against what you originally asked for and blocks anything that doesn’t match. That creates fewer interruptions while maintaining oversight.

Claude still asks before certain irreversible or costly actions, like making a purchase or sharing personal data. While these measures meaningfully reduce the risk, they cannot eliminate it. Prompt injection is a moving target, so we keep hunting for new attacks and building what we learn into each model we release. We recommend starting on sites you trust, and our safety guide has more best practices.

Getting started

To start using Claude in Chrome, install it from the Chrome Web Store, sign in, and open the side panel. The new side panel is available on Max and Team plans today, and is rolling out to Pro users over the coming weeks. On Enterprise plans, Claude in Chrome is off by default. Admins can turn it on and limit it to approved domains. See the admin setup guide.

You’ll still need to use the Claude desktop app to work with files on your computer or with other applications. Claude in Chrome doesn’t run on other Chromium browsers or on mobile yet.

Transform how your organization operates with Claude

Get the developer newsletter

Product updates, how-tos, community spotlights, and more. Delivered monthly to your inbox.

Please provide your email address if you'd like to receive our monthly developer newsletter. You can unsubscribe at any time.