Making Claude Cowork ready for enterprise

  • Product Claude Enterprise
  • Date April 9, 2026
  • Reading time 5 min
  • Share

Claude Cowork is now generally available on all paid plans. Within companies, Claude Cowork has become a key part of how teams operate: handling tasks, drafting project deliverables, and keeping teams up to date.

Today, we’re introducing organization controls to help teams deploy Claude Cowork company-wide: role-based access controls for Enterprise, group spend limits, expanded OpenTelemetry observability, and usage analytics for admins to see Claude Cowork adoption.

Early signals

Claude Code helped developers transition from handing Claude questions to whole tasks, and we’re seeing the same pattern across the entire organization with Claude Cowork: the vast majority of Claude Cowork usage comes from outside engineering teams. Importantly, functions like operations, marketing, finance, and legal are not handing Claude their core work, but rather the work that surrounds their most critical tasks—project updates, collaboration decks, research sprints, etc.

As early enterprise adopters of Claude Cowork have seen this pattern emerge in one team, they’ve often wanted to roll it out more broadly, opening questions like who gets access, spend management, and how to see what’s happening across teams.

Controls for organization-wide deployment

Deploying agents with Claude Cowork’s capabilities across an organization requires governance and visibility for admin teams. Today, we’re adding more of the controls organizations need:

Role-based access controls. Admins on Claude Enterprise can now organize users into groups — manually or via SCIM from your identity provider — and assign each a custom role defining which Claude capabilities its members can use. Turn Claude Cowork on for specific teams and adjust as adoption grows.

Group spend limits. Set per-team budgets from the admin console. Predictable costs, adjustable as you learn what each team needs.

Usage analytics. Claude Cowork activity now appears in the admin dashboard and the Analytics API. From the dashboard, admins can track Claude Cowork sessions and active users across various date ranges. The Analytics API goes deeper: per-user Claude Cowork activity, skill and connector invocations, and DAU/WAU/MAU alongside existing Chat and Claude Code figures. See which teams are adopting, which workflows are landing, and where to invest next.

Expanded OpenTelemetry support. Claude Cowork now emits events for tool and connector calls, files read or modified, skills used, and whether each AI-initiated action was approved manually or automatically. Events are compatible with standard SIEM pipelines like Splunk and Cribl, and a shared user account identifier lets you correlate OTEL events with Compliance API records. OpenTelemetry is available on Team and Enterprise plans.

Zoom MCP connector. Claude Cowork integrates with the tools your teams already use. Today, Zoom is launching a connector that brings meeting intelligence directly into the Cowork experience. The Zoom connector delivers AI Companion meeting summaries and action items alongside transcripts and smart recordings — helping teams use their conversations on Zoom to create agentic workflows in Cowork. Add Zoom from the connector directory in Claude's settings.

Per tool connector controls. Admins can now restrict which actions are available within each MCP connector across the organization — allowing read access but disabling write operations, for example. Permissions apply org-wide and are configured from the admin console.

How organizations use Claude Cowork

Zapier connected Cowork to their org database, Slack, and Jira to surface engineering bottlenecks—getting back a dashboard, team-by-team analyses, and a prioritized roadmap that Product and Design Ops then copied for themselves. Jamf turned a seven-facet performance review into a 45-minute guided self-evaluation, then built similar workflows for vendor reviews and incident response. Airtree, a venture firm, built a board prep workflow that pulls from a portfolio company's Drive, Slack updates, and competitor news, cross-referenced against the previous prep.

Getting started

Claude Cowork and Claude Code on Desktop are generally available today on all paid plans on macOS and Windows. Download the Claude desktop app at claude.com/download.

For admins deploying Claude across your organization: configure role-based access controls, group spend limits and OpenTelemetry from the admin console. Claude Cowork usage data is available in the admin dashboard, and the Analytics API is documented here.

For a deployment walkthrough, join our April 16th webinar with PayPal.

Transform how your organization operates with Claude

Get the developer newsletter

Product updates, how-tos, community spotlights, and more. Delivered monthly to your inbox.

Please provide your email address if you'd like to receive our monthly developer newsletter. By submitting, you acknowledge the Anthropic Privacy Policy(opens in new tab) and can unsubscribe at any time.