Claude Cowork and chat are now one Claude

You don’t have to choose where a task goes. Claude does more of the work.

  • Product Claude apps, Claude Cowork
  • Date September 16, 2026
  • Reading time 4 min
  • Share

Starting today, Claude Cowork and chat are merging into one Claude. Bring a quick question, or hand over a report due at noon, and Claude takes it from there, even after you’ve closed your laptop. It’s rolling out on Pro, Max, and Ultra plans over the next few weeks, with more plans to follow.

What Claude makes doesn’t need its own place either. Claude Docs and Claude Slides are new today, and Claude Design (opens in new tab) now works inside your conversations too. Ask for a document, and you and Claude write it together. Ask for a presentation, and Claude drafts the slides. You can edit directly, present straight from Claude, or download as PowerPoint or PDF. All three are in beta on paid plans, and Enterprise admins choose when to turn them on. If you use Claude Design on its own, it keeps working as before.

We built Cowork as a separate place for bigger work, and Design for visual work. People used both, and told us the frustrating part was deciding where a task belonged. What they’d started in one also didn’t carry into the other. So we stopped making you choose. Claude can now figure out what a task needs, so what Cowork and Design can do is available from any conversation, with the context, skills, and connectors you already have.

“I could have Claude pull up [my legal research database], and it would pull all the cases, read them, figure out which other cases I might need, download them, and store them in a folder for my personal review.”
Andrew Keller Senior Economist

What it looks like

A weekly report is due at noon. Before you head out, you ask Claude what moved in the pipeline last week, then add: “Write it the way we always do, flag anything that slipped, and put the highlights in five slides for the leadership meeting.” If something’s unclear, Claude asks. You can check progress from your phone on the way to the office. By the time you’re at your desk, the report is waiting as a doc with notes from your teammate, and the slides are ready to open, adjust, and download as PowerPoint. Both came out of the same conversation, so the slides already match the report. You fix a line yourself, leave a comment for Claude on a slide, and share it. Schedule it for every Monday, and Claude starts on the report without being asked.

Anything you make with Claude Design, Slides, or Docs lives at one shareable link you can open on your phone. You can select an element and move it, or tell Claude what you want changed.

You can choose how Claude checks in with you. By default, Claude asks before taking an action. If you’d rather let it keep working and check in only when something needs a closer look, you can turn that on. You keep the final say.

Getting started

If you mostly use chat, you don’t have to do anything different. When you want to hand over something bigger, try the next report or deck you’d normally build yourself. If you’ve been working in Cowork, everything is where you left it: your chats, projects, artifacts, connectors, and skills. When you open the app, pick up where you left off.

This is rolling out to Pro, Max, and Ultra plans first, in the Claude app on web, desktop, and mobile over the coming weeks to existing and new users on these plans. There’s nothing to turn on. Team and Free plans will follow soon, and Enterprise admins will hear from us at least 30 days before anything changes for their organizations.

Update, October 23: the unified experience is now generally available for Claude Enterprise.

Update, November 12: the unified experience is now generally available for Claude Team.

The full list of capabilities is in the Help Center. If you’ve been saving up a big messy project, now’s the time.

Transform how your organization operates with Claude

Get the developer newsletter

Product updates, how-tos, community spotlights, and more. Delivered monthly to your inbox.

Please provide your email address if you'd like to receive our monthly developer newsletter. You can unsubscribe at any time.