Customize Cowork with plugins

We built Cowork to bring the power of Claude Code to everyone. Today, we're adding support for plugins, which let you bundle any skills, connectors, slash commands, and sub-agents together to turn Claude into a specialist for your role, team, and company.

With Cowork, you set the goal and Claude delivers finished, professional work. Plugins let you go further: tell Claude how you like work done, which tools and data to pull from, how to handle critical workflows, and what slash commands to expose so your team gets even better and more consistent outcomes.

Using Cowork with plugins

Plugins work for any use case, but they're especially powerful for tailoring Claude to specific job functions like sales, legal, and financial analysis.

A sales plugin, for example, could connect Claude to your CRM and knowledge base, teach it your sales process, and give you commands for everything from prospect research to call follow ups. You define what goes in the plugin once, and Claude pulls from that context whenever it's relevant.

As your team builds and shares plugins, Claude becomes a cross-functional expert. The rich context you share gets baked into every relevant interaction, so leaders and admins can spend less time enforcing processes and more time improving them.

Plugin marketplace

To get you started, we're open-sourcing 11 plugins built and used by our own team:

  • Productivity — Manage tasks, calendars, daily workflows, and personal context
  • Enterprise search — Find information across your company's tools and docs
  • Plugin Create/Customize — Create and customize new plugins from scratch
  • Sales — Research prospects, prep deals, and follow your sales process
  • Finance — Analyze financials, build models, and track key metrics
  • Data — Query, visualize, and interpret datasets
  • Legal — Review documents, flag risks, and track compliance
  • Marketing — Draft content, plan campaigns, and manage launches
  • Customer support — Triage issues, draft responses, and surface solutions
  • Product management — Write specs, prioritize roadmaps, and track progress
  • Biology research — Search literature, analyze results, and plan experiments

Easily install these directly from Cowork, browse the full collection on our website, or upload your own plugin (which can be built using Plugin Create). They're also available on GitHub for developers. Every component of plugins (skills, connectors, slash commands, and sub-agents) is file-based, so plugins are easy to build, edit, and share. Try customizing each plugin using Claude to make it just right for you and your team.

Getting started

Plugin support in Cowork is available today as a research preview for all paid Claude users. Start with our open-source collection, customize them, or build something entirely new.

Plugins are currently saved locally to your machine. Better support for org-wide sharing and management (support for private plugin marketplaces, etc.) is coming in the weeks ahead.

‍

Transform how your organization operates with Claude

Get the developer newsletter

Product updates, how-tos, community spotlights, and more. Delivered monthly to your inbox.

Please provide your email address if you'd like to receive our monthly developer newsletter. You can unsubscribe at any time.