Cowork and plugins for teams across the enterprise

Admins can now create private plugin marketplaces, with better control over plugins, connectors, and skills. We've also added new plugins and connectors across more departments.

  • ProductClaude Enterprise
  • DateFebruary 24, 2026
  • Reading time7 min
  • Share

Today, we're introducing updates to Cowork and plugins that help enterprises customize Claude to how you work. Plugins turn Claude into specialized agents for every role and department. Now, you can build private marketplaces to distribute them across your organization.

This release also makes plugins easier to build and customize, gives admins more control over marketplaces and connectors, and adds new plugins and connectors across a wider range of job functions. Claude can also now orchestrate across Excel and PowerPoint, working end-to-end and passing context between apps.

‍

Silvern Capital is a fictional company. Most teams in the demo are working in Cowork, with the legal team working in Thomson Reuters CoCounsel Legal — a purpose-built legal agent, reimagined from the ground up using the Claude Agent SDK.

Upgrading the plugin experience

Today we're launching a suite of updates that make it easier to create, use, and manage plugins across your organization.

Admins can now set up plugins from starter templates or build them from scratch, with Claude guiding you through setup by asking questions to tailor skills, commands, and connectors (MCPs) to your company. All of this lives in a new unified menu called 'Customize,' which consolidates plugins, skills, and connectors so admins can see and manage everything in one place.

The connector experience has been overhauled too, with an improved directory, streamlined admin controls, and easier management of which connectors are bundled into plugins. Admins also get more control over what plugins their teams can access, including org-specific marketplaces, private GitHub repositories as plugin sources (in private beta), per-user provisioning, and auto-install.

On the user side, slash commands now launch with structured forms, so running a workflow like 'generate report' or 'dashboard' feels as intuitive as filling out a brief. And Cowork now features company branding throughout, including a redesigned home experience tailored to your organization.

Additionally, we're adding OpenTelemetry support, letting admins track usage, costs, and tool activity across their teams.

New connectors and plugins

Cowork handles complex tasks best when connected to the tools you already use. Connectors bring Claude closer to where your work lives—helping you move faster across tools, not replace the expertise or software you rely on.

New connectors from popular enterprise software providers are now available, including Google Workspace (Calendar, Drive, Gmail), Docusign, Apollo, Clay, Outreach, Similarweb, MSCI, LegalZoom, FactSet, WordPress, and Harvey. And companies like Slack by Salesforce, LSEG, S&P Global, Apollo, Common Room, and Tribe AI (see below) have also built plugins for joint customers to explore.

We're also expanding the library of pre-built plugin templates so more knowledge workers can find value in Cowork. Each was designed with practitioners in the relevant field, so workflows, terminology, and outputs reflect how that work actually gets done. New plugins include:

  • HR: Support people operations across the employee lifecycle, from drafting offer letters and building onboarding plans to writing performance reviews and running compensation analyses.
  • Design: Accelerate design workflows by generating critique frameworks, drafting UX copy, running accessibility audits, and structuring user research plans.
  • Engineering: Streamline day-to-day engineering workflows like writing standup summaries, coordinating incident response, building deploy checklists, and drafting postmortems.
  • Operations: Manage core business operations including process documentation, vendor evaluations, change request tracking, and runbook creation.
  • Brand voice (by Tribe AI): Analyze your existing documents, marketing materials, and conversations to distill your brand's voice into clear, enforceable guidelines.
  • Financial analysis: Support the baseline workflows every finance analyst needs, from market and competitive research to financial modeling and PowerPoint template creation and quality checking.
  • Investment banking: Accelerate deal workflows including reviewing transaction documents, building comparable company analyses, and preparing pitch materials.
  • Equity research: Streamline research workflows like parsing earnings transcripts, updating financial models with new guidance, and drafting research notes.
  • Private equity: Support deal sourcing and diligence by reviewing large document sets, extracting standardized financial data, modeling scenarios, and scoring opportunities against investment criteria.
  • Wealth management: Help advisors analyze portfolios, identify drift and tax exposure, and generate rebalancing recommendations at scale.

Plugins are simple, portable file systems that you own. They work across Cowork and anything built on the Claude Agent SDK, making it easy to create private plugin marketplaces across teams and with industry experts.

““Three waves have reshaped professional work: productivity tools, cloud and search, and now agentic AI. PwC is partnering with Anthropic to bring enterprise-grade agents into the office of the CFO — making finance teams an even more strategic and valuable function by giving every team member the tools to do more ambitious work, make better decisions, and grow the business in ways that weren't possible before.” - Sanjay Subramanian, Anthropic Alliance Leader, PWC”
““For two years, the market has been hyping us up about AI agents like they would be digital employees that work around the clock on a specific, discrete workflow. What Anthropic built is so much better.” - Mark Hines, COO, Blank Metal”

Working across apps

Claude can now also handle multi-step tasks end-to-end across Excel and PowerPoint. Claude can use and pass context from one Office add-in to the other, which makes it possible to assign Claude larger projects, like running an analysis in Excel and turning it into a presentation in PowerPoint. It's an early research preview that points toward Claude working across apps just like we do.

Getting started

All user experience updates for plugins are available to all Cowork users. Team and Enterprise admins can access company branding, provisioning, and MCP controls.

Claude working across Excel and PowerPoint is now available in research preview for all paid plans on Mac and Windows. Download the add-in for Claude in Excel and Claude in PowerPoint to get started.

To learn more about Cowork and plugins for financial services, see our companion blog post.

Transform how your organization operates with Claude

Get the developer newsletter

Product updates, how-tos, community spotlights, and more. Delivered monthly to your inbox.

Please provide your email address if you'd like to receive our monthly developer newsletter. You can unsubscribe at any time.