Cowork and plugins for finance

New plugins built for how finance actually works, plus cross-app workflows that move with you from Excel to PowerPoint to final deliverable.

Today we’re announcing updates to Cowork, including new plugins, so teams across the enterprise can mold Claude to how they want to work. As part of this, we're continuing to build on recent updates to expand what Claude can do for financial services.

Claude now works across Excel and PowerPoint — carrying context between apps to complete multi-step finance tasks end to end. We're also introducing five new finance plugins, new MCP connectors for FactSet and MSCI, and partner-created plugins from LSEG and S&P Global.

For finance professionals, this means that an end-to-end workflow — performing research across market data providers through to updating a model and building the deck — can now happen in a single session, without switching tools or losing context along the way.

From data to deliverable

The work around finance lives in many different places. A deal memo pulls from a model, a model pulls from data, and data feeds back into a presentation. Claude can now move between Excel and PowerPoint without losing context – retrieving data, updating models, and building deliverables as a single continuous task.

An equity analyst can ask Claude to analyze earnings, update a financial model, and build a summary slide – all without switching tools. When inputs change, Claude automatically updates the rest of the workflow.

Claude working across Excel and PowerPoint is now available in research preview for all paid plans across Mac and Windows.

New finance plugins

We’re introducing five new Anthropic-built plugins, and several plugins built by partners. Each brings the domain expertise, expected output quality, and workflow patterns relevant to how that function actually operates.

The 5 Anthropic-developed plugins are all available now in our public repository.

  • First, the financial analysis plugin supports baseline workflows all finance analysts need, across market and competitive research, financial modeling, and powerpoint template creation and quality checking.

Additional plugins support workflows specific to key finance functions:

  • Investment banking helps bankers with deal workflows: reviewing transaction documents, building comparable company analyses, and preparing pitch materials.
  • Equity research accelerates research workflows—parsing earnings transcripts, updating financial models with new guidance, and drafting research notes.
  • Private equity is built for deal sourcing and diligence. Claude can review large document sets, extract standardized financial data, model scenarios, and score opportunities against investment criteria.‍
  • Wealth management helps advisors analyze portfolios, identify drift and tax exposure, and generate rebalancing recommendations at scale.

Beyond these five plugins, finance professionals also rely on proprietary data and specialized platforms that no general-purpose plugin can replicate. Our partners have built their own connectors and plugins that bring institutional data directly into Claude’s context, so user workflows are grounded in the exact sources their teams already trust.

Partner-led connectors and plugins

In addition to existing financial MCP connectors we already support, two new MCP connectors give Claude direct access to institutional data platforms.

  • The FactSet connector brings real-time market data, fundamental analysis, earnings estimates, and research insights into Claude, to enhance users’ financial analysis and investment research workflows with trusted, institutional-quality data.
  • The MSCI connector brings MSCI’s trusted index data into Claude, enabling users to access MSCI’s proprietary index data and quickly gain insights into index performance, exposures, constituents and methodologies.

Several partners are also launching their own plugins, which can be found in the same financial services plugins repository above.

  • The S&P Global plugin brings Capital IQ Pro into Claude’s context. Skills include company tear sheets, industry transaction summaries, and earnings call previews.
  • The LSEG plugin gives financial professionals direct access to LSEG’s market data and analytics from within Claude. Build DCF models with live yield curves, draft morning notes with real-time news, rebalance portfolios with current cross-asset pricing, and analyze deals with actual financing economics. Available for users with active LSEG data entitlements.

Getting started

All Anthropic-developed plugins – financial analysis, investment banking, equity research, private equity, and wealth management – are available today and can be found in our public finance plugin repository, as are the partner-developed plugins from LSEG and S&P Global. You can install them directly or use them as a starting point to customize for your firm’s specific workflows, terminology and needs.

To connect Claude to FactSet, MSCI, or your other enterprise data sources, visit the connector directory in Claude’s settings. From there, admins can authorize connections and bundle them into plugins for their teams.

To get started with Claude working across Excel and PowerPoint, download the add-in for Claude in Excel and Claude in PowerPoint. For a broader look at Cowork and plugin updates across every function, see the companion blog post.

‍

‍

Transform how your organization operates with Claude

Get the developer newsletter

Product updates, how-tos, community spotlights, and more. Delivered monthly to your inbox.

Please provide your email address if you'd like to receive our monthly developer newsletter. By submitting, you acknowledge the Anthropic Privacy Policy(opens in new tab) and can unsubscribe at any time.