Claude Cowork is coming to mobile and web

Your work goes everywhere with you, and keeps going without you.

  • ProductClaude Cowork
  • DateJuly 7, 2026
  • Reading time4 min
  • Share

Claude Cowork is rolling out to mobile and web so your sessions and files go where you go, on any device. Beta access is rolling out over the next several weeks starting with Max users, with more plans to follow.

The work around the work

Cowork is where you hand Claude a task, and it works across your files, calendar, email, messaging app, the web, and the other tools you connect until the job is done.

AI agents made their name writing code. But when we looked at how people use Claude Cowork, more than 90% of it wasn’t software development. Most of it was everyday knowledge work, and the largest categories were business operations and content creation: reconciling the quarter’s spend and drafting the variance memo, turning a folder of contracts into a renewals tracker with the risks flagged, building tomorrow’s client deck from call transcripts and pipeline data. Together, that’s roughly half of all usage. It's the work around the work: rarely in anyone’s job description, but a large share of everyone’s week.

What changes today

Everyone asks AI for answers. Handing it the work is different, and people keep giving Claude bigger jobs. Work like that doesn’t fit in one sitting. It accumulates overnight, between meetings, on the train. Until today, Cowork lived on your laptop, so the work stopped when you stepped away. Now it doesn’t. Three things change:

Your work follows you. Start a task at your desk, check on it from your phone, and pick up the finished output anywhere.

Work continues in the background. Close the laptop and head to your meeting; Claude keeps going. Scheduled tasks now run with no device online. Set Monday’s client prep for 6 am: Claude works through the email threads, transcripts, and recent news, builds the briefing doc, and leaves the follow-up email drafted but unsent. Review it over coffee.

The decisions still come to you. When Claude reaches a call only you can make, it asks, and the question reaches your phone. You can redirect a draft mid-meeting and Claude keeps going, on the right path. Nothing ships until you’ve reviewed and approved it.

“"I built a dashboard to track my clients while traveling. I started on my laptop and picked the session up on my phone while waiting for my bag to come out. It just held the thread." - Armmand Hosseini, Customer Success, Ramp”

Desktop remains the place for deep work, and it’s the full Cowork experience, where Claude can also use your local files and browser. Users who couldn’t install a desktop app can now use Cowork too.

Two more changes you'll notice: on web and desktop, chat and Cowork now share one home, and your projects and artifacts live together across both. Delegating is now as easy as asking.

Getting started

On the web, start a Cowork session from the home screen at claude.ai. On mobile, open Cowork from the sidebar of the Claude app for iOS and Android. For the full experience, download the Claude desktop app. For what’s available on each surface, see the Help Center.

Start with something already on your plate: point Claude at the folder, the thread, or the half-finished deck, and describe what done looks like. To mark the launch, we’re extending doubled Cowork usage limits through August 5, so there’s plenty of room to try bigger tasks.

Transform how your organization operates with Claude

Get the developer newsletter

Product updates, how-tos, community spotlights, and more. Delivered monthly to your inbox.

Please provide your email address if you'd like to receive our monthly developer newsletter. You can unsubscribe at any time.