Claude can now create and edit files

Describe what you need and get back ready-to-use spreadsheets, documents, presentations, and PDFs instead of just text responses.

  • ProductClaude apps, Claude Enterprise
  • DateSeptember 9, 2025
  • Reading time4 min
  • Share

Editor's note: Mentions of Max in this post from before October 30, 2026 include what are now the Max and Ultra plans.

Update:Ā Now generally available for paid plans with network and egress controls (October 21, 2025).

Claude can now create and edit Excel spreadsheets, documents, PowerPoint slide decks, and PDFs directly in Claude.ai and the desktop app. This transforms how you work with Claude—instead of only receiving text responses or in-app artifacts, you can describe what you need, upload relevant data, and get ready-to-use files in return.

File creation is now available as a preview for Max, Team, and Enterprise plan users. Pro users will get access in the coming weeks.

What you can do

Claude creates actual files from your instructions—whether working from uploaded data, researching information, or building from scratch. Here are just a few examples:

  • Turn data into insights: Give Claude raw data and get back polished outputs with cleaned data, statistical analysis, charts, and written insights explaining what matters.
  • Build spreadsheets: Describe what you need—financial models with scenario analysis, project trackers with automated dashboards, or budget templates with variance calculations. Claude creates it with working formulas and multiple sheets.
  • Cross-format work: Upload a PDF report and get PowerPoint slides. Share meeting notes and get a formatted document. Upload invoices and get organized spreadsheets with calculations. Claude handles the tedious work and presents information how you need it.
Image of three prompts with the resulting Excel, Document, and PDF files.

ā€

Whether you need a customer segmentation analysis, sales forecasting, or budget tracking, Claude handles the technical work and produces the files you need. File creation turns projects that normally require programming expertise, statistical knowledge, and hours of effort into minutes of conversation.

How it works: Claude’s computer

Over the past year we've seen Claude move from answering questions to completing entire projects, and now we're making that power more accessible. We've given Claude access to a private computer environment where it can write code and run programs to produce the files and analyses you need.

This transforms Claude from an advisor into an active collaborator. You bring the context and strategy; Claude handles the technical implementation behind the scenes. This shows where we’re headed: making sophisticated multi-step work accessible through conversation. As these capabilities expand, the gap between idea and execution will keep shrinking.

Getting started

To start creating files:

  1. Enable "Upgraded file creation and analysis" under Settings > Features > Experimental
  2. Upload relevant files or describe what you need
  3. Guide Claude through the work via chat
  4. Download your completed files or save directly to Google Drive
Image of toggle to turn on

Start with straightforward tasks like data cleaning or simple reports, then work up to complex projects like financial models once you're comfortable with how Claude handles files.

This feature gives Claude internet access to create and analyze files, which may put your data at risk. Monitor chats closely when using this feature. Learn more.

Transform how your organization operates with Claude

Get the developer newsletter

Product updates, how-tos, community spotlights, and more. Delivered monthly to your inbox.

Please provide your email address if you'd like to receive our monthly developer newsletter. You can unsubscribe at any time.