Build live dashboards and animate explainers with Claude 

Claude Dashboards and Claude Motion are now in beta. Docs, Slides, and Design are out of beta and on every Claude plan, including Free.

  • Product Claude apps, Claude Design, Claude Cowork, Claude Code
  • Date October 8, 2026
  • Reading time 6 min
  • Share

Starting today, Claude can turn your data into a dashboard that stays current, and your ideas into an animated explainer for your next presentation. Claude Dashboards connects to a data platform like BigQuery, Databricks or Snowflake, or a CRM tool like Salesforce, and is in beta on paid plans. Claude Motion is in beta on Team and Enterprise. Claude Docs, Slides, and Design are out of beta and available on every plan, including Free.

Asking questions about company data usually means filing a ticket or writing SQL. And ideas that would land better in motion usually end up as another static slide. So people wait, or skip it. Claude could already help with parts of this. Now you can ask for the dashboard or the animation itself, and see how Claude made it. Each chart shows the query behind it, and each animation is built as code you can edit. Claude makes the first version, and you decide what gets shared.

Claude Dashboards: ask quick questions of your company’s data

Connect your company’s data platform, such as Amazon Redshift, BigQuery, ClickHouse, Databricks, or Snowflake, and ask a question in plain language. Claude pulls answers from your data, builds the dashboard, and keeps it current as the data changes. It works with your other connectors too. For example, you can ask for a dashboard of your Salesforce opportunities. Dashboards work well for quick, exploratory questions, like how this week’s signups compare with last month’s. Click any number to see the query behind it, or ask Claude to explain it. Each chart shows when its data was last refreshed.

Claude builds a bike share dashboard from a year of ride data, with trip totals and charts of rides per day and by hour.

Dashboards work alongside your BI and analytics tools. When a question needs deeper analysis, send the dashboard from Claude straight to Amplitude, Grafana, Hex, Mixpanel, Omni, Perplexity, PostHog, or Sigma and pick up the analysis from there, with Databricks Genie, Looker, monday.com, and Tableau coming soon.

Claude Motion: explain your ideas with animation

Ask Claude to turn a quarterly report into a 30-second explainer for an all-hands, add motion to a chart in a board deck, or make a product walkthrough for customer onboarding. Claude builds an animation from your prompt, and it plays like a short video. You can adjust it in the editor or ask Claude to change it, then download it as an MP4 file.

Typing “/motion” in the Claude message box brings up the Motion option.

Claude Motion is built for explaining your own work. Claude writes code that animates your text, charts, shapes, and images, so you can change any word, number, or timing. It doesn’t use a video generation model, so there’s no generated footage and no AI-generated people. When you want to take it further, open it in Adobe, Descript, HeyGen, Higgsfield, invideo, Luma AI, or Runway, with Canva and Captions coming soon.

Docs, Slides, and Design are ready for everyday work

Since we introduced Docs, Slides, and Design in every Claude conversation (opens in new tab), people have made more than 45 million docs, decks, and designs in Claude. Most of what we’ve shipped since came from your feedback, and it makes them easier to use every day. So we’re taking the beta label off.

  • Ready for enterprise. Artifacts now support CMEK, and admins choose which artifact templates their organization uses.
  • Edit with your team. Your team and Claude can work on the same doc, deck, design, or dashboard.
  • Share beyond your team. Share slides, designs, dashboards, and animations with people outside your organization, or with anyone who has the link, if your admin allows it.
  • Exports that keep your formatting. PowerPoint and PDF downloads look like what you made in the editor, and decks go straight to Google Slides as editable files.
  • Edit on your phone. Change a doc, deck, or design in the Claude mobile app.

Claude Design has moved into Claude

Claude Design started at its own URL, claude.ai/design. Since September 16, Design also works inside every Claude conversation, where it can use your context, files, and connectors. Running two versions slows down fixes for both, so we’re folding the standalone site into Claude. It stays at claude.ai/design (opens in new tab) until December 14, so you have time to move over.

  • Migrate your design systems today. On the Artifacts page in Claude, click "Migrate team design systems." One migration brings over every design system in your organization, and the originals stay unchanged in the standalone version until it closes.
  • Your projects need nothing from you yet. They keep working in the standalone version until it closes.
  • Save your chats and comments. Chats with Claude and comments on your projects stay in the standalone version and won't be available after it closes. Public links to standalone projects stop working then too.

Read the migration guide (opens in new tab) for more information.

Getting started

Open Claude and ask for what you need, like “Build a dashboard of this quarter’s revenue by region,” “Animate how our pricing plans compare for the sales kickoff,” or “Turn these notes into a deck for Monday.” Start with the dashboard you’d wait for, or the report that needs more than a slide.

For Enterprise admins: Dashboards and Motion are off by default, and you can turn them on in Organization settings > Artifacts. Docs, Slides, and Design turn on by default October 15, or you can turn them on today.

Transform how your organization operates with Claude

Get the developer newsletter

Product updates, how-tos, community spotlights, and more. Delivered monthly to your inbox.

Please provide your email address if you'd like to receive our monthly developer newsletter. By submitting, you acknowledge the Anthropic Privacy Policy(opens in new tab) and can unsubscribe at any time.