Deploying Claude across financial services

In this guide, we share how financial services firms are using Claude to compress their most time-consuming work, including customer examples and a practical adoption roadmap.

  • ProductClaude Cowork, Claude Enterprise
  • DateMay 5, 2026
  • Reading time3 min
  • Share

Across the financial services industry, firms are running Claude in research, deal work, underwriting, claims, model reviews, and month-end close. Most are running more than one Claude product to do it: Claude for chat and research, Claude Cowork for project-level work that spans files and apps, Claude Code for quantitative and engineering teams, Claude for Microsoft 365 for the hours spent in Excel, PowerPoint, Word, and Outlook, and the Claude Platform and Claude Managed Agents for building and deploying custom applications and agents.

To help leaders chart their rollout, we put together a practical deployment guide for financial services. It covers each product, the pre-built finance agent reference architectures Anthropic has shipped, and a three-phase adoption playbook firms can run against today.

In this guide, we share:

  • A product matrix for when to use Claude Chat, Cowork, Code, the Microsoft 365 add-ins, the Claude Platform, and Claude Managed Agents
  • 10 pre-built finance agent templates, including pitch builders, market researchers, KYC screeners, general ledger reconcilers, and month-end closers
  • Customer stories from AIG, Commonwealth Bank of Australia, IG Group, and Moody's
  • A three-phase adoption playbook—foundation, pilot, scale—with the actions and pro-tips that work at each stage
  • Use cases organized by sector, across investment banking and private equity, wealth and asset management, and retail and commercial banking

The guide is built for AI leaders deciding where Claude fits inside their firm and the engineers who will roll it out.

Check it out, here.

Get started with Claude for Financial Services today.

‍

Transform how your organization operates with Claude

Get the developer newsletter

Product updates, how-tos, community spotlights, and more. Delivered monthly to your inbox.

Please provide your email address if you'd like to receive our monthly developer newsletter. You can unsubscribe at any time.