Put Claude to work on your computer
In Claude Cowork and Claude Code, Claude can use your computer to point, click, and complete tasks. Dispatch lets you assign them from your phone.
Update, December 11, 2026: Dispatch in Claude Cowork is now retired. Claude Cowork can now run in the cloud, so you can start and check on tasks from web, desktop, or mobile. Learn more.
In Claude Cowork and Claude Code, you can now enable Claude to use your computer to complete tasks. When Claude doesn’t have access to the tools it needs, it will point, click, and navigate what’s on your screen to perform the task itself. It can open files, use the browser, and run dev tools automatically — with no setup required.
This feature is now available in research preview for Claude Pro, Max, and Ultra subscribers. It works especially well with Dispatch, which lets you assign Claude tasks from your phone.
How Claude uses your computer
Claude will reach for the most precise tool first, starting with connectors to services like Slack or Google Calendar. When there isn’t a connector, Claude can directly control your browser, mouse, keyboard, and screen to complete tasks. It will scroll, click to open, and explore as needed, always asking for your explicit permission first.
We’ve built this capability with safeguards that minimize risk, including prompt injection. When Claude uses your computer, our system will automatically scan activations within the model to detect such activity. You also have the ability to stop Claude at any point, and Claude will always request permission before accessing new applications.

Computer use is still early compared to Claude’s ability to code or interact with text. Claude can make mistakes, and while we continue to improve our safeguards, threats are constantly evolving. We recommend starting with the apps you trust and not working with sensitive data. Some apps are off-limits by default for this reason. You can learn more about safety best practices here.
Message Claude from anywhere
Last week, we released Dispatch: a new feature in Claude Cowork (and now available in Claude Code) that lets you have one continuous conversation with Claude from your phone or your desktop. You can assign Claude a task on your phone, turn your attention to something else, then open up the finished work on your computer.

With Dispatch, you can tell Claude to automatically check your emails every morning or pull some metrics every week, or spin up a Claude Cowork or Claude Code session for a report or a pull request.
Claude’s new computer use capability makes Dispatch even more helpful. Now, Claude can use your computer on your behalf while you’re away. For example, to create a morning briefing while you’re on the train; make changes in your IDE, run tests, and put up a PR; or keep your 3D printing project moving according to your initial plan.
Getting started
Claude’s computer use capability in Claude Cowork and Claude Code is in research preview. It won’t always work perfectly: complex tasks sometimes need a second try, and working through your screen is slower than using a direct integration. We're sharing it early because we want to learn where it works and where it falls short—just like we did with Claude Cowork.
It is available now for Claude Pro, Claude Max, and Claude Ultra subscribers, and computer use in Claude Code is in beta on Team and Enterprise plans. Computer use is supported on macOS and Windows, and you'll need to enable it in the desktop app settings. You’ll also need to make sure your desktop app is awake and running. From there, you can pair it with the mobile app and try handing off a task from your phone.