Don't let infrastructure slow down your agent build

Enterprise agent projects are rarely delayed because the agent is too hard to build. More often, they are blocked on data, access, and infrastructure.

  • Product Claude Platform
  • Author Alexander Bricken
  • Date December 14, 2026
  • Reading time 20 min
  • Share

In our Notes from the Field series, Anthropic forward deployed engineers and technical deployment leads share best practices from real customer deployments.

An agent is production-ready when it reaches systems through one governed route, records a transcript of every run, and has quality eval results on realistic business data.

In our experience, the agent itself is rarely what slows a project down. The delays come from the infrastructure around it, which usually belongs to several different teams. We learned this the hard way: when we started building agents, we ran into the same coordination problems and didn't know what to ask for either. It's still the pattern we see most often.

When we asked 15 of our forward deployed engineers about their recent deployments, 14 said the infrastructure the agent needed wasn't in place when work began. On one project, data access took about five months; on another, production MCP servers took about two.

You can see this issue reflected in the types of agents that get built as well. Earlier this year we analyzed nearly a million tool calls made by agents on our public API. Almost half were for software engineering. Finance, sales, and customer service were each only a few percent.

We think part of the reason is that software teams already have what an agent needs: code it can read, a place to run, and tests that show whether the work is right. Most teams in an enterprise don't start with these.

Requesting dependencies early accelerates the development life cycle.

The challenge is that often each requirement (expert knowledge, production data, access to internal systems, etc.) depends on another team, which creates organizational delays. This creates cumulative delays, ultimately adding months to the overall time to bring an agent to production.

In this post, we describe the main pieces of infrastructure an enterprise needs and how teams can gather them so they don't discover what's missing on the first eval run.

Sample project

Throughout this post we follow a hypothetical agent helping the accounts payable team at a manufacturer. It investigates invoice exceptions, which are supplier invoices that don't match the purchase order or the goods receipt behind them.

For each exception, it reads all three documents, looks up the supplier's contract terms, decides on a cause (a missing receipt, a freight charge, a duplicate invoice), and proposes a resolution.

The difference between a single LLM call, a workflow, and an agent.

Figure 2. A single call can be tested by comparing its output with an expected one. A workflow follows a path set in code, so each step can be tested the same way. An agent acts on systems over many steps, so a test needs tools to call, data behind those tools, and a way to check what changed.

The production-ready stack

A production-ready agent (and your evals) depends on the following pieces of infrastructure.

  1. Backend access and capacity give the agent a way to call your systems through APIs without overloading them.
  2. A test case schema and data intake let experts contribute the first test cases right away. Frozen copies of real data then add realistic inputs and expected outputs in the same schema.
  3. An MCP gateway gives the agent one governed way to reach systems, and decides whether a call goes to a frozen copy or to production.
  4. An agent runtime runs your agent at scale, the same way in evals and in production.
  5. An observability platform keeps every transcript, recorded with the versions that produced it, and lets experts read them and say what went wrong. This can be used during evaluations or in production.
  6. An evaluation harness runs every task through the agent, grades the results, and reports a score. It can also gate each release and score the agent in shadow mode, where it runs alongside the human process without making real decisions.
  7. An agent release CI/CD pipeline runs newly tagged versions of your agent against regression eval sets prior to release, only promoting agents that pass the thresholds you're comfortable with.

Security, governance, and compliance requirements also apply. We don't cover them in depth in this article, because most enterprises settle them when they first adopt Claude, not when they build a particular agent.

The production-ready stack runs the agent, and expert feedback goes into the next run.

Figure 3. The production-ready stack. Closed cases from the frozen copy load into the test case schema beside the ones experts wrote (1). The evaluation harness takes the test cases and an agent config (2) and starts trials in the runtime (3). The agent's tool calls go through the gateway to the frozen copy (4). Transcripts are stored in the observability platform (5), experts review them there (6), and their new test cases and rule fixes go into the next run (7). Backend access and capacity apply to the live systems on the production route.

What each component does and what happens without it

1. Backend access and capacity

Without API access to a system, the agent has no tool to call in a production environment. Exposing that access is the system owner's work, and it can take months depending on the organization.

In our experience, capacity is a frequently overlooked issue. This is because most internal systems are built for humans and haven't been exposed via APIs. The servers are rate limited, so a human clicking is usually fine, but the limit isn't set to support multiple concurrent agent tool calls.

2. A test case schema and data intake

Before any production launch, you need to evaluate the agent. You gain confidence in it by running evals on realistic data, through the same gateway and runtime it will use in production. Evals also give you a set of target outcomes and a bar to build against as you iterate on your agent's specification in a process known as "hillclimbing."

We cover many of the best practices and mechanics of agent evals in Demystifying evals for AI agents, so here we will focus on the main dependency, which in this case is expert judgment.

A common challenge here is that experts can rarely put years of career judgment into words on request. In our example, if we ask the accounts payable team to immediately document all of their accounts payable knowledge, they would definitely struggle. What a team like this can do, though, is look at a specific exception, read what the agent concluded, and say "that's wrong, a small overage from this supplier is always the freight surcharge."

When AI applications were simpler, test cases were easy to write. Demystifying evals for AI agents says that 20 to 50 simple tasks drawn from real failures is a great start. That still holds.

But as models have improved, production agents have become more complex, and so have their test cases. An expert can't write a strong test case without realistic data to base it on, and that data is often unavailable. A representative sample of the process is hard to assemble, and your operations team has to label cases by hand. That work competes with running the business, so it gets postponed, and the agent you built waits to be evaluated.

When collecting data, you need to agree on a schema with your experts. A schema improvised for the first five test cases often has to be redone later. Then give the team an approved channel to submit test cases in that format. Make sure the tests from historical data and handwritten expert test cases conform to one coherent test set.

This often means discovering the process the business already uses to record its inputs and outputs. For example, in accounts payable, an exception arrives, a person investigates it, and the resolution they choose is saved in the same system. Every closed case is a worked example, so the test set grows from a few handwritten test cases to a representative sample without a redesign.

This can be hard in practice, especially with large data volumes and PII. We recommend starting with only the tables your process reads and writes and agreeing with data owners on how often to copy them and who can see them.

Often, you must work with engineering teams to set up staging or UAT environments that automatically create time-stamped replicas of backend data needed for eval creation. On one FDE engagement, the eval data held customer PII, so we agreed to only work with it inside the customer's network.

The data is then labeled and transformed into eval examples according to the pre-defined schemas, often with input and feedback from subject matter experts. When you run the agent on these examples, hide each case's resolution and anything recorded after it, so the agent can't look up the answer.

A snapshot turns past decisions into ground truth.

Figure 4. Every closed case already holds an input and a human decision. A frozen copy captures both, so ground truth exists before the agent does. Without one, the operations team has to recreate it by hand.

3. An MCP gateway

An agent reaches your systems through MCP servers. Without an MCP gateway, every system is a separate integration with a separate approval. This can slow processes down as agents scale. You also have no single place to control which data the agent can reach, so moving it from historical data in evals to live data in production means reconfiguring each connection separately.

In the worked example, our invoice agent needs to call three MCP servers:

  • Purchasing: purchase orders and goods receipts
  • Invoices: invoice lines and payment status
  • Supplier master: supplier details and contract terms

Connected directly, each one needs its own credential, its own security review, and its own audit log.

A gateway puts one authenticated endpoint in front of all of them. Give the agent one URL and a separate credential for each environment, and let the gateway check identity, authorize each tool, log every call, and pick the route based on that credential. Keep each credential in your company's secrets vault, so the runtime fetches it at start and it is never written into the agent's code or config.

The same gateway can serve every AI tool in the company, such as Claude.ai, so the work benefits far more than this one agent. Having a gateway also gives you a single point that every tool call passes through, so you can record each call and its response there and add them to your logs and transcripts.

An MCP gateway controls access to the snapshot and to production systems.

Figure 5. The agent makes the same tool call in both environments. The gateway routes calls, but the tools behind it decide how well the agent works. Writing effective tools for agents covers this in detail.

4. An agent runtime

The first version of an agent usually runs on an engineer's laptop. That works for a demo. For the invoice agent, 100 test cases with five trials each is already 500 runs.

Without a shared runtime, a few hundred runs in sequence are too slow, state is hard to maintain between errors, and nobody else can reproduce the result. The score also means less, because the environment you tested is not the one you deploy.

A runtime allows you to pin the harness, package it in a container, and set a network policy with resource limits. In most enterprises, that policy sends the runtime's outbound traffic through the company's egress proxy, which has to allow each host the agent calls. This is where your evaluation and production agent should run. Claude Managed Agents is one option if you don't want to build it yourself.

5. An observability platform

Without an observability platform, you can't explain an eval or production failure, which means you can't fix it either.

Every agent run produces a transcript: each tool call the agent made, what came back, and what it decided next. An observability platform provides a schema for processing agent transcripts across your business. Each transcript can be written to durable and searchable storage, alongside the test case or ID associated with real data and the versions of everything that produced it. When you notice a disagreement in results, you can open the transcript and debug the agent behind it.

It is also where experts review the agent's work. Engineers can't judge whether an exception was resolved correctly, and experts won't read raw JSON.

In many of our FDE engagements, an observability platform has helped us catch problems that would otherwise have been missed, because it lets us drill down into the specific problem the agent is facing as quickly as possible.

On one engagement, the agent was getting cases wrong, and its summaries only said that some of the data wasn't available. The traces showed that the tool fetching that data was failing on every call because an input key needed to be trimmed. We fixed it with one line of code.

A mock-up of a lightweight frontend for viewing and labeling eval runs, test cases, and transcripts.

Figure 6. A mock of an observability platform. Each run has a score. An expert opens a run, picks a failed test case, reads the transcript and the agent's reasoning down to the step that went wrong, and leaves a verdict and a comment.

Transcripts also make self-improving loops possible, and many of the agents we deploy use one. To accomplish this, a second agent looks for common failure modes across many transcripts and turns the most important ones into evals. It then hillclimbs on those evals by adjusting the first agent or its architecture. Keep some evals out of this loop as a holdout set, so you can tell whether the agent is improving or overfitting. Automating eval design and hillclimbing with Claude shows how to set this up with Claude Code.

Stored transcripts let a second agent improve the first.

Figure 7. A self-improving loop. A second agent reads transcripts from the observability platform, turns common failures into evals, and uses those evals to improve the first agent.

The observability platform also needs approvals of its own. Transcripts contain whatever the agent read, so compliance will want to decide where they are stored, who can open them, and how long they are kept. The review page shows the same records, so it has to be hosted inside your network, with single sign-on and a deployment approval.

6. An evaluation harness

An evaluation harness runs your test cases against the agent and scores the results in a scalable way.

Without it, an eval is an engineer running tasks by hand and pasting answers into a spreadsheet. That fails at scale, and runs stop being comparable because each one was done slightly differently.

The evaluation harness loads each test case and starts a trial on the agent runtime. When the agent finishes, the harness runs the graders and writes the results to the observability platform. During an eval, the agent's changes are saved to a log instead of your real systems, and the graders check that log. You should be able to do all of this with one command.

We recommend building the harness on synthetic data in parallel with work on the rest of the stack. After launch, you can reuse it as a regression test whenever you change the model, the prompt, or a tool.

It's also worth sampling production runs and turning new failures into test cases. This will give you new samples to grow your test set. Equally, the evals need maintenance in order to give a high-quality signal. When the business process changes, we recommend refreshing the frozen copy and the test cases. Experts should also check regularly that the graders still score in the correct way.

What to request in week one

RequestWhat to ask forWho usually owns itWhat can slow it down
Production data accessRead-only access to workstream input and output data sourcesBusiness unit IT or central platform infrastructure teamsApprovals and sign-offs from requisite teams
Backend access and capacityAPI access to each live system the agent will call, its connection and rate limits, and a replica to load test with bursts and retries before the first production runSystem ownersExposing an API, provisioning the replica
Test case schema and data intakeAn agreed schema for test inputs and expected answers, and 5 test cases written by expertsBusiness sponsor, experts, data governance, system ownersExpert availability, data access sign-off
MCP gatewayOne endpoint for all systems, with a separate service identity and route for evals and for productionPlatform, securityDesigning authentication, opening a network path to private systems
Agent runtimeA place to run the agent (usually a sandboxed container), plus the agent harness and the infrastructure that starts and manages runsPlatform, securitySecurity review of the sandbox and its outbound network access
Observability platformApproved storage for transcripts, a policy on who can see them and how long they're kept, and a place to host the platformCompliance, platformDeciding how sensitive the transcripts are, getting approval to deploy
Evaluation harnessA named engineer with time to build the runner and the first gradersThe team building the agentLack of dedicated engineering bandwidth
Security and compliance requirementsA written list of the information security, privacy, and audit requirements for the agent and each component, before design startsSecurity, compliance, auditRequirements spread across several teams

A few questions tell you quickly how far from production-ready you are:

  • Can the agent read realistic data today without touching prod (in an eval environment)? Can it retrieve production data?
  • If you run the same test case twice, a week apart, will the inputs be identical?
  • Does switching from eval to production require any change to the agent itself?
  • Can someone other than the agent's author start a full run of an evaluation?
  • Is there an approved place to deploy the agent, with its network policy reviewed?
  • For a failed test case from last week, can you open the transcript and name the agent version that produced it?
  • Do your experts know how many test cases to write, in what format, and by when?
  • Do you have the security and compliance requirements in writing?
  • Do you know how much agent traffic each live system can handle?

It helps to agree on the ownership of these outcomes. We suggest a simple split: the team building the agent owns the evaluation harness and the observability platform. System owners own the MCP servers in front of their systems and the capacity behind them. Security and data governance own access and retention. The business owns the test set and the expert time to review results.

We also recommend asking information security, privacy, and auditing teams for their requirements before you start production-grade building.

When you don't need all of this

It won't always be critical to set up the infrastructure described above. Here are some examples of where you might not ask for everything up front.

  • You're still deciding whether the use case is worth it. Build the prototype on mock data and show it as quickly as possible. Claude is very good at working backwards from prototypes, so we generally recommend doing this in all instances. Additionally, a live demo that looks real will persuade your teams more than any architecture diagram.
  • The task is a single model call with no tools. A spreadsheet of inputs and expected outputs and a short script are enough. There is no environment to isolate.
  • The agent only reads static documents. If the agent is doing something over static data, we recommend using one of our agentic products, like Claude Code.
  • You're looking for an early win. You can achieve a lot with scheduled tasks in Claude.ai or other simple workflows/agents. You don't need all of this infrastructure if you're looking for quick results and the security and compliance risks are low.

We recommend prioritizing value over building a holistic system that covers all use cases. On one recent engagement, a customer asked us for help with agent platform infrastructure. We agreed with them to pick a few real agent use cases first, and to use those to decide and validate the platform work.

To learn more, we recommend you:

Acknowledgements

Written by Alexander Bricken. I'm grateful for contributions from Alex Paris, Mikaela Grace, Tobias Harrison, Michael Segner, and Willem Pienaar. This work reflects the collective efforts of our Applied AI and Forward Deployed Engineering teams at Anthropic.

Transform how your organization operates with Claude

Get the developer newsletter

Product updates, how-tos, community spotlights, and more. Delivered monthly to your inbox.

Please provide your email address if you'd like to receive our monthly developer newsletter. You can unsubscribe at any time.