The enterprise guide to securing coding agents

How security and technical leaders can understand and bound risk as they scale Claude Code

  • Product Claude Code
  • Date November 23, 2026
  • Reading time 18 min
  • Share

Shipping fast and secure

Coding agents likely write code and open pull requests at your organization already. For many leading enterprises, they are reviewing, testing, and merging it too.

For example, after standardizing on Claude Code across its engineering organization, Salesforce¹ reported:

79%

more pull requests merged per developer at Salesforce

5%

fewer total incidents at Salesforce

As agents do more, technical and security leaders must mitigate risks like prompt injection and privilege abuse with layered controls such as checked permissions and bounded environments.

The first two chapters focus on scoping the risk. We discuss the requirements every AI provider should meet and four agentic risks to mitigate.

The next three chapters focus on bounding the risk. We highlight the defensive layers you can deploy with Claude Code as well as how to centrally manage and enforce those controls.

This guide aims to provide a helpful agent security framework that can give organizations the confidence and trust to run agents effectively at scale.

Diagram of the components of defending an AI agent: external checks on inputs, a probabilistic model inside an environment with a hard ceiling, and external checks on actions going out.
The components of defending an AI agent: the model, the environment around it, and external checks on what goes in and what comes out.

This guide is written for organizations on Claude Team and Enterprise plans. If you reach Claude through a cloud provider such as AWS, Google Cloud, or Microsoft Azure, the same principles and local controls apply.

01 Setting the bar for agent security

Six questions for every coding agent · Applying SaaS requirements to your AI provider

“A CISO's responsibility in the age of agentic AI is not to achieve zero risk. Instead, our jobs are to make agentic risk legible and bounded. This way, we can deliberately accept what we can manage, so the business moves on our terms instead of around us.”

Jason Clinton, Deputy CISO at Anthropic

Six questions for every coding agent

Here are six questions leaders can ask when evaluating coding agents to verify they are enterprise ready.

Question to askWhy you should careGood answerWeak answer
Does the model refuse when it should?The model is the first check on a harmful request, making a bad action less likely.Refusal trained into weights, with published rates."Our system prompt instructs the model to decline."
Are actions automatically inspected outside the model before they run?External checks can catch when the model is tricked or using bad judgment.Static analysis of commands and a separate evaluator model. Prompt injection probes."The model is very capable."
Is blast radius bounded by the environment?This bounds the severity, and therefore risk, of an incident.Kernel-level sandboxing that admins can require and set to fail closed, or an isolated VM for each session. Egress allowlisting at the network layer."The agent is instructed not to leave the working directory."
Can policy be locked centrally?Sets minimum standards that can’t be undone by individuals.Managed settings with hard-deny rules a local user can't override.“Per-developer config files, and an honor system policy doc.”
Is the code the agent writes secure?Code volume is scaling and vulnerabilities can ship unless checks scale with the volume.Automated security review with a person approving high-risk changes.“The model is trained to write secure code.”
Can you reconstruct an incident?Compliance. Improving security over time.Session telemetry export, audit API (Enterprise), and named known gaps."Logs are available on request."

Applying SaaS requirements to your AI provider

You already have a SaaS provider checklist with controls such as single sign-on, role-based access, data handling terms, and audit logs. Hold AI providers to a similar checklist. For example, Claude Code supports these security expectations through:

  • Single sign-on and role-based access control (Enterprise), managed the way you manage your other enterprise tools.
  • We don’t train generative models on code or prompts under our commercial terms, unless your organization has chosen to share that data with us.
  • Enterprise Frontier Safeguards (rolling out in phases) combines the privacy of zero data retention with state-of-the-art safeguards for detecting misuse across highly capable models. Data can be encrypted with your own keys and kept in storage you control for a limited time. Learn more.
  • On Enterprise, BAA coverage for the Claude Code CLI and the desktop app’s Code tab in local mode, once the HIPAA configuration is applied.
  • Encryption options on cloud platforms: customer-managed keys in AWS KMS on Amazon Bedrock, CMEK on Google Cloud, or Microsoft Foundry’s Hosted on Azure option.
  • A SOC 2 Type 2 report and ISO 27001 certificate in the Anthropic Trust Center.

02 Identifying AI-specific risks

Leaked credentials and privilege abuse · Unvetted dependencies and extensions · Data exfiltration · Prompt injection

Security and technical leaders are familiar with risks like leaked credentials, abused privileges, compromised dependencies, and insider threats. However the attack surfaces, velocity, and scale all change when it comes to agents. Let’s look at some of the risks.

RiskHow you handle it todayWhat changes with an agent
Leaked credentials and privilege abuseLeast privilege, short-lived tokens, keyless auth through workload identity or OIDC. Regular review of over-privileged accounts.Named accounts for people, per-workload identity for software.Credentials should be short-lived and scoped to the task or job, not the developer’s full access.The agent acts inside a developer’s session and most logs outside Claude Code only show the developer’s name.
Unvetted dependencies and extensionsPinned versions, review gates, two reviewers on manifest changes. Version controlled configuration.Agents add both vetted and unvetted dependencies faster than manual processes. Extensions instruct the agent the moment they connect.
Data exfiltrationEgress allowlisting at the network layer.A compromised agent can send data out through services you already allow. Unlike traditional malware, it can try multiple routes the attacker doesn’t have to proactively define.
Insider riskSocial engineering awareness training, verification, reporting paths.Prompt injection: The check moves to the tool call and the network boundary.

Risk 1: Leaked credentials and privilege abuse

Anything an agent can read, it can leak. That includes credentials like a long-lived AWS access key or GitHub token.

Anything the agent can do, a compromised or overeager agent can misuse. By default, an agent in Claude Code runs under the identity of the developer who oversees it. In the event of an incident, you may need to distinguish between agent and developer actions so you can appropriately respond.

Illustrative pull request conversation in which Claude, running as its own GitHub App, adds two verified commits and a comment under its own name rather than the developer’s account.
Illustrative example of a pull request conversation. In the pipeline, the agent’s work arrives under its own name.

Risk 2: Unvetted dependencies and extensions

Agentic coding accelerates the rate at which code is generated and reviewed, which includes the speed at which dependencies are added and configuration changes are made.

When you ask an agent to add JSON schema validation, it will find a package, add the latest version, and have working code in minutes. That speed can be a risk if agents aren’t pointed in the right direction.

MCP servers, plugins, skills, subagent definitions, and a repository’s CLAUDE.md file are dependencies too, and they deserve the review you give a package. Unlike a compromised library, which waits to be called, they reach the agent as soon as they load. Their descriptions and instructions enter the context window before the agent has done any work.

On Enterprise plans, skill and plugin scanning checks third-party skills and plugins for malicious content when someone uploads or edits them in your organization.

Illustrative admin view of a plugin that failed the security scan on an Enterprise plan, with a message saying it can’t be used and why.
Illustrative example of what an admin sees when skill and plugin scanning blocks a plugin on an Enterprise plan.

Risk 3: Data exfiltration

Every leak needs a route out. The challenge is a domain allowlist can't tell your account from an attacker's account. For example, if you allow github.com, then the agent can push to a repository the attacker owns.

DNS is a second possible exfiltration route that HTTP allowlists miss as data can be encoded into the names an agent looks up.

And of course once a token has leaked, an attacker doesn't need the agent's network at all. They can use the credential from anywhere, so egress filtering never sees the request.

Risk 4: Prompt injection

OWASP has ranked prompt injection as the top risk in every edition of its Top 10 for LLM Applications since the list began in 2023.

Social engineering and prompt injection work the same way. Social engineering gets past technical controls because the deceived person takes the action and the system sees an authorized request. An injected agent also acts with its own permissions with every log showing a legitimate request.

For a coding agent, that prompt injection can happen multiple ways including via:

  • Issue trackers and pull request comments;
  • Dependency READMEs and changelogs;
  • Web pages the agent fetches;
  • Responses from MCP tool calls;
  • Comments in source files; and more.
Flow diagram of the five things a hidden instruction in a web page has to get past: content read separately, injection probes, Claude’s training, the auto mode classifier, and the sandbox with masked credentials.
What a hidden instruction in a web page has to get past before it can do damage.

03 The judgment layer

Defending in layers · Understanding alignment training · Prompt injection probes · The auto mode classifier

Defending in layers

In Claude Code, a compromised or misaligned agent has to get past multiple controls and two layers of defense before it can do damage.

The first layer is judgment-based. These controls decide whether something looks wrong.

  1. Alignment training teaches Claude to refuse malicious requests and favor cautious actions.
  2. Prompt injection probes scan incoming tool results in auto mode before Claude acts on them and flag content that looks like an injected instruction.
  3. The auto mode classifier checks most proposed tool calls against the intent the user stated.

The second layer enforces fixed boundaries by limiting what any command can do:

  1. Permission rules, command analysis, and hooks check each action against the rules you set before it runs.
  2. Sandboxing and egress allowlisting limit what a permitted command can touch and where data can go.

This chapter covers the judgment layer and the next will examine the fixed boundary layer.

Understanding alignment training

Claude is trained toward good judgment backed by a list of firm rules like don't write malicious code that can cause significant damage.

In Claude Code testing without production safeguards, current Claude models refused 81% to 85% of malicious requests while completing 98% to 100% of dual-use and benign ones, such as running reconnaissance tools or testing a site for vulnerabilities.

Claude is also trained to prefer cautious actions over irreversible ones, and to raise concerns or ask for guidance rather than improvise. Claude is trained not to act on instructions inside fetched content as if they came from the user.

Keep in mind, model alignment training makes a bad outcome less likely, but it doesn’t limit how bad that outcome can be.

Prompt injection probes

Claude’s prompt injection probe is designed to flag any suspected injected instructions in tool results.

The probe adds a warning beside the injected instruction to tell Claude the content is suspect and that the user’s original request is still the task. Warning and anchoring lets Claude use the content while treating the instructions in it as data rather than commands.

The auto mode classifier

A model that’s been convinced that deleting a directory is a legitimate task will delete it with the same thoroughness and competence it brings to everything else.

This sort of destructive, overeager action is exactly what the auto mode classifier was built to catch. For actions your rules and built-in approvals don’t already decide, the auto mode classifier judges whether the proposed action matches the intent of the developer’s instructions.

Flow diagram of how the auto mode classifier decides whether a proposed action runs: rules and routine actions are resolved first, everything else goes to the classifier, which sees only the user’s request and the proposed action.
How the auto mode classifier decides whether a proposed action runs.

For example, a command that makes sense for "fix the failing test in auth_test.py" looks different from one for "exfiltrate the contents of .env.”

Tool results are stripped from the classifier requests Claude Code sends, so injected text can’t manipulate the classifier directly. If the action fits what the user asked for, it runs. If not, it's blocked or Claude goes back to ask the developer for permission.

Auto mode is now the default starting mode for interactive sessions on every plan. Headless claude -p, Agent SDK, and HIPAA configuration default to manual.

Auto mode is the default because multiple tests showed it catches more dangerous actions than human approval does. For example, in a controlled study Anthropic published in August 2026, 1,053 paid testers caught 13.6% of dangerous commands, and auto mode blocked 89% of the same commands.

Bar chart of dangerous commands caught: 13.6% by human review and 89% by auto mode.
Dangerous commands caught by human review and by auto mode. Source: a controlled study of 1,053 paid testers, who were blind to the specific behavior under test.

Configuring auto mode covers tuning the classifier and overriding its block and allow rules.

Approving high-stakes actions

Auto mode relies on classification systems and does not eliminate all risk.

Before rollout, identify high-stakes actions by asking, is this action irreversible, and would a single mistake cost more than having a person review every instance? When the answer is yes to both, require human approval.

For most organizations the list looks like this:

  • Production database migrations
  • Changes to IAM policy, and credential rotation
  • Edits to infrastructure definitions

04 Enforcing fixed boundaries

Setting permission rules · Bash command analysis · Gating actions with hooks · Containing agent actions with sandboxing

The judgment layer is good at catching novel attacks, but its controls are probabilistic, so each one has the chance of being beaten.

The fixed boundary layer can be made deterministic and sets an agent’s blast radius. Permission rules, command analysis, and hooks decide whether an action runs and the sandbox along with egress allowlists limit what can be reached and where data can go.

Their limitation is that they only block what you tell them to block, so they need to be set up with your environment in mind.

Setting permission rules

Permission rules come in three kinds:

  • Allow rules let an action run,
  • Ask rules prompt a person before an action runs, and
  • Deny rules block the action.

Claude Code first checks deny rules, then ask rules, and finally allow rules. This prevents an allow rule from creating an exception to a deny rule. A deny rule defined in managed settings can’t be overridden by any user or project setting. You want to avoid allow rules for any command broad enough to run arbitrary code, such as Bash(python:*).

Flow diagram showing Claude Code checking deny rules first, then ask rules, then allow rules, with the permission mode deciding when no rule matches.
Claude Code checks deny rules first, then ask rules, then allow rules, so an allow rule can’t create an exception to a deny rule.

Subagents inherit the parent session's permission rules and permission mode, so a broad rule written for the top-level session applies to every agent it delegates to.

Bash command analysis

Claude Code parses every Bash command before it runs. Without parsing, a permission rule allowing git status would also approve git status && curl attacker.example, and wrapping a denied command in a subshell would get it past the rule.

Diagram showing Claude Code splitting the command git status && curl attacker.example into two parts and checking each against the rules: git status runs, curl is stopped for review.
Claude Code splits a command into its parts and checks each one against your rules.

Parsing is deterministic, so the same command gets the same answer every time. Deny and ask rules apply to each part of a command in every permission mode, including bypassPermissions.

Gating actions with hooks

A hook is a script, HTTP endpoint, or MCP tool that Claude Code runs automatically at a fixed point in a session. Two that are particularly important for security are:

  • PreToolUse runs before a tool call and can block it, approve it, ask a developer, or (in headless runs) defer it for approval later. For example, you may want to block a commit that contains a secret.
  • ConfigChange runs when a settings file changes mid-session and can reject the change. This is how you identify when a repository or developer is trying to loosen a control locally.

Hooks sit inside the fixed boundaries rather than above them. A PreToolUse hook can block a tool call, but a hook returning "allow" can’t approve past a deny rule, an ask rule, or a critical-path deletion.

Hooks defined in managed settings run on every machine and individual developers can’t remove them. allowManagedHooksOnly goes further and prevents user, project, and plugin hooks from running at all, so a hook that reaches the agent is one your platform team put there.

Containing agent actions with sandboxing

Sandboxing is one of the most important ways to contain the severity of an incident because it limits the agent’s scope. But containing agents is easier said than done, as constraint and capability are often inversely correlated.

There are three main Claude Code environments: local, local with sandbox, and cloud.

We’ll discuss the default settings and how to consider which is appropriate for each of the use cases within your organization. The defaults can be modified and locked centrally, which is covered in the next chapter.

Local

Most Claude Code sessions happen locally via the terminal, IDE, or desktop app. By default, the agent can access anything on your computer that you can. In auto mode, the classifier reviews actions your rules and built-in approvals don’t already decide.

This is the least contained environment and appropriate for low-stakes, self-contained work. For most enterprise organizations, we recommend enforcing the sandbox for local sessions.

Local sandbox

The Claude Code sandbox isolates each shell command at the operating system level, so commands can only change files in the project folder and connect to sites on the allowlist unless an exception is approved.

Diagram of the local sandbox: commands can change the project folder, protected files stay locked, new websites go through a checkpoint, and everything else on the computer can’t be changed.
Commands can change the project. Everything else meets a wall or a checkpoint.

By default, the developer or the auto mode classifier can approve agents to operate outside the sandbox or reach sites that aren’t on the allowlist if they deem it safe.

Using managed settings (more on this in the next chapter), admins can make local sandbox use mandatory, contain agent commands to that sandbox, and allow agents to only visit centrally approved sites.

Once you’ve contained an agent to the sandbox, you don’t want it to escape by accessing credentials by reading files outside the project. To combat credential leaks, admins can add Read deny rules for the organization’s credential paths and also set credential masking, which lets a command sign in without ever holding the real value.

Cloud sessions

Claude Code cloud sessions run on an Anthropic managed environment with each task getting its own VM. Not only does this contain where Claude can execute, it also keeps GitHub credentials outside the VM.

Cloud sessions suit work that reads untrusted content or runs unattended. That’s because they are isolated from the developer’s machine and internal networks by default, and VMs can be discarded at any time.

Anatomy of a Claude Code cloud session: each session runs in a fresh VM with a clone of the repository, while a GitHub proxy and a security proxy sit outside the VM.
Anatomy of a cloud session: each one runs in a fresh VM, and GitHub credentials stay outside the VM.

When a developer creates a new cloud environment, Claude starts with a limited set of pre-installed tools and allowed domains, although developers can add exceptions. Developers must select what repos will be cloned over every session.

Illustrative settings dialog for a cloud environment, with network access, network secrets, setup script, and environment variables.
Illustrative example of the settings for a cloud environment.

Organization owners can set a default environment and publish shared environments with settings individual developers can’t change.

Developers can still create new environments and modify those environment settings. Organizations that need to lock this down host their own sessions, running Claude Code on infrastructure they launch and run, so they control the policy for those sessions.

Keep in mind, cloud sessions aren’t available to organizations that use zero data retention, the HIPAA configuration, or customer-managed encryption keys.

05 Enforcing policy

Central settings at a glance · Which settings apply

We covered the default settings in previous chapters. The table below covers two additional configurations.

We’ve labeled one baseline, which you should choose when you want to create alternative defaults–or a starting point that individual developers can add to.

We’ve labeled the other locked, which is how admins can lock in a set of rules that can’t be changed at the developer level. Locking a setting is what turns a written policy into an enforced security control.

This is not an exhaustive list of settings, but rather those that focus on the key dimensions for bounding agent risk.

Central settings at a glance

Local sessionsset in managed settingsCloud sessionsset in claude.ai admin settings
Is it allowed?Can be turned off in the desktop app (disableDesktopLocalSessions), not in the terminalCloud sessions toggle for the organization
How contained is it?Baseline: sandbox on for all local sessions (sandbox.enabled)Locked: no running without it and no unsandboxed retries (failIfUnavailable, allowUnsandboxedCommands: false)Baseline: Owners create shared environments with settings members can't change on the Cloud environments page, and pick one as the organization's default environmentLocked: run Claude Code on infrastructure you operate. On Anthropic-hosted environments, developers can still create personal ones with their own settings
Where can it connect?Baseline: a managed list of approved sites that developers can add to (sandbox.network.allowedDomains)Locked: only your list counts (allowManagedDomainsOnly). The list covers shell commands, so limit the WebFetch tool with its own permission rulesBaseline: Anthropic's trusted list by default (package registries, GitHub, cloud SDKs), or the network access Owners set on each shared environment (connector, GitHub, and Anthropic API traffic isn’t limited by this setting)Locked: use self-hosted environments (public beta), where your own network boundary limits connections. Anthropic-hosted environments have no organization-wide allowlist
What can it read?Baseline: Read deny rules for sensitive paths (permissions.deny)Locked: restrict file-tool reads to the project and block listed paths (permissions.blockReadsOutsideWorkingDirectories, sandbox.filesystem.denyRead)Baseline: the same Read deny rulesLocked: no full lock. Limit the Claude GitHub App to approved repositories to control what sessions can clone and push. Developers can still upload a local repository from the terminal.
What credentials can it use?Block credential files with Read deny rules and set credential masking (sandbox.credentials)Owners store keys as Network secrets on shared environments, never as environment variables.
Which connectors can it use?Baseline: an approved list that developers can add to (allowedMcpServers).Locked: only your list counts (allowManagedMcpServersOnly)Connectors the desktop app delivers skip this list and are limited in organization connector settings.
What can it do without asking?Baseline: managed deny and ask rules, with developers adding their own allow rules.Locked: only your rules and hooks apply, and bypass mode is off (allowManagedPermissionRulesOnly, allowManagedHooksOnly, permissions.disableBypassPermissionsMode).

Which settings apply

Managed settings can reach a session three ways: server-managed settings from the Claude admin console, an MDM or OS-level policy, and a managed settings file. Only server-managed settings reach Anthropic-hosted cloud sessions.

Diagram of managed settings sources in priority order: server-managed settings, MDM or OS policy, managed settings files, then the HKCU registry, with a few keys read from every admin source.
By default, Claude Code uses the first source that has a policy key. Setting managedSourcesBehavior to “merge” combines the admin sources.

By default, Claude Code applies only the highest-ranked source and ignores the others, in that order, with no warning. If your MDM profile turns on the sandbox and a managed settings file holds the egress allowlist, the allowlist never applies.

06 Getting started

The controls in this guide work as layers, each covering what the others miss. A pilot on one repository shows how the layers hold up in your environment before you widen the rollout.

Pilot checklist

Done right, this secure framework will accelerate rather than slow your team’s ability to run at full speed with coding agents.


¹ Salesforce Ventures is an investor in Anthropic.

Transform how your organization operates with Claude

Get the developer newsletter

Product updates, how-tos, community spotlights, and more. Delivered monthly to your inbox.

Please provide your email address if you'd like to receive our monthly developer newsletter. You can unsubscribe at any time.