Centrally manage authorization for MCP connectors

  • Product Claude Enterprise, Claude apps
  • Date June 18, 2026
  • Reading time 4 min
  • Share

Update: Enterprise-managed authorization is now generally available and supports Datadog, Notion, and Slack with Exa, Miro, and Zoom coming soon in addition to the existing support for Asana, Atlassian, Canva, Figma, Granola, Linear, and Supabase. (August 24, 2026)

Admins can now provision MCP connectors for their whole organization through their identity provider, starting with Okta. Users get connector access automatically on first login, with authorization configured centrally by their organization.

Connectors make Claude more useful at work — they give Claude the context it needs from the tools that your teams already use. Until now, turning them on required action at two steps: admins enabled a connector for the organization, and then every individual user authorized it themselves.

Enterprise-managed authorization streamlines that second step. Admins authorize a connector once, users inherit access through the IdP groups and roles they already have, and the connector is there the first time someone opens Claude. The result is zero-touch connector setup for the end user.

Enterprise-managed auth is the first implementation of the Enterprise-Managed Authorization extension to the Model Context Protocol. It's built on an open standard so any connector can support it — including the custom connectors your own teams build — and they all work the same way for every Claude customer.

How it works

Connect your identity provider to Claude and choose which MCP connectors to enable for your organization. When an employee logs in, their connectors are already there. Access stays consistent across Claude chat, Claude Code, and Cowork.

For admins, this folds MCP access management into the same workflow that governs the rest of your stack: provision once, scope by group, manage revocation through the IdP. Because checking access with the IdP is frictionless, admins can shorten access token lifetimes without impacting productivity — so when someone is deprovisioned, their connector access expires fast instead of lingering on an old token. Access runs through the identity provider you already trust, so connectors fall under the same security and access controls as everything else, rather than a separate surface to monitor.

Admins can also require that a connector only ever connects through the IdP, which keeps work and personal use cleanly separated and prevents someone from accidentally linking a personal account to a work tool.

Built with an ecosystem

Enterprise-managed authorization works across three groups: the identity providers that govern access, the MCP providers that support the standard, and the Claude customers deploying managed connections across their teams.

Identity providers. Okta is supported at launch, with support for additional identity providers coming soon.

MCP providers. Asana, Atlassian, Canva, Figma, Granola, Linear, and Supabase support Enterprise-managed auth at launch, with Slack coming soon.

Claude customers. HubSpot, Ramp, and Webflow are among the organizations rolling out enterprise-managed auth across their teams.

Getting started

Enterprise-managed auth is available today in beta for customers on the Claude Team and Enterprise plans. Learn more on our Help Center and apply for access to get started.

Any identity or MCP provider can add support for enterprise-managed auth by implementing the open extension to the MCP authorization spec. Submit interest to join the beta here.

Transform how your organization operates with Claude

Get the developer newsletter

Product updates, how-tos, community spotlights, and more. Delivered monthly to your inbox.

Please provide your email address if you'd like to receive our monthly developer newsletter. You can unsubscribe at any time.