Evaluate prompts in the developer console

Generate, test, and evaluate prompts directly in the Anthropic Console with automatic test case generation and side-by-side output comparison.

  • ProductClaude Platform
  • DateJuly 9, 2024
  • Reading time4 min
  • Share

When building AI-powered applications, prompt quality significantly impacts results. But crafting high quality prompts is challenging, requiring deep knowledge of your application's needs and expertise with large language models. To speed up development and improve outcomes, we've streamlined this process to make it easier for users to produce high quality prompts.

You can now generate, test, and evaluate your prompts in the Anthropic Console. We've added new features, including the ability to generate automatic test cases and compare outputs, that allow you to leverage Claude to generate the very best responses for your needs.

Generate prompts

Writing a great prompt can be as simple as describing a task to Claude. The Console offers a built-in prompt generator, powered by Claude 3.5 Sonnet, that allows you to describe your task (e.g. “Triage inbound customer support requests”) and have Claude generate a high-quality prompt for you.

App screen of Anthropic Console prompt generator

You can use Claude’s new test case generation feature to generate input variables for your prompt—for instance, an inbound customer support message—and run the prompt to see Claude’s response. Alternatively, you can enter test cases manually.

App screen of prompt generation and Claude response

Generate a test suite

Testing prompts against a range of real-world inputs can help you build confidence in the quality of your prompt before deploying it to production. With the new Evaluate feature you can do this directly in our Console instead of manually managing tests across spreadsheets or code.

Manually add or import new test cases from a CSV, or ask Claude to auto-generate test cases for you with the ‘Generate Test Case’ feature. Modify your test cases as needed, then run all of the test cases in one click. View and adjust Claude’s understanding of the generation requirements for each variable to get finer-grained control over the test cases Claude generates.

App screen of comparison mode of different prompt responses

Evaluate model responses and iterate on prompts

Refining your prompt now takes fewer steps, since you can create new versions of the prompt and re-run the test suite to quickly iterate and improve your results. We’ve also added the ability to compare the outputs of two or more prompts side by side.

You can even have subject matter experts grade response quality on a 5-point scale in order to see whether the changes you’ve made have improved response quality. Both of these features enable a faster and more accessible way to improve model performance.

Get started

Test case generation and output comparison features are available to all users on the Anthropic Console. To learn more about how to generate and evaluate prompts with Claude, check out our docs.

Transform how your organization operates with Claude

Get the developer newsletter

Product updates, how-tos, community spotlights, and more. Delivered monthly to your inbox.

Please provide your email address if you'd like to receive our monthly developer newsletter. You can unsubscribe at any time.

Evaluate prompts in the developer console | Claude by Anthropic