Expanding Claude for Nonprofits

Our new Claude for Nonprofits plugin brings new skills to every verified nonprofit organization, taking on the operational work that stretches small teams across fundraising, marketing, and hiring.

  • Date October 26, 2026
  • Reading time 7 min
  • Share

Today, we're releasing the Claude for Nonprofits plugin, a set of skills and connectors built with ~30 nonprofits. It helps teams set up Claude responsibly with their organization's context and policies, supports fundraising from research through reporting, and takes on the operational work that stretches small teams. We're also planning to extend Claude Corps (opens in new tab), our program for placing early-career fellows in U.S. nonprofits, through a partnership with Taproot (opens in new tab).

As a public benefit corporation, Anthropic has a responsibility to make sure our products are accessible and useful to organizations working on the world’s hardest problems. Last December, we launched Claude for Nonprofits (opens in new tab) with discounts of up to 75%, connectors for Blackbaud, Candid, and Benevity, and a free AI Fluency course built with GivingTuesday. More than 25,000 nonprofits now use Claude in their work. Most of those organizations are small, local operations: more than 75% of them have fewer than 10 Claude seats. We think today's update will have the biggest impact on these organizations.

Katherine Rodrigues, who leads AI Transformation at the International Rescue Committee (IRC), explains how Claude helped spot a spike in pneumonia cases and mobilize their response.

We’ve spent the last year working directly with nonprofits to meet their needs. We expanded nonprofit plans to the same models as our standard Team and Enterprise plans, lowered the Team plan minimum to orgs with as few as two people, and included Claude Code in nonprofit plans at no additional cost. And during the United Nations General Assembly in September, we launched a new discount of ~90% for verified nonprofits in low- and middle-income countries, bringing standard Team seats to $3/user/month.

Cost is only one barrier. Nonprofits told us two others stood in the way: a lack of people with the skills to put AI to work, and a lack of tools built specifically for how nonprofits operate.

  • Too few people with AI skills. Claude Corps is placing 1,000 early-career fellows in at least 400 US nonprofits to build with Claude alongside their teams. Hosts include a wide variety of organizations, from large organizations to small, local teams, including food banks, art museums, and veteran support organizations. We’re now planning to extend this program through a partnership with Taproot, which would match nonprofits with experienced pro bono consultants for shorter, project-based work. A growing group of partners can support nonprofit adoption, including Accenture, Boston Consulting Group (BCG), The Bridgespan Group, Civis Analytics, Deloitte, fusionSpan, Idealist Consulting, Myridius, SapienAI, Slalom, v4c.ai, and Vera Solutions. And for teams getting started on their own, we’re hosting two live webinars: Claude for Nonprofits: An Admin's Guide to Data Handling and AI Use Policy (opens in new tab), for admins, on November 10, and Claude for Nonprofits: A Staff Guide to Making Claude Useful on Day One (opens in new tab) on November 12.
  • Too few tools built to meet nonprofits where they’re at. We built the skills we're releasing today with the nonprofits in our Design Partner Circle. It includes ~30 organizations, from small teams serving one region of the United States to international organizations operating in dozens of countries, working on education, economic mobility, health, humanitarian response, and more. Many are funders themselves. This fall, fundraisers, operations leads, and chiefs of staff at many of these organizations tried early versions of our skills on real work and told us what wasn't working. We brainstormed, iterated, and updated our solution based on what we heard.

What's in the plugin

We’re starting with three areas nonprofits told us were most urgent, especially as year-end fundraising picks up.

Extend your team

Many nonprofits told us the same thing: there are more jobs to do than people to do them, so everyone covers several roles at once. Claude extends your team, so a small staff can work like a bigger one and spend more of its time on the mission.

  • Marketing: plan a campaign sized to your team’s bandwidth, teach Claude to draft in your organization’s voice, and get a second read on your content before it goes out.
  • Hiring and people: build a job post with an interview guide and scoring rubric, plan a new hire's first 90 days, and answer staff questions from your own handbook.
  • Board and leadership: see what skills your board is missing, draft outreach to the candidates you have in mind, get new members up to speed with an orientation packet, and plan the deck for your next meeting.

Set up Claude responsibly: security, governance, and context

Claude works best when it has your organization’s context, including your mission, programs, workstreams, communication principles, and policies, and when your staff have clear rules for working with it. Start by asking Claude to:

  • Map your organization. Claude asks where you keep each kind of record, like donor data, grant files, finances and policies, and, with memory on, saves that map for each person. It then offers to connect the tools it can't reach yet. Every other skill in the plugin reads the map first, so Claude knows where to look and you don't have to point it to the same source for each task.
  • Check what your AI policy allows. Staff can ask "Can I use Claude for this?" and get the answer based on your organization's own AI policy. (No policy yet? See the Claude Academy tutorial below.)

Fund your mission

Fundraising is the lifeline for nonprofits, and it matters even more toward the end of the year. It's also time-intensive and process-heavy, which can be challenging for small organizations. The plugin supports the full fundraising lifecycle, freeing up your team's time for the irreplaceable human work, like managing relationships and deciding which opportunities to pursue.

  • Find the right funders and grants. Research donors, foundations, companies, and surface open grants, with sources cited.
  • Decide what to pursue. Forward an RFP and get a breakdown on eligibility, requirements, and what it would take to compete.
  • Write proposals and reports. Turn an RFP into a requirements list and a first draft built from your own material. Grant reports include sources for their figures.
  • Keep relationships warm. Get a brief before a funder call, a write-up and thank-you note after, and donor updates in your voice. Ask how to re-engage donors and receive a stewardship plan.

Where nonprofits are seeing impact

Safety and security for your mission

Nonprofits hold sensitive information about the people they serve. Admins manage who has access and which connectors your organization can use, and we don’t train our models on your data by default. IT teams can find our security and compliance documentation in the Anthropic Trust Center (opens in new tab), and our new Claude Academy tutorial, Claude for Nonprofits: Data handling and your AI use policy (opens in new tab), walks admins through how Claude handles their data and how to draft and roll out a simple AI use policy.

Help us shape what’s next

This plugin is the first of several releases that we will continue to build with nonprofit organizations. Thank you to every organization that has given its time to date. Tell us what would help your team most here (opens in new tab) and let us know if you want to work closer with us to shape our upcoming releases.

The Claude for Nonprofits plugin is installed automatically for nonprofits on Team and Enterprise plans, at no additional cost. To begin, ask Claude to map where your organization keeps its information, since the other skills build on that map. To see the skills at work, visit Claude Academy (opens in new tab).

Nonprofits not yet using Claude can see plans and pricing (opens in new tab).

Discover more ways our Beneficial Deployments (opens in new tab) team partners with nonprofits.

Transform how your organization operates with Claude

Get the developer newsletter

Product updates, how-tos, community spotlights, and more. Delivered monthly to your inbox.

Please provide your email address if you'd like to receive our monthly developer newsletter. You can unsubscribe at any time.