Find and build on artifacts your coworkers share

A new Explore page helps your team find what coworkers share, plus a public page for ideas

  • Product Claude apps
  • Date December 9, 2026
  • Reading time 5 min
  • Share

Starting today, when a coworker makes something useful with Claude and shares it on the Explore page (opens in new tab), you can use it or make your own version instead of starting from scratch. Companies on Team and Enterprise get their own Explore page, and anyone can browse a public one. Explore is in beta on web and desktop. It’s off by default on Enterprise, and the public page isn’t available in the EU or UK.

An artifact is something you make by describing it to Claude, like a dashboard or a pricing calculator. Artifacts can use live data, you can ask Claude questions in them, and you can install artifacts as apps on Mac or Windows (opens in new tab). The Anthropic team that builds artifacts runs its weekly meeting in an artifact.

See what your coworkers have shared

When someone at work makes something with Claude, it tends to stay with them and whoever they shared it with directly. Someone on another team may end up making the same thing. Now, they can look on Explore first and build on the original.

For example, if someone makes a task tracker, their team can use it as is, but another team may need different stages or approvals. Someone on that team can choose “Make your own” to get a private copy, then tell Claude what’s different. If you like what someone made, you can also see what else they’ve shared.

As your team makes more artifacts, it can get harder to find the most useful ones. Ask an admin to feature those at the top of the page, like the ones new hires should see first.

Klaviyo’s teams have made more than 7,000 artifacts this year, including dashboards for tracking Black Friday and Cyber Monday metrics, internal calculators, and playbooks for handling customer escalations.

The Explore page in Claude, with Klaviyo’s BFCM 2026 Interface Usage Tracking featured under Picked for you
“Explore has meaningfully helped us search and manage artifacts across the enterprise. Klaviyos can now easily find useful dashboards and custom tools created by other teams and build their own versions instead of starting from scratch.”
Kyle Jiang Lead AI Architect, AI Apps & Platform, Klaviyo

Your company’s Explore page only shows you artifacts you can already open. If a coworker makes their own version of yours, it may include the original’s files and any saved data they can see, so check what’s there before you share.

Get ideas from people at Anthropic and other creators

At Anthropic, we share what we’re working on, including artifacts, all the time. Someone posts something in Slack, often before it’s done, and says why they made it. People try it and ask how it works, and some of them go off and make their own. A lot of our projects get started this way. Claude Code was first a short demo that an engineer posted to get feedback. Seeing what someone in a similar job has made can give you an idea for your own.

We wanted the public Explore page to feel like a small exhibition, so we chose each featured artifact ourselves. We’re starting with work from people at Anthropic and a few creators we invited.

The public Explore page on a laptop, with the heading “I'm in the mood for anything”

Here are two artifacts you can explore first:

You can browse the Explore page without logging in. When something gives you an idea, choose “Make your own” and describe what you’d change. You’ll need a Claude account, but you don’t need to code.

The original still belongs to the person who made it, and copies from the public page don’t include saved data. We haven’t verified everything these artifacts do, so check what an artifact can access before you connect your accounts.

Share your own work

When you are ready to share an artifact with your company, make sure “Show on Explore” is on. On Ultra, you can claim a username and make your profile public. Pick a username you like, because you can’t change it later. Team and Enterprise profiles can’t be made public. In the EU and UK, the public page and public profiles aren’t available, but you can claim a username with an Ultra plan.

A public profile page for June with three artifacts: a pricing calculator, a shift schedule and a stock tracker

Getting started

Go to claude.ai/explore and try an artifact. On Team and Enterprise, select Explore in the sidebar to find your company’s page. If you don’t see it, ask an owner to turn it on in organization settings.

For admins: Explore is on by default for Team. On Enterprise, it’s off until an owner turns it on. It isn’t available to HIPAA-ready organizations yet. Owners, admins, and people they choose can feature work its creator didn’t add, unless the creator turned off “Show on Explore.” Anyone can take their own work off, and owners can remove anything. Learn more (opens in new tab).

Transform how your organization operates with Claude

Get the developer newsletter

Product updates, how-tos, community spotlights, and more. Delivered monthly to your inbox.

Please provide your email address if you'd like to receive our monthly developer newsletter. By submitting, you acknowledge the Anthropic Privacy Policy(opens in new tab) and can unsubscribe at any time.