Extending Claude’s capabilities with skills and MCP servers

Learn how skills and MCP work together to build agents that follow your workflows and use external systems and platforms effectively.

  • ProductClaude apps, Claude Platform
  • DateDecember 19, 2025
  • Reading time11 min
  • Share

Update: We've published Agent Skills as an open standard for cross-platform portability. (December 18, 2025)

Since launching Skills, two of the biggest questions we’ve heard from customers are: "How do skills and MCP work together? When should I use one versus the other?"

Model Context Protocol (MCP) connects Claude to third-party tools, and skills teach Claude how to use them well. When you combine both, you can build agents that follow your team’s workflows, not generic processes that require constant correction.

For example, an MCP connection to Notion lets Claude search your workspace. Add a skill for meeting prep, and Claude knows which pages to pull from, how to format the prep document, and what your team’s standards are for delivering meeting notes. The connection becomes useful instead of just available.

In this article, we break down the relationship between skills and MCP, how to combine them to build agents that follow your workflows to produce consistent outputs, and walk through a few real-world examples of how they work together in practice.

Understanding skills and MCP

You walk into a hardware store looking to fix a broken cabinet. The store has everything you need (wood glue, clamps, replacement hinges) but knowing what items to buy and how to use them is a different problem.

MCP is like having access to the aisles. Skills, meanwhile, are like an employee's expertise. All the inventory in the world won't help if you don't know which items you need or how to use them. A skill is like the helpful employee who walks you through the repair process, points you to the right supplies, and shows you proper technique.

Put more concretely, an MCP server gives Claude access to your external systems, services, and platforms, while skills provide the context Claude needs to use those connections effectively, teaching Claude what to do now that it has this access.

Without the context that skills provide, Claude has to guess at what you want. With a skill, Claude can follow your playbook instead.

Why skills and MCP work well together

MCP handles connectivity: secure, standardized access to external systems. Whether you're connecting to GitHub, Salesforce, Notion, or your own internal APIs, MCP servers give Claude the ability to reach your tools and data.

Skills handle expertise: the domain knowledge and workflow logic that turn raw tool access into reliable outcomes. A skill knows when to query your CRM, what to look for in the results, how to format the output, and which edge cases require different handling.

This separation keeps the architecture composable. A single skill can orchestrate multiple MCP servers, while a single MCP server can support dozens of different skills. Add a new connection, and existing skills can incorporate it. Refine a skill, and it works across all your connected tools.

When you combine skills and MCP, you get:

Clear discovery: Claude stops guessing where to look. A meeting prep skill might specify: check the project page first, then previous meeting notes, then stakeholder profiles. A research skill might say: start with the shared drive, cross-reference against the CRM, then fill gaps with web search. The skill encodes institutional knowledge about which sources matter for which tasks.

Reliable orchestration: Multi-step workflows become predictable. Without a skill, Claude might pull data and format it before checking whether it has everything. Skills define the sequence explicitly, so Claude executes the workflow the same way every time.

Consistent performance: Outputs actually meet standards. Generic results need editing. Skills define what "done" looks like for your team: the right structure, the right level of detail, the right tone for your audience.

Over time, teams build up collections of interrelated skills and connections that give Claude expertise in their specific domain.

Further reading: Tim O'Reilly on what MCP and skills mean for open source AI

How skills and MCP work together: MCP provides tool access, skills provide workflow logic.

Where skills and MCP may overlap‍

MCP servers may contain instructions in the form of tool usage hints and prompts for common tasks. This keeps tool-specific knowledge close to the tool. However, these instructions should be kept generic by design.

The rule of thumb: MCP instructions cover how to use the server and its tools correctly. Skill instructions cover how to use them for a given process or in a multiserver workflow.

For example, a Salesforce MCP server might specify query syntax and API formats. A skill would specify which records to check first, how to cross-reference them against Slack conversations for recent context, and how to structure the output for your team's pipeline review.

When combining MCP servers and skills, watch for conflicting instructions. If your MCP server says to return JSON and your skill says to format as markdown tables, Claude has to guess which one is right. Let MCP handle connectivity, and let skills handle presentation, sequencing, and workflow logic.

Further reading: Learn how skills use progressive disclosure to load context on-demand and programmatic tool calling to orchestrate MCP tools efficiently.

Real-world examples of using skills and MCP together

Now let's look at how skills and MCP combine in real workflows. We'll walk through two examples: financial analysts pulling live market data for company valuations, and project managers using Notion's Meeting Intelligence skill for meeting prep.

In both cases, MCP servers provide access to the tools and the skills define what to do with them.

Financial analysis: Automating company valuations skill

Anthropic released a set of pre-built skills for common financial workflows, including comparable company analysis. Comparable company analysis is a standard valuation method. Analysts doing comparable company analysis spend hours pulling financial metrics from multiple sources, applying the same valuation methodology, and formatting outputs to meet compliance standards. It's repetitive, error-prone, and exactly the kind of workflow that benefits from skills and MCP working together.

Skill: Comparable company analysis automates this valuation workflow, pulling data from multiple sources, applying consistent methodology, and formatting outputs to specific standards.

MCP servers: Connections to S&P Capital IQ, Daloopa, and Morningstar for live market data

Workflow:

  1. Skill identifies which data sources to query (Discovery)
  2. MCP connections pull live financial data
  3. Skill applies methodology and formats output (Orchestration)
  4. Skill validates against compliance requirements (Performance)

Meeting preparation: Notion's Meeting Intelligence skill

Meeting prep is tedious. You need to pull context from multiple places, such as project docs, previous meeting notes, and stakeholder info, then synthesize it into a pre-read and an agenda. It's the kind of multi-step process you end up re-explaining every time.

Skill: Meeting Intelligence defines which pages to search, how to structure outputs, what sections to include

MCP server: Notion connection that searches, reads, and creates pages

Workflow:

  1. Skill identifies relevant pages to search, including projects, previous meetings, stakeholder info (Discovery)
  2. MCP connection searches and retrieves content from Notion
  3. Skill structures two documents: internal pre-read and external agenda (Orchestration)
  4. MCP connection saves both documents to Notion, organized and linked
  5. Skill ensures outputs match formatting standards (Performance)

When to use skills vs. MCP

‍Skills and MCP solve different problems, but deciding which to use for a specific workflow isn't always obvious.

What to use skills for

Skills capture the knowledge that would otherwise live in your head, or that gets re-explained every time someone new joins the team. They work best for:

  • Multi-step workflows involving tools: Meeting prep that pulls from multiple sources, then creates structured documents
  • Processes where consistency matters: Quarterly financial analyses that must follow the same methodology every time, compliance reviews with mandatory checkpoints
  • Domain expertise you want to capture and share: Research methodologies, code review standards, writing guidelines
  • Workflows that should survive when team members leave: Institutional knowledge encoded in reusable instructions

What to use MCP servers for

MCP extends what Claude can access and use. Use an MCP when you need:

  • Real-time data access: Searching Notion pages, reading Slack messages, querying databases
  • Actions in external systems: Creating GitHub issues, updating project management tools, sending notifications
  • File operations: Reading from and writing to Google Drive, accessing local filesystems
  • API integrations: Connecting to services that don't have native Claude support

If you're explaining how to do something, that's a skill. If you need Claude to access something, that's MCP.

‍

Quick reference table: How skills and MCP differ

SkillsMCP
What it isProcedural knowledgeTool connectivity
What it doesTeaches Claude how to do somethingGives Claude access to something
When it loadsOn demand, when relevantAlways available once connected
ContainsInstructions, scripts, templates, assetsTools, resources, prompts
Token behaviorLoads on-demand, preserving contextDefinitions loaded upfront
Best forWorkflows, standards, methodologyData access, API calls, external actions

Common questions

Do skills replace MCP?

No. Skills and MCP solve different problems. MCP provides connectivity to external tools and data. Skills provide procedural knowledge for how to use that connectivity effectively. Most powerful workflows use both.

Can one skill use multiple MCP servers?

Yes. A single skill can coordinate multiple MCP servers at once. A technical competitive analysis skill might search Google Drive for internal research, pull competitor repos from GitHub, and gather market data via web search.

Can I build multiple skills for one MCP server?

Yes. A skill can enhance the value you get from a single MCP connection. Notion demonstrates this pattern with separate skills for meeting prep, research, knowledge capture, and spec-to-implementation—check them out here.

Getting started

Ready to build with skills and MCP? Here's how to start:

With skills:

With MCP:

Combine both:

  • Connect an MCP server, then add a skill that uses it

Explore more insights on building with Claude's agentic capabilities.

‍

‍

‍

Transform how your organization operates with Claude

Get the developer newsletter

Product updates, how-tos, community spotlights, and more. Delivered monthly to your inbox.

Please provide your email address if you'd like to receive our monthly developer newsletter. You can unsubscribe at any time.

Extending Claude's capabilities with skills and MCP | Claude by Anthropic