Fine-tune Claude 3 Haiku in Amazon Bedrock

Claude 3 Haiku can now be fine-tuned in Amazon Bedrock with custom training data, enabling faster, more accurate performance at lower cost.

  • ProductClaude Platform
  • DateJuly 10, 2024
  • Reading time6 min
  • Share
Graph showing fine-tuning with Claude 3 Haiku

Update: Fine-tuning Claude 3 Haiku in Amazon Bedrock is generally available. (November 1, 2024)

Customers can now fine-tune Claude 3 Haiku—our fastest and most cost-effective model—in Amazon Bedrock to customize its knowledge and capabilities for their business, making the model more effective for specialized tasks.

Overview of fine-tuning

Fine-tuning is a popular technique to improve model performance. By creating a customized version of the model, you can train the model to excel at highly tailored workflows.

To fine-tune Claude 3 Haiku, you first prepare a set of high quality prompt-completion pairs—the ideal outputs that you want Claude to provide for a given task. The fine-tuning API, now available in preview, will use your data to create your own custom Claude 3 Haiku. Using the Amazon Bedrock console or API, you can test and refine your custom Claude 3 Haiku model until it meets your performance goals and is ready for deployment.

Benefits

Fine-tuning allows you to customize Claude 3 Haiku so it can acquire specialized business knowledge, leading to improved accuracy and consistency. Benefits include:

  • Better results on specialized tasks: Enhance performance for domain-specific actions such as classification, interactions with custom APIs, or industry-specific data interpretation. Fine-tuning allows Claude 3 Haiku to excel in areas crucial to your business compared to more general models by encoding company and domain knowledge.
  • Faster speeds at lower cost: Reduce costs for production deployments where Claude 3 Haiku can be used in place of Sonnet or Opus, while also returning results faster.
  • Consistent, brand-aligned formatting: Generate consistently structured outputs tailored to your exact specifications like standardized reports or custom schemas, ensuring compliance with regulatory requirements and internal protocols.
  • Easy-to-use API: Companies of all sizes can innovate efficiently without extensive in-house AI expertise or resources. Anyone can fine-tune models seamlessly, no deep technical expertise required.
  • Safe and secure: Proprietary training data remains within customers’ AWS environment. Anthropic’s fine-tuning technique preserves the Claude 3 model family’s low risk of harmful outputs.

We fine-tuned Haiku to moderate online comments on internet forums1, including identifying insults, threats, and explicit content. Fine-tuning improved classification accuracy from 81.5% to 99.6% while reducing tokens per query by 85%.

Graph illustrating fine-tuning on Claude 3 Haiku

Customer spotlight

SK Telecom, one of the largest telecommunications operators in South Korea, trained a custom Claude model to improve support workflows and enable better customer experiences by leveraging their industry-specific expertise.

"Embedding a fine-tuned Claude in our customer support operations has measurably improved our internal processes and overall customer satisfaction. By customizing Claude, we've seen a 73% increase in positive feedback for our agents' responses and a 37% improvement in key performance indicators for telecommunications-related tasks. The fine-tuned model now efficiently generates topics, action items, and summaries from customer call logs, and breaks down complex customer issues into manageable steps for better problem-solving," said Eric Davis, Vice President, AI Tech Collaboration Group.

Thomson Reuters, a global content and technology company, has seen positive results with Claude 3 Haiku. The company, which serves professionals in legal, tax, accounting, compliance, government, and media, anticipates even faster and more relevant AI results by fine-tuning Claude with their industry expertise.

ā€œWe are excited to fine-tune Anthropic’s Claude 3 Haiku model in Amazon Bedrock to further enhance our Claude-powered solutions. Thomson Reuters aims to provide accurate, fast, and consistent user experiences. By optimizing Claude around our industry expertise and specific requirements, we anticipate measurable improvements that deliver high-quality results at even faster speeds. We’ve already seen positive results with Claude 3 Haiku, and fine-tuning will enable us to tailor AI assistance more precisely,ā€ said Joel Hron, Head of AI and Labs, Thomson Reuters.

How to get started

Fine-tuning for Claude 3 Haiku in Amazon Bedrock is now available in preview in the US West (Oregon) AWS Region. At launch, we're supporting text-based fine-tuning with context lengths up to 32K tokens, with plans to introduce vision capabilities in the future. Additional details are available in the AWS launch blog and documentation.

To request access, contact your AWS account team or submit a support ticket in the AWS Management Console.

Transform how your organization operates with Claude

Get the developer newsletter

Product updates, how-tos, community spotlights, and more. Delivered monthly to your inbox.

Please provide your email address if you'd like to receive our monthly developer newsletter. You can unsubscribe at any time.