Loop engineering: Getting started with loops

Learn how the Claude Code team defines agentic loops, with practical guidance on progressing from turn-based to goal-based, time-based, and proactive loops—and when to use each.

  • Product Claude Code
  • Authors Delba de Oliveira, Michael Segner
  • Date June 30, 2026
  • Reading time 2 min
  • Share

Getting started with loops

There’s a lot of talk right now about loop engineering or "designing loops" instead of prompting your coding agent. If you spend some time on X trying to pin down what a loop actually is, you'll come across multiple different answers.

On the Claude Code team, we define loops as agents repeating cycles of work until a stop condition is met. We categorize a few different types of loops based on:

  • How they are triggered
  • How they are stopped
  • What Claude Code primitive is used
  • What type of task is most appropriate for each.

We’ll cover the main loop types, when to use each, and how to maintain code quality while managing token usage. Not all tasks require complex loops; start with the simplest solution and use these patterns selectively.

Turn-based loops

Di
  • Triggered by: A user prompt.
  • Stop criteria: Claude judges it has completed the task or needs additional context.
  • Best used for: Shorter tasks that are not part of a regular process or schedule.
  • Managed usage by: Write specific prompts and improve verification using skills to reduce the number of turns.‍

Every prompt you send starts a manual loop with you directing each turn. Claude gathers context, takes action, checks its work, repeats if needed, and responds. We call this the agentic loop.

For example, ask Claude to create a like button. It reads your code, makes the edit, runs the tests, and hands back something it believes works. You then manually check the work, and write the next prompt.

You can improve the verification step by encoding your manual steps as a SKILL.md so Claude can check more of its own work, end-to-end. (For choosing between skills, hooks, and subagents for this kind of automation, see our guide to steering Claude Code.)

This should include tools or connectors to allow Claude to see, measure or interact with the result. The more quantitative the checks are, the easier it is for Claude to self-verify.

For example, in your SKILL.md file you may specify:

--- 
name: verify-frontend-change 
description: Verify any UI change end-to-end before declaring it done. 
--- 

# Verifying frontend changes 
Never report a UI change as complete based on a successful edit alone. Verify it the way a human reviewer would: 

1. Start the dev server and open the edited page in the browser. 

2. Interact with the change directly. For a new control (button, input, toggle): click it, confirm the expected state change, and screenshot before/after. 

3. Check the browser console: zero new errors or warnings. 

4. Use the Chrome Devtools MCP, run a performance trace and audit Core Web Vitals.

If any step fails, fix the issue and rerun from step 1 — do not hand back partially verified work.

Goal-based loop (/goal)

  • Triggered by: A manual prompt in real-time.
  • Stop criteria: Goal achieved OR maximum number of turns reached.
  • Best used for: Tasks that have verifiable exit criteria.
  • Managed usage by: Setting specific completion criteria and explicit turn caps, “stop after 5 tries.”

Sometimes, a single turn is not enough, especially for more complex tasks. Agents do better when they can iterate. You can extend how long Claude keeps iterating by defining what done looks like with /goal.

When you define the success criteria, Claude doesn’t have to make a determination on what is “good enough” and end the loop early. Each time Claude tries to stop, an evaluator model checks your condition and sends it back to work until the goal is met or a number of turns you define is reached.

This is why deterministic criteria, such as number of tests passed or clearing a certain score threshold, are so effective.

For example:

/goal get the homepage Lighthouse score to 90 or above, stop after 5 tries.

Time-based loop (/loop and /schedule)

  • Triggered by: A specified time interval.
  • Stop criteria: You cancel it, or the work completes (the PR merges, the queue is empty).
  • Best used for: Recurring work, or interfacing with external environments / systems.
  • Managed usage by: Set longer intervals or react based on events rather than time.

Some agentic work is recurring: the task stays the same and only the inputs change. For example, summarizing Slack messages every morning. Other work depends on external systems, and a simple way to interface with one is to check it on an interval and react to what changed. For example, a PR which may receive code reviews or fail CI.

For these, you can trigger when Claude runs with `/loop` which re-runs a prompt on an interval. For example:

/loop 5m check my PR, address review comments, and fix failing CI

`/loop` runs on your computer, so if you turn it off, it stops. You can move the loop to the cloud by creating a routine with `/schedule`.

Proactive loops

  • Triggered by: An event or schedule, with no human in real time.
  • Stop criteria: Each task exits when its goal is met. The routine itself runs until you turn it off.
  • Best used for: Recurring streams of well-defined work: bug reports, issue triage, migrations, dependency upgrades, etc.
  • Managed usage by: Routing routines to smaller, faster models and using the most capable model for judgment calls.

The primitives above, along with other Claude Code features like auto mode and dynamic workflows (research preview) can be composed into a loop for long-running work.

For example, to handle incoming feedback, you can use:

  1. `/schedule` (research preview) to run a routine that checks for new reports
  2. `/goal` to define what done looks like and skills to document how to verify it
  3. Dynamic workflows to orchestrate agents that triage each report, fix it, and review the fix
  4. Auto mode so the routine runs without stopping to ask for permission

Putting it together, a prompt could look like this:

/schedule every hour: check #project-feedback for bug reports. /goal: don't stop until every report found this run is triaged, actioned, and responded to. When fixing a bug, use a workflow to explore three solutions in parallel worktrees and have a judge adversarially review them.

Maintaining code quality

The quality of a loop’s output depends on the system around it. When designing the system:

  • Keep the codebase itself clean: Claude follows patterns and conventions that already exist in your codebase.
  • Give Claude a way to verify its own work: Encode what good looks like for you and your team with skills.
  • Make docs easy to reach: Frameworks and libraries docs have up-to-date best practices.
  • Use a second agent for code reviews: A reviewer with fresh context is less biased and not influenced by the main agent’s reasoning. You can use the built-in `/code-review` skill or Code Review for Github. Loops that write code need loops that check it — see how Anthropic secures an AI-native SDLC.

When an individual result doesn’t meet the standard, don’t stop at fixing the individual issue, try to encode it to improve the system for all future iterations.

Managing token usage

To manage token usage, loops should have clear boundaries:

  • Choose the right primitive and model for the job: Smaller tasks don’t need multiple agents or loops. Some tasks can use cheaper and faster models.
  • Define clear success and stop criteria: Be specific about what done looks like so Claude can arrive at the solution sooner (but not too soon).
  • Pilot before a large run: Dynamic workflows can spawn hundreds of agents. Gauge usage on a smaller slice of the work first.
  • Use scripts for deterministic work: Running a script is cheaper than reasoning through the steps. For example, a PDF skill can ship a form-filling script that Claude runs each time, instead of re-deriving the code.
  • Don’t run routines more often than you need to: Match the interval to how often the thing you’re watching changes
  • Review usage: The `/usage` command breaks down recent usage by skills, subagents, and MCPs, `/goal` with no arguments shows number of turns and token usage so far, `/workflows` shows each agent’s token usage and you can stop an agent at any time.

Your model and effort level choices are among the biggest levers on what a loop costs.

Getting started

To summarize:

LoopYou hand offUse it whenReach for
Turn-basedThe checkYou're exploring or decidingCustom verification skills
Goal-basedThe stop conditionYou know what done looks like/goal
Time-basedThe triggerThe work happens outside your project on a schedule/loop, /schedule
ProactiveThe promptThe work is recurring and well-definedAll of the above, and dynamic workflows

To get started with loops, look at the work you already do. Pick one task where you’re the bottleneck and ask which piece you could hand off: can you write the verification check? Is the goal clear enough? Does the work arrive on a schedule?

Once you have an idea, run the loop, observe the results like where it stalls or over-reaches, and don’t be afraid to iterate on it.

For more information, read the Claude Code docs on running agents in parallel, as well as the loop, schedule, goal, and dynamic workflows pages. To make your checks repeatable across sessions, see building verification loops in Claude Code with skills.

This article was written by Delba de Oliveira and Michael Segner

Transform how your organization operates with Claude

Get the developer newsletter

Product updates, how-tos, community spotlights, and more. Delivered monthly to your inbox.

Please provide your email address if you'd like to receive our monthly developer newsletter. By submitting, you acknowledge the Anthropic Privacy Policy(opens in new tab) and can unsubscribe at any time.