Giving admins more visibility and control over Claude spend

New analytics and cost controls are available for Claude Enterprise.

  • Product Claude Enterprise
  • Date July 2, 2026
  • Reading time 5 min
  • Share

We’re introducing richer admin analytics, model-level entitlements, and spend alerts for Claude Enterprise. As Claude takes on increasingly difficult and complex agentic work across the organization, usage and cost patterns look different from a standard chat tool. These controls give admins the visibility to understand how Claude is being used and the tools to manage costs.

Today's additions build on controls Anthropic already provides: spend caps at every level, access and model routing, a usage analytics dashboard with exports and an Analytics API, and effort controls. Richer analytics and more granular cost controls are the newest additions to a control surface we've been building on for months.

Track adoption and cost

The analytics dashboard for admins now shows usage and cost by group and by user, with output like artifacts created, files edited, skills and connectors used displayed directly next to their cost. Admins can filter by the SCIM groups their IT team already manages, so the breakdown follows their existing org chart.

Claude Code gets richer insights with two new tabs focused on value and usage inside the admin console. Usage shows active developers, session counts, and top commands across the org, and is updated daily. The value tab summarizes usage and cost data to help admins understand the value of Claude Code at a glance, estimating productivity lift, cost per commit, and annual value. Every formula is visible in the tab, and the inputs are adjustable.

Analytics chat can now answer a much broader set of questions and produce richer artifacts that you can dive deeper into. Admins can ask questions in plain language — "Which teams doubled their Claude usage this month?" or "Where are we getting the most value per seat?" — and Claude returns charts that can be exported and shared with stakeholders.

Usage and cost data is available programmatically through the Analytics API, so finance and IT can bring Claude usage and cost data into the tools they already run — like Datadog Cloud Cost Management and CloudZero — and see it alongside the rest of their cloud and AI spend. Results can be filtered by date range, team, product, or model. Skills report their own usage and cost, and new endpoints track plugin adoption and artifact creation.

Admins can extend usage visibility to individual users — cost, product and model breakdowns, and progress against spend limits — so no one hits a surprise cutoff. Users can also see their own usage trends over time, including which products, models, and skills they rely on most, and how that activity adds up in spend.

Controls for managing spend

Model defaults and entitlements let admins set which Claude model new conversations start with across chat, Cowork, and Claude Code so routine work doesn't necessarily default to the most expensive option. Admins control which models are available to specific roles or across the entire organization.

Spend-threshold alerts notify admins at 75% and 90% of an org-level spend limit, giving them time to raise the cap before anyone gets blocked mid-task. Users receive in-app notifications at 75% and 95% thresholds and can request a limit increase directly from their admin without leaving Claude.

For organizations managing limits across many groups, the Admin API moves cost-control workflows into scripts so controls scale with the org. Automate increase-request reviews, identify members close to their spend limit, and flag rapidly changing usage all at scale.

Getting started

For admins managing Claude across their organization: explore usage and cost breakdowns in the admin console, set model defaults and spend limits by group, and configure spend-threshold alerts to stay ahead of overages. Usage data is available in the admin dashboard, and the Analytics API lets finance and IT pull the same metrics into existing reporting systems, learn more here.

Transform how your organization operates with Claude

Get the developer newsletter

Product updates, how-tos, community spotlights, and more. Delivered monthly to your inbox.

Please provide your email address if you'd like to receive our monthly developer newsletter. You can unsubscribe at any time.