Giving companies more control over their AI agents, with NVIDIA

  • ProductClaude Platform
  • DateSeptember 28, 2026
  • Reading time5 min
  • Share

NVIDIA today announced the Open Agent Safety Platform, an open software platform and reference system design for strengthening AI security. Anthropic has collaborated with NVIDIA to bring additional layers of security and control to the agent stack.

Claude Managed Agents, a suite of composable APIs for building and deploying production-grade agents at scale, holds the credentials an agent needs in a vault so the agent never sees them. Open source NVIDIA OpenShell software is designed to control what the agent can execute and reach while it works. Customers who are using Managed Agents with OpenShell can limit what an agent can do, review what the agent did and confirm that the limits are in place.

Companies are moving from using AI to answer questions to deploying agents that handle complex work across business units, use proprietary data and take actions on behalf of users. As models improve, agents find more uses and get more access. The more access an agent has, the more its company needs to control and check what it does.

Protection in layers

Protection starts with safeguards inside the model. Managed Agents and NVIDIA Open Shell add limits that sit outside the model and apply to what the agent does. Each layer is designed to enforce its limits independently, so protection doesn't depend on any single layer. The layers are modular, so companies can adopt the ones that fit their setup.

Claude Managed Agents does the work and holds the credentials

With Managed Agents, the agent loop runs on a separate server from the sandbox, the isolated environment where the work happens. Credentials, meaning passwords and access keys, are held in a separate vault, so the agent never sees them.

Managed Agents also provides audit trails, which record what each agent did, and integration with a company's existing access controls. Companies can bring their own sandbox setup and choose where and how it runs.

NVIDIA OpenShell sets what an agent can reach

OpenShell is open source secure runtime software from NVIDIA. It governs and monitors all AI agent behavior and enforces policies for every action. OpenShell blocks everything unless a rule allows it. It checks each tool an agent tries to use and applies rules to the files, network connections and data the agent accesses. The rules are enforced outside the agent, and OpenShell logs every decision it allows or blocks.

Teams can start with narrow permissions, review the log, and use Claude to tighten the rules toward the least access a task needs. OpenShell's policy prover then uses mathematical proof to confirm what the agent can reach under the rules the team wrote.

What Claude Managed Agents includes

  • Production-grade agents with secure sandboxing, authentication, and tool execution handled for you.
  • Long-running sessions that operate autonomously for hours, with progress and outputs that persist even through disconnections.
  • Multi-agent orchestration, where agents can spin up and direct other agents to parallelize complex work.
  • Trusted governance, giving agents access to real systems with scoped permissions, identity management, and execution tracing built in.

How teams use Managed Agents

  • Notion lets teams hand work to Claude inside their workspace. Engineers use it to ship code, and other employees use it to produce websites and presentations. Dozens of tasks can run in parallel while the team works on the results together.
  • Rakuten runs specialist agents across engineering, product, sales, marketing, and finance, each deployed within a week.
  • Asana built AI Teammates, agents that work alongside people in Asana projects, take on tasks and draft deliverables. Using Managed Agents, the team added advanced features faster than it could have otherwise.

Availability

Managed Agents is available today. It can operate in a sandbox you control either running on your own infrastructure, or with a managed provider. NVIDIA OpenShell is open source under the Apache 2.0 license and available on GitHub and NVIDIA's developer resources page.

Transform how your organization operates with Claude

Get the developer newsletter

Product updates, how-tos, community spotlights, and more. Delivered monthly to your inbox.

Please provide your email address if you'd like to receive our monthly developer newsletter. You can unsubscribe at any time.

Giving companies more control over their AI agents, with NVIDIA | Claude by Anthropic