Agent Harness Design: 3 Patterns for Harnessing Claude's Intelligence

Building applications that balance intelligence, latency, and cost.

  • ProductClaude Platform
  • DateApril 2, 2026
  • Reading time11 min
  • Share

One of Anthropic’s co-founders, Chris Olah, says that generative AI systems like Claude are grown more than they are built. Researchers set the conditions to direct growth, but the exact structure or capabilities that emerge aren’t always predictable.

This creates a challenge for building with Claude: agent harnesses encode assumptions about what Claude can’t do on its own, but those assumptions grow stale as Claude gets more capable.

An agent harness is the software scaffolding around a model: the loop, tools, context management, and guardrails that turn raw intelligence into a working agent. Agent harness design is the practice of deciding what belongs in that scaffolding and, as models improve, what you can take out.

In this article, we share three patterns that teams should use when building applications that keep pace with Claude’s evolving intelligence while balancing latency and cost: use what it already knows, ask what you can stop doing, and carefully set boundaries with the agent harness.

1. Lean on the model, not the harness: use what Claude knows

We suggest building applications using tools that Claude understands well.

In late 2024, Claude 3.5 Sonnet reached 49% on SWE-bench Verified—then state of the art—with only a bash tool and a text editor tool for viewing, creating, and editing files. Claude Code is grounded in these same tools. Bash wasn’t designed for building agents, but it's a tool that Claude knows how to use and gets better at using over time.

Scores on the SWE-bench Verified benchmark across Claude model versions highlight its evolution.

We've seen Claude compose these general tools into patterns that solve different problems. For instance, Agent Skills, programmatic tool calling, and the memory tool are all built from the bash and text editor tools.

Programmatic tool calling, skills, and memory are compositions of our bash and text editor tools.

2. Strip your agent harness down: ask what you can stop doing

Agent harnesses encode assumptions about what Claude can’t do on its own. As Claude gets more capable, those assumptions should be tested.

Let Claude orchestrate its own actions

A common assumption is that every tool result should flow back through Claude’s context window to inform the next action. Processing tool results in tokens can be slow, costly, and unnecessary if it only needs to be passed to the next tool or if Claude only cares about a small slice of the output.

Claude calls tools, which are executed in an environment.

Consider reading a large table to reason about a single column: the whole table lands in context and Claude pays the token cost for every row it doesn't need. It’s possible to tackle this in tool design, using hard-coded filters. But this does not address the fact that the agent harness is making an orchestration decision that Claude is better positioned to make.

Giving Claude a code execution tool (e.g., bash tool or language-specific REPL) addresses this: it allows Claude to write code to express tool calls and the logic between them. Rather than the harness deciding that every tool call result is processed as tokens, Claude decides what results to pass through, filter, or pipe into the next call without touching the context window. Only the output of code execution reaches Claude’s context window.

Claude can write code that expresses tool calls and the logic between them.

The orchestration decision moves from the harness to the model. Since code is a general way for Claude to orchestrate actions, a strong coding model is also a strong general agent. Claude shows strong performance on non-coding evals using this pattern: on BrowseComp, a benchmark that tests the ability of agents to browse the web, giving Opus 4.6 the ability to filter its own tool outputs brought accuracy from 45.3% to 61.6%.

Let Claude manage its own context

Task-specific context steers Claude’s use of general tools like bash and the text editor tool. A common assumption is that system prompts should be hand-crafted with task-specific instructions. The problem is that pre-loading prompts with instructions does not scale across many tasks: every token added depletes Claude’s attention budget and it is wasteful to pre-load context with rarely used instructions.

Giving Claude the ability to access skills addresses this: the YAML frontmatter of each skill is a short description pre-loaded into the context window, providing an overview of the skill contents. The full skill can be progressively disclosed by Claude calling a read file tool if a task calls for it.

Claude can use skills to progressively disclose task-relevant context.

While skills give Claude the freedom to assemble its own context window, context editing is the inverse, providing a way to selectively remove context that’s become stale or irrelevant, such as old tool results or thinking blocks.

With subagents, Claude is getting better at knowing when to fork into a fresh context window to isolate work on a specific task. With Opus 4.6, the ability to spawn subagents improved results on BrowseComp by 2.8% over the best single-agent runs.

Let Claude persist its own context

Long-running agents can exceed the limit of a single context window. A common assumption is that memory systems should rely on retrieval infrastructure around the model. Much of our work has focused on giving Claude simple ways to choose for itself what content to persist.

For example, compaction lets Claude summarize its past context in order to maintain continuity on long-horizon tasks. Over several releases, Claude has gotten better at choosing what to remember. On BrowseComp, for example, an agentic search task, Sonnet 4.5 stayed flat at 43% regardless of the compaction budget we gave it. Yet Opus 4.5 scaled to 68% and Opus 4.6 reached 84% with the same setup.

A memory folder is another approach, allowing Claude to write context to files and later read them as needed. We’ve seen Claude use this for agentic search. On BrowseComp-Plus, giving Sonnet 4.5 a memory folder lifted accuracy from 60.4% to 67.2%.

Claude can persist context to a memory folder.

Long-horizon games, such as Pokémon, are an example of Claude’s improved ability to use a memory folder. Sonnet 3.5 treated memory as a transcript, writing down what non-player characters (NPCs) said rather than what mattered. After 14,000 steps it had 31 files—including two near-duplicates about caterpillar Pokémon—and was still in the second town:

caterpie_weedle_info:
- Caterpie and Weedle are both caterpillar Pokémon.
- Caterpie is a caterpillar Pokémon that does not have poison.
- Weedle is a caterpillar Pokémon that does have poison.
- This information is crucial for future encounters and battles.
- If our Pokémon get poisoned, we should seek healing at a Pokémon
  Center as soon as possible.

Later models wrote tactical notes. Opus 4.6, at the same step count, had 10 files organized into directories, three gym badges, and a learnings file distilled from its own failures:

/gameplay/learnings.md:
- Bellsprout Sleep+Wrap combo: KO FAST with BITE before Sleep
  Powder lands. Don't let it set up!
- Gen 1 Bag Limit: 20 items max. Toss unneeded TMs before dungeons.
- Spin tile mazes: Different entry y-positions lead to DIFFERENT
  destinations. Try ALL entries and chain through multiple pockets.
- B1F y=16 wall CONFIRMED SOLID at ALL x=9-28 (step 14557)

3. Set boundaries carefully in your harness design

Agent harnesses provide structure around Claude to enforce UX, cost, or security.

Design context to maximize cache hits

The Messages API is stateless. Claude cannot see the conversation history of prior turns. This means that the agent harness needs to package new context alongside all past actions, tool descriptions, and instructions for Claude at each turn.

Prompts can be cached based on set breakpoints. In other words, the Claude API writes context up until a breakpoint to the cache and checks whether the context matches any prior cache entries.

Since cached tokens are 10% the cost of base input tokens, here are a few principles in the agent harness that help maximize cache hits:

PrincipleDescription
Static first, dynamic lastOrder requests so that stable content (system prompt, tools) come first.
Messages for updatesAppend a <system-reminder> in messages instead of editing the prompt.
Don't change modelsAvoid switching models during a session. Caches are model-specific; switching breaks them. If you need a cheaper model, use a subagent.
Carefully manage toolsTools sit in the cached prefix. Adding or removing one invalidates it. For dynamic discovery, use tool search, which appends without breaking cache.
Update breakpointsFor multi-turn applications (e.g., agents), move the breakpoint to the latest message in order to keep the cache up-to-date. Use auto-caching for this.

Use declarative tools for UX, observability, or security boundaries

Claude doesn't necessarily know an application's security boundary or UX surface. Claude emits tool calls, which are handled by the harness. A bash tool gives Claude broad programmatic leverage to perform actions, but it gives the harness only a command string—the same shape for every action. Promoting actions to dedicated tools gives the harness an action-specific hook with typed arguments it can intercept, gate, render, or audit.

Actions that require a security boundary are natural candidates for dedicated tools. Reversibility is often a good criterion, and hard-to-reverse actions such as external API calls can be gated by user confirmation. Write tools like edit can include a staleness check so Claude doesn't overwrite a file that changed since it was last read.

Dedicated tools can be used for actions based upon security, UX, or observability considerations.

Tools are also useful when an action needs to be presented to a user. For example, they can be rendered as a modal to display a question clearly to the user, give the user multiple options, or block the agent loop until a user provides feedback.

Finally, tools are useful for observability. When the action is a typed tool, the harness gets structured arguments it can log, trace, and replay.

The decision to promote actions to tools should be continually re-evaluated. For example, Claude Code's auto-mode (in research mode at the time of publication) provides a security boundary around the bash tool: it has a second Claude read the command string and judge whether it's safe. This pattern can limit the need for dedicated tools, and should only be used for tasks where users trust the general direction. Dedicated tools can still earn their place for certain high-stakes actions.

The future of agent harness design

The frontier of Claude’s intelligence is always changing. Assumptions about what Claude can’t do need to be re-tested with each step change in its capability.

We see this pattern repeat itself. In an agent we built for long-horizon tasks, Sonnet 4.5 would wrap up prematurely as it sensed the context limit approaching. We added resets to clear the context window in order to address this "context anxiety." With Opus 4.5, the behavior was gone. The context resets we built to compensate had become dead weight in the agent harness.

Removing this dead weight is important because it can bottleneck Claude’s performance. Over time, the structure or boundaries in our applications should be pruned based on the question: what can I stop doing?

To use all tools and patterns discussed here, check out our claude-api skill.

Acknowledgements

Written by Lance Martin, member of technical staff on the Claude Platform team. Special thanks to Thariq Shihipar, Barry Zhang, Mike Lambert, David Hershey, and Daliang Li for helpful discussion on the topics covered. Thanks to Lydia Hallie, Lexi Ross, Katelyn Lesse, Andy Schumeister, Rebecca Hiscott, Jake Eaton, Pedram Navid, and Molly Vorwerck for their editorial review and feedback.

Transform how your organization operates with Claude

Get the developer newsletter

Product updates, how-tos, community spotlights, and more. Delivered monthly to your inbox.

Please provide your email address if you'd like to receive our monthly developer newsletter. You can unsubscribe at any time.