HCLTech joins the Claude Partner Network as a Global Premier partner

HCLTech will bring Claude into the solutions it provides for banks, hospitals, telecom companies, and manufacturers.

  • Category Enterprise
  • Date October 21, 2026
  • Reading time 4 min
  • Share

Anthropic is partnering with HCLTech (opens in new tab), a global technology company with more than 230,000 people in 60 countries. HCLTech will build agentic solutions on Claude for its clients through a dedicated Anthropic Business Unit and Center of Excellence, embed Claude in HCLSoftware products, and integrate Claude and Claude Code into AI Force, the platform it uses to run IT services for clients. HCLTech becomes a Global Premier Partner (opens in new tab) in the Claude Partner Network, the top tier, which requires 1,000 certified practitioners (opens in new tab).

HCLTech provides solutions for financial services, manufacturing, life sciences and healthcare, technology, semiconductor, telecom and media, retail and CPG, and mobility and public services. In these environments, a mistake is expensive and every change needs to be reviewed, logged, and approved. The partnership is built to put Claude into that work with the controls designed for those environments.

How HCLTech is putting Claude to work

HCLTech is bringing Claude into its business in three places and is designing each with guardrails and human review.

  • A dedicated Anthropic Business Unit and Center of Excellence. HCLTech’s forward-deployed engineers will set up secure sandbox environments where clients can test Claude against their own systems and data before deploying. The Center will train client workforces, help engineering teams adopt AI-native practices, and build the organizational controls for running agents safely at scale.
  • Claude inside HCLSoftware products. HCLSoftware becomes an Anthropic independent software vendor (ISV) partner and will embed Claude in select products across cybersecurity, automation, business process applications, and application development. The first are HCL BigFix for endpoint management, HCL AppScan for application security testing, and the Actian AI analyst for data and analytics.
  • Claude and Claude Code in AI Force. AI Force is how HCLTech delivers IT support, code remediation, and digital employee services for the enterprises it serves. Claude and Claude Code go into that platform with policy guardrails and exception handling. Agents handle the routine work, and HCLTech engineers oversee high-impact changes.

“Few technology companies combine the scale of a global systems integrator with the product depth of an ISV,” says C Vijayakumar, CEO and Managing Director at HCLTech. “That gives us a rare advantage to securely engineer and deploy Agentic AI at scale and deliver the business outcomes that matter most to our clients. Our partnership with Anthropic further strengthens our capabilities to achieve the same.”

"AI can only be as useful as it is trustworthy, and we build Claude to give companies the confidence to bring it into their most sensitive and valuable work,” says Daniela Amodei, Co-founder and President at Anthropic. “HCLTech manages those kinds of systems for banks, hospitals, telecom companies and manufacturers, and we’re excited to partner with them as they integrate Claude and Claude Code. This partnership — and our broader commitment to advancing capability and safety together — is how AI will change the way entire industries run for the better.”

To learn more about working with Anthropic partners, visit the Claude Partner Network (opens in new tab).

Transform how your organization operates with Claude

Get the developer newsletter

Product updates, how-tos, community spotlights, and more. Delivered monthly to your inbox.

Please provide your email address if you'd like to receive our monthly developer newsletter. By submitting, you acknowledge the Anthropic Privacy Policy(opens in new tab) and can unsubscribe at any time.