How a non-technical project manager built and shipped a stress management app with Claude Code in six weeks

Kostiantyn Vlasenko had never written a line of code when he set out to build Respiro. Just over a month later, his product was live on the App Store.

  • ProductClaude Code
  • DateMay 1, 2026
  • Reading time8 min
  • Share

In our series, Day zero: founder stories, we profile the builders behind some of the world’s most interesting and inspiring startups. In this article, we highlight Kostiantyn Vlasenko, a winner of the Claude Opus 4.6 Hackathon and creator of Respiro.

FounderKostiantyn Vlasenko
CountryUkraine
StartupRespiro

Fifteen minutes before joining the video call for this interview, Kostiantyn Vlasenko was feeling nervous. He was so preoccupied with thinking through what he wanted to say, though, that he actually didn't notice his own anxiety—but his phone did.

"The app detected this and alerted me, 'Mate, you can just go and do a short box breathing session. Box breathing has previously helped you de-stress,'" he says.

That app, Respiro, is Vlasenko's creation. Although a project manager with a decade of experience, he’d never shipped a line of code until February 2026 when he decided to build a project for the Built With Opus 4.6 Claude Code Hackathon. A month later, Respiro (an iOS app for science-backed stress management) is live on the Apple App Store, has hundreds of users, and runs on an architecture involving 15+ specialized subagents that Vlasenko built and orchestrates himself.

He did it all with Claude Code, in 72 hours, with no team and no programming experience.

The problem no app could solve

As a project manager at Mythical Games, Kyiv-based Vlasenko has spent ten years managing stakeholder pressure, team dynamics, and the relentless pace of product releases. He found that breathing techniques and mindfulness helped keep his stress level under control; what he couldn’t find was a stress management tool that kicked in during moments of actual stress.

"The existing apps could notify me to do some deep breathing at 10:00 PM or whatever. But they didn’t understand that I'm stressed right now," he explains. He was on vacation in the mountains of western Ukraine when the idea crystallized: build an app that detects stress signals from your personal device(s) in real time, and then intervenes with a guided mindful breathing exercise at the moments when you need it most. The only problem was that he didn't know how to build apps.

Managing agents like people

At the time, Vlasenko was using Claude for automating work tasks like Jira updates and posting meeting notes in Slack and had only recently started using the Claude Code CLI. “And then I thought, okay, I'm familiar with how my team members write code using Claude. Why can’t I do it too?” he says.

He quickly realized that his project management background was more important than his coding skills. "I have a lot of experience managing real people," he said. "I realized this was the same thing, only managing agents inside my IDE, and I was really surprised how easy it was."

Vlasenko jokes that his first prompt was essentially Hey Claude, just give me an application that will make me less stressed but, even so, he says, the initial result amazed him. "Wow, this is impressive. It's not just in my head, it's inside my phone right now, and it works!"

But Vlasenko didn't stop there. He used Claude to research how agent systems work and which Apple APIs could feed his stress-detection logic, and then had Claude help build out a multi-agent architecture: a TCA architect agent, a Swift developer agent, a Metal specialist, a code reviewer, and more, all running in parallel across different modules.

Claude also made pivoting painless: when the initial React Native-based MVP of Respiro became problematic because Vlasenko lacked an Android phone to test on, he used Claude Code to rewrite the app in Swift, from scratch, in a few hours.

All told, he says, going from initial idea to a full-featured App Store-ready version of Respiro took just under six weeks.

From Claude Code code to App Store

Building the app was one thing. Shipping it was another, and Vlasenko had never navigated the Apple Developer Program before. He used Claude to guide him through the sometimes confusing process, step by step.

"When I got stuck, I could just take a screenshot and ask Claude, 'Hey, what should I press here?'" he says. He used the same approach to set up other third-party services, like Sentry for logging and Amplitude for analytics. “I'd tell Claude, I completed the sign-in, here's the API key and 99 percent of the time Claude got it on the first try,” Vlasenko said. The other one percent of the time, he continued, “I just needed to refine and give more clarity to what I was asking for in the first prompt, and within a few more tries Claude gives me the results I want.”

In fact, Vlasenko considers Claude’s vision capabilities to be its most under-appreciated feature. “You send Claude a screenshot to analyze and it tells you what it sees. Then you use this to have Claude guide you through even the most complex UX, ” he explained. “Like, I had to create an API token on Meta and I was just getting lost in their interface, but Claude really understands and guides you everywhere you need to go.”

Marketing Respiro is also a Claude-assisted endeavor. When Vlasenko needed analytics, Claude went beyond integrating Amplitude’s basic SDK to set up full user funnels, retention metrics, and active tracking for daily and monthly users. When he needed content, Claude started writing his blog posts and helping him create TikToks. Claude also suggested a growth strategy Vlasenko says he never would have thought of: reaching out to psychologists and mindfulness practitioners who could recommend Respiro to their clients. He tried it. It worked. Practitioners started recommending the app.

Founder mode at work

The skills Vlasenko developed building Respiro weren’t only applied to his side project. He's now committing code releases and directly shipping features as part of his day job at Mythical Games. Moreover, he's become an internal advocate for the development process he developed while building Respiro, sharing his Claude folder and workflows with the engineering team.

"Most of them came back saying, Hey, this workflow is much better than what I have right now! " he noted. As a result, Mythical now has a small internal team delivering work entirely through Claude. It was not, however, a completely frictionless transition for all involved, Vlasenko observed. "It's hard for some engineers to switch the mindset of not completely controlling every line of code,” he said. “For me, it was easy because I don't have a deep programming background and it just felt like a natural way of working.”

For Vlasenko, the experience of building Respiro has erased any boundaries between what's possible and what isn't. He's building voice-guided practices and motion exercises into the app’s next release, working from a roadmap Claude helped him write and logging seven or eight hours of coding sessions after finishing his regular workday.

"I would say that Claude Code is my new addiction," he said.

The Claude Code Day Zero Questionnaire™
In which we ask founders the same silly questions to learn more about the person behind the keyboard.
Who or what inspires you?LeBron James. His discipline, consistency, and long-term mindset are incredibly inspiring. He didn't just rely on talent; he built one of the all-time greatest careers through relentless focus and execution. Also, Warren Buffett — very different field, but the same core traits: patience, consistency, and clarity of thinking over decades. I really admire people who achieve greatness not by luck, but by staying consistent for a very long time.
If you could go back in time, what would you have done differently and why?I wish I had realized earlier that building a product is actually the easy part. Communicating its value is much harder! Today, it's surprisingly easy to build something high-quality, especially with tools like Claude. But getting people to understand why it matters, why they should care — that's the real challenge.
If someone wrote a book about your startup journey, what would it be titled?"Autonomous by Design"
What does your workspace look like?About 70% of the time, I work on my MacBook connected to an external monitor, keyboard, and mouse. Around 20% just on my laptop when I'm not at home. And about 10% — from my phone, usually when I get an idea and don't want to wait. Also, my cat is often on the desk keeping me company (and making sure I don't work non-stop for too many hours).
How many browser tabs do you have open right now?Right now — around 5. I try to keep it minimal. Usually, I have a YouTube video playing in the background — I like listening to true crime or founder podcasts. I also actively run a Threads account where I share what I'm building, experiments, Claude workflows, and help others set up their own systems.

Transform how your organization operates with Claude

Get the developer newsletter

Product updates, how-tos, community spotlights, and more. Delivered monthly to your inbox.

Please provide your email address if you'd like to receive our monthly developer newsletter. You can unsubscribe at any time.