How ABC Legal turned every employee into a builder with Claude Managed Agents

ABC Legal transformed their organization’s AI adoption from scattered experiments to a governed fleet of specialized agents with Claude.

  • Product Claude Enterprise
  • Date August 17, 2026
  • Reading time 16 min
  • Share

When Brandon Fuller, CTO of ABC Legal, a U.S.-based legal document delivery company, rolled out Claude Enterprise to the company's 1,100 employees earlier this year, something clicked immediately. Teams across the company (service of process, eFiling, and appearance counsel operations, plus marketing, compliance, finance, and more) started building automations on their own, without being asked.

"Our users really flocked to it," Fuller recalls. "They saw the ease of use of connectors and tools, and suddenly we had people all over the organization automating the tasks that had always eaten up their day."

It was exactly the kind of adoption any CTO hopes for. But Fuller saw an opportunity to go further: what if ABC Legal could also run a fleet of AI agents that were versioned, observable, and always on?

That ambition came down to infrastructure. Early agents lived wherever their builder happened to put them, as scheduled tasks on individual desktops. Moving them off personal machines would let them run unattended and give Fuller a single view of what had been built, what it cost, and whether it ran last night.

So he deployed Claude Managed Agents: one common deployment structure, shared workspaces, a single audit and billing surface, and always-on agents in the cloud instead of on a person’s laptop.

As of July 2026, Fuller and his team at ABC Legal have tracked:

  • 50+ agents built with Managed Agents in production
  • Up to ~50% reduction in the cost of the human tasks some agents cover, before heavy optimization
  • ~310 employees across every department using Claude for daily work

Here’s how they got there and what they learned in the process.

From enthusiasm to engineering: treating every agent like software

When they first deployed Claude Managed Agents, Fuller had the team define every agent as code. He believes this is the natural form for an agent to take. As he explains, “an agent is really just structured text, a prompt plus configuration, and anything that is text can live in a repository where the whole company can see it, review it, and improve it.” An agent's prompt, tool list, schedule, credentials, and memory all go into configuration files kept in a git repository alongside the company's software. Nothing about an agent changes except through a pull request someone approves, which gives every agent version history, code review, rollback, and an audit trail.

He spent a week building a starter kit with two templates, stored in dedicated git repositories. One is for event-driven agents, which start the moment something happens, like a new job arriving or a document coming back from a court. The other is for scheduled agents, which run on a timer: hourly, daily, or weekly. Each agent lives in its own folder with a standard structure: a JSON config file, a system prompt in Markdown, deployment scripts, and operational documentation. Merging a change into the main branch deploys the agent automatically. A builder never has to write software. They clone the repo, copy a starter template, tell Claude Code what the agent should do, and get back everything the agent needs: config, prompt, credential store, and memory.

Bridging the technical divide

Fuller gathered the company’s 15-person steering committee, drawn from finance, marketing, operations, and development (none of them software developers), and had them clone the repository and build Managed Agents using Claude Code.

The goal was to prove that non-developers could build production agents themselves. If every agent had to route through the dev team, that bottleneck would cap how fast the whole company could move. What made it safe is that they were not writing software. Instead, they were filling in configuration and a prompt, and Managed Agents supplied the runtime.

"I had to explain what a PR was to them. A lot of [the non-software engineers] thought it meant running, like a PR, the fastest you can,” he said. “Now they're doing pull requests and sending them to each other."

Within a week, all 15 employees had working agents. Those builders went back to their teams and trained others. Within a month, roughly 50+ agents were running across ABC Legal. Each agent has a name, an owner, and a single job.

ABC Legal now has an agent at most stages of the legal filing process and the operations around it.

The AI Code Reviewer reviews every pull request across four codebases, running multi-model analysis to catch security bugs, performance regressions, and committed credentials. Engineers now wait for its review before merging.

The EvidenceChain™ Delivery Agent took over a weekly chore an account manager used to do by hand. ABC Legal runs a proprietary site, EvidenceChain.com, where courts, plaintiffs, and defendants look up the record of a service completed in the field, including who the process server was, when they attempted it, and photos of the document delivery. One customer wanted specific records pulled from it on an ongoing basis. The agent now pulls a database report for matching jobs, retrieves each PDF with a browser built into the Managed Agent, and delivers it to the customer's FTP server daily. The account manager who set it up had never automated anything, and built it in about an hour by describing it to Claude Code.

The eFiling Rejection Diagnoser fires automatically when a court rejects a filing, reads the job details, checks the court's rules, and posts a diagnosis to Slack in about a minute, work that used to consume hours of an employee’s day. A job-verification agent checks every incoming job against the courts. It navigates a court website in a browser, confirms the hearing or case is filed appropriately and actually occurring on the stated date, then adjusts the job based on what it found, flagging jurisdictions, courts, and statute-of-limitations timeframes.

The Attorney Coverage Agent works the network of attorneys to get hearings covered, checking availability, emailing them, and reading replies about availability and pricing so a coordinator can confirm coverage.

In finance, an AR-remittance agent parses a remittance email, builds the NetSuite payment-application file, and posts it to Slack for one-click approval, and then imports it, with a daily agent that renders a capitalize-or-expense verdict on each engineering ticket. Marketing runs a Google Ads analyst that posts a weekly recommendation for the channel lead. In operations, a review agent called Charvis checks completed service jobs and now agrees with the compliance team about 98% of the time.

The Service-Overdue-Nudger works the tier-1 layer of ABC Legal's operational backlogs, the repetitive first pass a person would otherwise do, and drafts tiered daily outreach messages for human approval.

Making the agents smarter: harvest, tune, repeat

ABC Legal's agents work under human supervision, posting what they did or what they recommend to Slack, where people reply in threads and react with emoji.

Hank, an internal code review agent, posts every review to a shared Slack channel. Each entry names the pull request and the counts that came out of it so the trail of what the agent decided is public and searchable.

Fuller saw all that reaction data as a training signal going to waste. Not every agent needs the signal, though. Most of the fleet are single-task runners whose output no one grades, and they work alone. For the agents that do collect graded feedback, ABC Legal uses a three-role architecture: separate agents that share one workspace, environment, and credential vault but run on different schedules. The pattern turns messages in Slack into versioned, human-approved changes to the agent:

  1. The Initial Agent does the work, usually in real time as a job comes in or a document comes back, and records an audit trail of each action.
  2. The Harvester runs hourly or daily and gathers human feedback from Slack, where it arrives as thread replies and emoji reactions. Each one becomes a labeled data point.
  3. The Tuner runs weekly, looks across everything at once, and proposes a change to the prompt or config rather than the model's weights. It drafts only. A human reviews and merges the pull request.
In ABC Legal’s self-improving agent loop, an initial agent does the work in real time, a harvester sweeps up human feedback from Slack on an hourly cadence, and a weekly tuner proposes prompt and config changes as a pull request. Agents improve through the same workflows developers already use.

One example is "deliveries-as-code," Fuller's agentic system for tuning how work gets routed, which started at Docketly, ABC Legal's 50-person sister company. Docketly organizes its work around deliveries, each with its own ruleset for routing and handling. All 145 or so rulesets are single YAML files in git rather than records in an admin screen, so tuning a delivery means editing a file and opening a pull request.

Four agents make up the loop: one posts a weekly verdict to Slack, the Harvester turns reactions into labels based on human feedback, the Tuner opens a pull request on the YAML, and a fourth agent pushes the merged config to the production database. That fourth agent only executes what a human has already reviewed and approved. In practice, an emoji reaction flagging a mis-routed delivery can become a merged change to that delivery's routing rules within the week. The review is the only manual step in the loop.

Why Claude Managed Agents

Fuller evaluated multiple frameworks before settling on Claude Managed Agents as his organization’s agentic harness. His criteria were specific: the platform had to have versioning, observable sessions, workspace billing, model selection, memory primitives, MCP wiring, and, most critically, no infrastructure to babysit.

The platform's division of responsibility maps cleanly to how Fuller wants to run things. Anthropic’s managed infrastructure owns everything that makes an agent run: the execution loop, sessions, memory, the console, and the models themselves. ABC Legal owns the prompt, the tool list, the trigger logic, the audit trail, and the feedback loop on outcomes.

A few capabilities proved especially important at scale:

  • Versioning: every push creates a new agent version with optimistic locking. Rollback is trivial.
  • Model flexibility: the default is Claude Sonnet for most agents, Claude Haiku for high volume and fast tasks, and Claude Opus when deeper reasoning justifies the cost. Swapping models is a one-line change.
  • MCP wiring and credential vaults: agents connect to ABC Legal's own platform (with over 100 tools available), Metabase for reporting, Slack for human-in-the-loop interaction, and Atlassian for project management.
  • Scheduled deployments: recurring agents run on cron schedules through Bitbucket Pipelines, which already handles repo access, secrets, and billing.

ABC Legal tracks every dollar of AI spend, broken out by vendor, tool, team, and use case. Spend climbed as the fleet went live through the spring, then started falling in July while usage kept growing, the result of the efficiency work described below, with a ~50% reduction in cost for the tasks many agents cover and ~310 employees across every department using Claude.

The company's approach to cost is deliberate: push spend toward vertical, operational tools and agents where return is measurable, while keeping horizontal chat and ideation usage broad and costs in check. Most agents start with a human in the loop, where the agent looks at the job or ticket and makes a recommendation for a person to review before anything is acted on. The recommendation is either stored in the job and surfaced in a banner so the person can accept or reject it in the flow of their work, or posted to a Slack channel where people can reply in the thread. Those responses build a labeled dataset of good and bad calls, which feeds the harvester and tuner loop and lets the team write evals and benchmark agents across frontier models. Once an agent proves it is as good as or better than the humans on that specific task, it shifts into automation mode and acts on its own, and it stays inside the same measurement framework afterward to watch for any changes in performance.

The metric ABC Legal tracks is an efficiency ratio; the value an agent delivers measured against what it costs to run. Every Managed Agent reports its own value back to a data warehouse on each run, in hours and dollars. Agents follow a J-curve, often starting underwater while they are new and running larger models, then flipping positive as the team writes evals, moves to cheaper and faster models, and trims tokens.

Best practices for deploying a fleet of agents

Fuller’s experience with deploying AI–specifically Claude Managed Agents–led him to a few working principles about using the technology:

‍

  • Think of everything as code. "Code is just structured text. LLMs are text engines,” he said. “The more of your business you can turn into text in a repo, the more leverage agents give you." This applies to traditional software and equally to prompts, schemas, dispatch rules, notification templates, and business configurations.
  • Start with humans in the loop. Every agent begins by posting recommendations for human review. Only after demonstrating consistent agreement with human decisions does it earn the right to act independently. "Every agent earns trust before it acts alone. It doesn't start there."
  • Use the PR as your control surface. "If you want an agent involved in a decision, make the decision look like a pull request." Line-by-line comments, approval workflows, and immutable audit trails come free with version control, and compose naturally with both AI and human review.
  • Invest in the feedback loop. The harvester-tuner pattern means agents improve without retraining. Slack replies and emoji reactions become structured signals that feed back into prompt and config changes, all through the same pull request workflow humans already use.
  • Skip the scheduled-tasks detour. ABC Legal spent real time building scheduled tasks and local routines before moving to Managed Agents, largely because the product had only just launched in beta. Fuller's advice today is to go straight to Managed Agents.
  • Expect the git hurdle, not the AI hurdle. The hard part was getting business users comfortable with cloning a repo and working in Git and pull requests, more than anything about the AI itself. It worked, and fast, but it was a real hurdle, and Fuller would like to see it made easier in the tooling itself.
  • Not every task deserves an agent. The cost is real, so every team has to think in terms of value over cost. The work is picking tractable problems that genuinely save time or create automation, and being willing to say a given task is not worth an agent.

What's next

ABC Legal's agent fleet continues to grow. In-flight projects include a service photo reviewer, a PagerDuty triage agent, a daily KPI digest, and expanded Tuner loops on existing agents.

The team is also identifying more "X-as-code" candidates: notification templates, event routing rules, and dispatch logic that can be moved into repositories where agents can read, reason about, and propose improvements.

As Fuller puts it: "We want AI to support a business that can run itself, with employees free to steer it."

Learn more about Claude Managed Agents.

‍

Transform how your organization operates with Claude

Get the developer newsletter

Product updates, how-tos, community spotlights, and more. Delivered monthly to your inbox.

Please provide your email address if you'd like to receive our monthly developer newsletter. You can unsubscribe at any time.