COBOL Modernization with AI: Breaking the Cost Barrier

Legacy code modernization stalled for years because understanding legacy code cost more than rewriting it. AI flips that equation.

COBOL modernization with AI: breaking the cost barrier

COBOL is everywhere. It handles an estimated 95% of ATM transactions in the US. Hundreds of billions of lines of COBOL run in production every day, powering critical systems in finance, airlines, and government.

Despite that, the number of people who understand it shrinks every year.

The developers who built these systems retired years ago, and the institutional knowledge they carried left with them. Production code has been modified repeatedly over decades, but the documentation hasn't kept up. Meanwhile, we aren't exactly minting replacements—COBOL is taught at only a handful of universities, and finding engineers who can read it gets harder every quarter.

Given these roadblocks, how can organizations modernize their systems without losing the reliability, availability, and data they’ve accumulated over decades? And without breaking anything?

What is COBOL modernization?

COBOL modernization is the process of updating legacy COBOL applications—by rehosting them on new infrastructure, refactoring the code, rewriting it in a modern language like Java, or replacing the system entirely—while preserving the decades of business logic embedded in them. Cost has historically been the barrier: understanding what the code does is the most expensive step.

Why COBOL modernization is different

COBOL modernization differs fundamentally from typical legacy code refactoring. You aren’t just updating familiar code to use better patterns, you’re reverse engineering business logic from systems built when Nixon was president. You’re untangling dependencies that evolved over decades, and translating institutional knowledge that now exists only in the code itself.

Modernizing a COBOL system once required armies of consultants spending years mapping workflows. This resulted in large timelines and high costs that few were willing to take on.

AI changes this.

Claude Code, Anthropic's agentic coding tool, can automate the exploration and analysis phases that consume most of the effort in COBOL modernization. These tools can:

  1. Map dependencies across thousands of lines of code
  2. Document workflows that nobody remembers
  3. Identify risks that would take human analysts months to surface
  4. Provide teams with the deep insights they need to make informed decisions

With AI, teams can modernize their COBOL codebase in quarters instead of years.

Four approaches to COBOL modernization: rehost, refactor, rewrite, replace

Most modernization efforts pick from four approaches.

‍Rehosting moves COBOL unchanged onto cheaper infrastructure—fast, but the maintainability problem remains.

‍Refactoring restructures the code without changing behavior. Rewriting converts it to a modern language like Java or Python—the highest payoff and, historically, the highest cost and risk.

‍Replacing swaps the system for a commercial product, when one fits. The economics of the rewrite path are what AI changes most, which is the focus of the rest of this post.

How AI changes COBOL modernization

AI excels at streamlining the tasks that once made COBOL modernization cost-prohibitive. With it, your team can focus on strategy, risk assessment, and business logic while AI automates the code analysis and implementation.

Automated exploration and discovery

AI starts by reading your entire COBOL codebase and mapping the structure.

It identifies program entry points, traces execution paths through called subroutines, maps data flows between modules, and documents dependencies that span hundreds of files.

This kind of mapping goes beyond simple call graphs. Shared data structures, file operations that create coupling between modules, initialization sequences that affect runtime behavior—these implicit dependencies don't show up in static analysis because they involve data shared through files, databases, or global state. They're also exactly what makes COBOL modernization risky, which is why automated discovery matters: it finds these hidden relationships before they cause problems during migration.

Workflow documentation also emerges out of this analysis.

By tracing how data moves through a system from input to output, AI can produce diagrams and written descriptions of processing pipelines that nobody remembers building but everyone depends on.

Risk analysis and opportunity mapping

With the codebase mapped, AI can assess which components are safe to move and which need careful handling. Modules with high coupling can be more risky to modernize. Isolated components surface as candidates for early, independent modernization. Duplicated logic points to refactoring opportunities. Areas with accumulated technical debt get documented before they become migration surprises.

Strategic planning with expert oversight

This is where human judgment becomes essential. Your COBOL engineers bring the understanding of regulatory requirements, business priorities, operational constraints, and risk tolerance that AI cannot.

The planning phase develops a detailed roadmap that sequences modernization work strategically:

  • AI suggests prioritization based on the risks, dependencies, and complexity it identified during analysis.
  • Your team reviews these recommendations and decides which components to modernize first based on business value, technical risk, and organizational priorities.
  • This is also when your team defines the target architecture, code standards, and integration requirements for modernized components.

Code testing and validation are also defined before any code changes:

  • AI designs preliminary function tests that verify migrated code produces identical outputs to legacy COBOL.
  • Your team decides whether those tests are sufficient, which business scenarios need manual validation by subject-matter experts, and what performance benchmarks the modernized components need to meet.

Incremental implementation with continuous validation

Execution happens one component at a time, with validation at each step. AI translates COBOL logic into modern languages, creates API wrappers around legacy components that stay in place, and builds the scaffolding to run old and new code side by side during transition.

Each step either succeeds and gets validated, or fails and gets corrected while the scope is small.

You never have massive changes in flight where failure means rolling back weeks of work. As your team sees modernized components passing tests, they gain confidence to tackle progressively more complex parts of the system.

Start your COBOL modernization

The approach outlined above works for COBOL systems of any size.

Tools like Claude Code can automate much of the exploration and analysis work described, giving your team the comprehensive understanding they need to plan and execute migrations confidently.

Start with a single component or workflow that has clear boundaries and moderate complexity. Use AI to analyze and document it thoroughly, plan the modernization with your engineers, implement incrementally with testing at each step, and validate carefully. This will build organizational confidence and surface adjustments needed for your systems.

The economics of COBOL modernization have shifted. AI makes the economics work by automating what used to require armies of consultants, freeing your engineers to make the migration decisions that require their domain expertise.‍

For a step-by-step guide, see Anthropic's Code Modernization Playbook.

For the step-by-step process behind ports like these, see how Anthropic runs large-scale code migrations with Claude Code.
Thanks to Dan Mason, technical member of Anthropic staff, for their contributions.

Transform how your organization operates with Claude

Get the developer newsletter

Product updates, how-tos, community spotlights, and more. Delivered monthly to your inbox.

Please provide your email address if you'd like to receive our monthly developer newsletter. By submitting, you acknowledge the Anthropic Privacy Policy(opens in new tab) and can unsubscribe at any time.