How an Anthropic field marketer uses Claude Code to send weekly personalized updates to every sales rep

Adam Ward, on Anthropic’s marketing team, shares how he uses Claude to turn one weekly sales report into a personalized Monday briefing for every account executive he supports.

  • ProductClaude Code
  • AuthorAdam Ward
  • DateAugust 24, 2026
  • Reading time10 min
  • Share

One of the biggest challenges I’ve faced as a marketer is keeping the sales team up to date with everything that’s going on in the field. Most marketers know the hallway conversation where a sales rep says, “Oh, I never heard about that event” (or that new whitepaper, that webinar) and you realize you’ve missed a chance to share the latest work with sales reps, and in turn, your customers.

My initial solution was one many marketers will recognize: the 15-minute Monday morning stand-up with the sales team. I spent Sunday evenings collating updates from across the business and turning them into presentable slides, and then delivered the info live in the meeting and shared the deck in Slack. Job done, right? Not quite: with access to Claude, this all felt overly manual and as our team grew and I started supporting multiple sales teams, my slide routine couldn’t keep up. The updates were also becoming less useful, because I no longer had time to pick out the opportunities that were right for each team.

I wanted Claude to do the work and create a better “product” for each sales rep: a weekly digest tailored to their accounts and matched to everything we had going on in marketing.

Thankfully, we had organized a marketing hackathon: dedicated time to rebuild repeatable processes and workflows with Claude Code. I huddled with my team and we dedicated an hour to this problem, which made all the difference. Casual, often peer-led learning opportunities like hackathons allow for experimentation and exploration you wouldn’t otherwise carve out time for in your day to day, and our team was no exception.

You don't need to code, you need to explain

One of the biggest questions I get from fellow marketers is, “How do I get started with AI?” My approach, especially with Claude Code, is to open with a prompt explaining to Claude that although I’m not technical, I have this specific challenge, and Claude should treat me as a product manager who deeply understands the business problem, and work with me step by step. I think out loud, so I'll often record myself explaining the problem and give Claude the transcript; that way, Claude has all the business context.

In the case of our team’s weekly AE digest, I started by outlining the goal to Claude: a weekly Slack message to each rep on what’s happening in marketing and how it would help their customers. I then wrote a fake weekly update to give Claude a template to work towards. I know sales reps are action-oriented, so I started with a “top three things for the week” list, featuring three action items, such as upcoming events or recent content, they can share with their customers. I also wrote a separate template for manager roll-ups, since managers typically want a holistic view of their team rather than just individual accounts.

Next, I connected Claude to BigQuery via MCP; BigQuery is our marketing team’s source of truth, offering granular insights into data from HubSpot, Clay, and Salesforce. I wanted to start simple, so I began with our single source of truth for events and webinars. To personalize each update, I had Claude pull the rep’s territory from our CRM and any relevant account updates communicated in Slack. That way, Claude can parse the two together to create a personalized weekly update.

Over time, I’ve worked with other teams across marketing to enrich the data, so the briefing now includes new content like blog articles, ebooks, customer stories, webinars, and even events from our partner ecosystem.

User feedback is the real prompt engineering

To roll this out to the field, I started with one sales team that agreed to be the test group. Sending to a group of 10 people felt less daunting in case errors came up, and the group was committed to providing feedback. After the initial send, I made a few tweaks.

Some issues were just errors. For example, where an event had no URL in the source sheet, Claude composed a plausible-looking one that led nowhere. We immediately wrote it into the prompt as a hard rule: never invent a URL. A link now renders only if the address comes character for character from the source sheet. A later version dropped linkless events from the briefing entirely, because we realized that events for which our sellers can't register anyone are just noise.

By the end of the first week, the prompt held nine content rules, each traced to a piece of feedback from a seller or a manager. A seller flagged an engineering VP recommended for a workshop aimed at knowledge workers, so contact titles are now checked against an event's intended audience, and mismatches are dropped without comment. An industry gate keeps retail accounts off finance dinner invitations, and brand-new sellers who don’t have accounts yet get a short welcome note instead of a blank message.

Other issues were data problems. Anyone in marketing knows how hard it is to maintain a single source of truth. The field events sheet, for example, has had its columns rearranged three times in six weeks. To plan for that, we changed the prompt to open every run by reading the sheet's header row and verifying the column map before composing anything. Instead of hard-coding “look at Column C,” the instruction is now something like, “Look at the column with the event URL.”

Rolling the digest out across the business

After these initial runs, I expanded the digest to every team I support, and field marketing now runs it for all of sales. Every Monday morning, account executives across several Anthropic sales segments open Slack to a direct message that lists three priority actions for the week, field events for their accounts, contacts who have already registered for upcoming webinars, relevant marketing content to share, and other follow-up suggestions.

Each message is composed from the recipient's own account list, so no two messages are alike. The digest is working; we recently doubled registrations for an executive dinner in a week, purely because the right reps had the right event in front of them on Monday morning.

When Anthropic's business development representatives (BDRs) wanted their own version of the digest, we duplicated the prompt for them with a change in one field, since BDRs map to accounts through a different relationship in our CRM than account reps do. The prompt structure and content rules carried over unchanged, and the BDRs were live within two days. I’ve since done this for the customer success and alliance teams too, and I also provide an overview of all marketing activities for other cross-functional partners outside sales.

No matter how fast the business moves, my team and I, with Claude’s help, make sure that sales reps start their Monday knowing exactly what’s happening that week and what accounts and events to prioritize. Each Monday's send is archived in full, so I can pull up exactly what any seller received on any date, and managers see their whole team's recommendations in a single roll-up. I still read what goes out, though the system no longer waits for my approval. When I went on holiday a few weeks ago, the Monday send went off on its own, without a hitch.

An example of what a Monday brief looks like, shown with a UI mockup depicted with synthetic data that does not represent real companies or individuals.

Best practices for getting started with Claude

Below, I share tips and tricks inspired by my own experience working with Claude Code:

  1. Start small, with something you already do manually. It can be hard to get started when there’s so much noise about what people are doing with AI. My advice: pick the repetitive task you spend the most hands-on time on and ask Claude to rebuild it. That way, you’ll be able to judge the output because you already know what good looks like. If the problem still feels too big, use Claude as a thought partner to break it into steps. And if it’s something you share with other people, route the early runs to yourself first so you catch the errors before anyone else does.
  2. Write instructions in plain language and version each document. Brief Claude the way you’d brief a new colleague and Claude will do the rest. Instruct Claude to save each update as a numbered version with a one-line note of what’s changed, so you have a record of the prompts that produced each past run. Ours is a markdown file my colleagues run for their own segments; we started from a shared Google Doc and moved to GitHub once more people needed to edit it.
  3. Pilot with a small, committed group. We ran our first tests with a handful of account executives who we knew would be willing to spend the time on providing us feedback and improving the report over time, helping us detect errors or offer suggestions on how to expand or personalize coverage.
  4. Use feedback to improve your prompt, fold in each correction as an explicit rule. The marketing briefing became useful when the recipients started sharing feedback with us and each correction became an explicit rule for Claude.

Claude automated a manual process that used to take me hours each Sunday, but with this project, my team and I have gained something much better than time: our output is now more personal, more useful, and more measurable. What marketing process can you improve with Claude?

Get started with Claude Code today.

Transform how your organization operates with Claude

Get the developer newsletter

Product updates, how-tos, community spotlights, and more. Delivered monthly to your inbox.

Please provide your email address if you'd like to receive our monthly developer newsletter. You can unsubscribe at any time.