How an Anthropic BDR in Japan runs his day with Claude Managed Agents

How one business development representative clears his inbound queue and drafts bilingual customer emails with Claude Managed Agents and Claude Tag.

  • Product Claude Managed Agents
  • Author Shahboz Ibragimov
  • Date October 16, 2026
  • Reading time 14 min
  • Share

As a business development representative on Anthropic's Japan team, my job is to show Japanese companies how Claude can simplify and automate their workflows, but until earlier this year, most of mine were still manual. I was spending a couple of hours each morning routing and qualifying leads, then writing emails in Japanese or English. In the time I had left, I was updating our CRM, often a day or more behind. Now my agents prepare most of that before my day starts, and I review it.

The first Claude-run workflow I built was pretty scrappy, but it did the job. I'd hand Claude one piece of my work at a time, correct what it got wrong, and save those corrections. Over time, that grew into a handful of agents, each covering a different routine.

Word got around quickly, and teammates started asking for my prompts and skills so they could build their own. All I could send them was a zip file with my skills and a few Markdown files from the knowledge base, which they had to upload to Claude and then answer a round of setup questions before anything worked. My own setup was getting harder to keep track of, too. Each agent was a skill, a scheduled task and a shared folder, and I changed them by asking Claude in whatever chat I had open, so the same skill was being edited from lots of different conversations.

I wanted to define each agent once, in one place, and be able to see every change I'd made to it. So I decided to try Claude Managed Agents (opens in new tab) (beta), our managed agent infrastructure on the Claude Platform.

I was hesitant to try it at first. The docs talk about schedules, tools, and credential vaults, and I'm a sales rep, so I assumed Managed Agents was for developers who can build and maintain the necessary infrastructure. I tried it anyway because my agents already existed, and I only had to move them over.

It turned out I didn't need to be a developer. I described each agent's job in plain language, Claude wrote a few short setup scripts, and I ran them from the terminal on my laptop. (If you're starting from scratch, the Console also has a quickstart with ready-made agent templates.) Since then, there has been no infrastructure for me to look after.

In this post, I'll walk through how I designed and prototyped the fleet, why I moved it to Managed Agents, how Claude Tag picks up anything that falls outside the routine, how it all changed my week, and what I'd tell sellers who want to build their own agents to automate manual, repetitive workflows.

Designing my fleet of agents

I divided up my workflow across several agents and gave every agent one clear job. A single responsibility keeps each one easy to reason about and easy to track, especially when something is off. I also gave every agent a Japanese name, because they mostly work in Japanese. Together they're called the Nakama, "the crew," or more literally, the companions you work with:

  • Furiwake ("sorting") kicks off first: it reads the daily inbound queue and routes each lead to the right rep on the team, balancing the number of leads and the priority of each one and checking who's in that day, so every lead has an owner before any of us start our day. At the end of each run it posts a report to a dedicated Slack channel (every lead in, every lead assigned) so I can track the handoff.
  • Sabaki ("handling") triages the leads that are assigned to me: it qualifies each lead, categorizes it against pre-set criteria, takes the defined next step for that category (draft a reply pointing them to self-serve, craft a customized first email), updates the lead record in Salesforce, and drafts the first-touch email. It sources the draft's contents from the Nakama's shared knowledge base, a memory store (opens in new tab) every agent reads and writes (more on this below).
  • Henji ("reply") scans my inbox hourly for customer emails that need a response and prepares a draft reply in Japanese or English, depending on the thread, drawing on the same knowledge base as Sabaki. I can review, edit, and send the draft.
  • Shoudan ("opportunity") reads recent customer interactions and pushes updates into Salesforce, so opportunity records stay current without manual data entry.
  • Nokori ("what remains") runs at the end of the day: it scans my calendar, reads the attached meeting transcripts, summarizes each meeting, and drafts the follow-ups, again from the same knowledge base.

Each agent runs on a schedule. A sixth agent, the Nakama's coordinator, is the fleet’s operations manager. It updates the agents’ instructions and the shared knowledge base between runs. When I want to change how an agent works, I write what I want in plain language in the Nakama’s Slack channel. Only I can post requests for changes to agents’ instructions and system prompts. The coordinator checks that channel every 15 minutes or so, picks up the request, and makes the update.

A graphic showing the agents and their roles

Prototyping the fleet in Claude

You don't need Managed Agents to start. I prototyped the whole fleet in Claude first, using the following pieces:

  • A skill per agent: the instructions for one job.
  • A scheduled task for each skill, so I don’t need to run it manually.
  • A shared folder on my laptop as the knowledge base every skill writes its learnings back into: the difference between what it drafted and what I sent, plus anything new it dug up along the way.

On Managed Agents, the skill became the agent's system prompt, the scheduled task became a schedule on the agent's deployment (opens in new tab), and the shared folder became a memory store. I still ask for changes in plain language, but now I do it all in one Slack channel, and each change to an agent's instructions is saved as a new version, so each agent keeps a numbered history of its instructions. I'd suggest starting in Claude and moving your agents to Managed Agents once you have more than you can comfortably keep track of.

graphic showing how the agents were deployed on Claude Managed Agents

Running the fleet on Claude Managed Agents

Three things I got on Managed Agents that mattered most for my workflow:

The agents can run in the background

The agents run on their schedule whether my laptop is open or not, even when it's offline. The schedule is part of each agent's deployment. I could schedule skills in Claude too, but each of those schedules was a task set up in my own app. On Managed Agents, I set the cadence and timezone in the Console, next to the deployed agent's instructions and tools, and I have no cron jobs to maintain on the side. If a run goes wrong, I can open it in the Console and see each step the agent took. And while I'm trying out a change to an agent, the scheduled runs keep using the version that’s deployed, so a half-finished edit doesn't end up in tomorrow's run.

The Nakama shares one memory and learns from my edits

Every agent reads and writes the same memory store (opens in new tab), so any agent can use the others’ learnings. The agents compare the drafts they wrote with the emails I sent, and they save each difference as a note on how I'd phrase it. They also keep whatever new information they dig up while researching an answer, from our internal docs and our official websites. I fix a phrasing once in Henji's drafts, and Sabaki and Nokori stop making the same mistake.

Credentials live in a managed vault with scoped permissions

My agents have access to my email and our Salesforce records, but since these are customer conversations and company records, I wanted that access under control. The credentials live in managed vaults (opens in new tab), which protect credentials agents use to log in to outside services, such as OAuth access and refresh tokens, API keys, and personal access tokens. Each agent’s deployment uses only the vaults its job needs, it never sees the credentials, and I can revoke access in one step.

Handing the next steps to Claude Tag

For most of what the Nakama produces, I only need to read a draft in my inbox and send it, or glance at an updated Salesforce record. But some items need a follow-up step, such as figuring out an upgrade path or a purchasing route, or escalating an issue to another team.

For those, the agents don't stop and wait for me. They hand the item to Claude Tag (opens in new tab). Claude Tag is Claude set up as a member of our Slack workspace: anyone in a channel it has joined, a person or one of my agents, can tag @Claude with a request and it picks the request up and works on it in the thread. Once it's configured in your workspace there is nothing new to learn. You tag Claude the way you would a colleague.

In my setup it works like this. An agent posts the action item to the Nakama's Slack channel and tags Claude. Claude reads the thread, checks our rules and the terms that apply, lays out the options, and drafts what's needed. It tags me when a step needs my review or sign-off. When a customer or another team needs to reply first, Claude sets a reminder for itself to check back on a set day. In the thread below, it set a reminder for Tuesday to check whether the customer had replied and whether the deal desk had answered the ticket. When the reminder comes due, Claude checks both and posts where things stand in the same thread. If someone needs a nudge, it drafts the message and tags me to send it.

A screenshot mock of a conversation between a human, Claude, and an agent

Claude also posts a morning brief of product and pricing updates. The Nakama coordinator picks up that brief and writes the necessary changes into the shared knowledge base.

What changed in my week

Now that Claude prepares inbound replies and keeps CRM records current (mostly) without my manual input, my role is to review anything that requires human judgment. A written rulebook defines each agent's lane and items like pricing questions, sensitive accounts, or ambiguous asks route to me. Every email draft from Henji, Sabaki, or Nokori arrives with a short summary at the top of what's going on, so I don't have to trace the whole thread to understand the context: I read the summary, confirm, make revisions, and send.

A screenshot of an email drafted by Claude, for review by the human.

Looking at the weekly log of what the Nakama gets through and counting each task as the time it would have taken me to do manually, the fleet saves me around 60 hours of work. I spend the time that frees up on work that agents can't effectively do (yet): conversations with customers, outbound strategy, cross-functional projects, and helping teammates build their own fleets.

Designing agents to be more efficient

Scheduled agents run every day whether I'm watching or not, so waste can add up, in cost and reliability. Some of the most common mistakes include adding to existing instructions rather than updating them, giving agents more context than they need for their tasks, and running every job on the biggest model at the highest effort level.

Most of what keeps the agents efficient is how I designed the fleet: each agent has one job, so its instructions stay focused on that job; each working agent runs on a schedule, so it wakes up, does its pass, and stops; and the agents share memory, so a correction made once is reused everywhere.

The other big factor is which model each agent runs on. Once an agent's job is well defined, it may not need our most capable model. Furiwake and Shoudan follow a written rulebook, so they run on Sonnet, our smaller model. Sabaki, Nokori and the coordinator run on Opus, our larger model, because their work needs more judgment. The coordinator needs it most, since it edits the other agents' instructions and one bad edit would reach every agent. Henji needs as much judgment as Sabaki, because every customer's email is different, but it also runs more often than any other agent, all through the working day. Running it on Opus every time would be the most expensive option, so I use the advisor strategy (opens in new tab) in Managed Agents: Henji runs on Sonnet, and when it reaches a decision it can't make on its own, it asks Opus for advice. The advisor reads what Henji has done so far and sends back a plan, a correction, or a stop signal, and Henji then finishes the draft for my review. I also set each agent's effort level (how long the model thinks before it answers) separately from its model, and I raise it only where the reasoning is hard, as with Henji's replies.

A graphic showing which models the different agents use for their jobs

What I learned

Three things I'd pass on to anyone building their own fleet.

  1. You don't need a detailed prompt every time. Describe the job once, let Claude draft, fix the draft, and let it keep the fix.
  2. The knowledge base matters more than the prompt. Every correction and past interaction is saved where all the agents can read it and write to it, so Claude takes its context from there instead of from a longer prompt. It took a few hundred cheap rounds of drafting, fixing, and saving to get the drafts to sound like me.
  3. Give Claude more room, sooner. At first I kept doing the tasks that I assumed needed me: updating the knowledge base, or editing each agent's instructions by hand. Both worked fine once I let go of them. The agents now write what they learn into the knowledge base themselves, and the coordinator updates the other agents' instructions when I ask in plain English. I had been too cautious with work I could trust the agents to do.

Get started with Claude Managed Agents (opens in new tab)

Transform how your organization operates with Claude

Get the developer newsletter

Product updates, how-tos, community spotlights, and more. Delivered monthly to your inbox.

Please provide your email address if you'd like to receive our monthly developer newsletter. You can unsubscribe at any time.