How an Anthropic sales leader uses Claude Cowork to run a 4,000-account book

Travis Bryant, Head of US Mid-Market GTM at Anthropic, shares how he uses Claude Cowork to prepare customer briefs and weekly forecasts, and to run an overnight territory scoring that used to take cross-functional teams hundreds of hours.

Travis walks through how he uses Claude Cowork to prepare customer briefs, pull weekly forecasts, and score 4,000 accounts overnight.

In sales leadership, the job is to make judgment calls: where to invest the team's hours, and what to tell leadership about how the quarter is shaping up. The work surrounding those decisions, like assembling data from four systems and re-baselining numbers every time numbers refresh, used to eat most of my week. Claude Cowork has shifted that balance: it handles the data assembly and reformatting, so I can dedicate more time to customer conversations and strategic decisions.

I run US mid-market go-to-market at Anthropic, which means I'm responsible for 4,000 accounts split between mid-market tech and industries. Mid-market includes tech companies that aren't startups anymore, but aren't large enterprises yet either. Industries cover everything else, from financial services and healthcare to retail and manufacturing.

My work spans three cadences: daily customer call prep, the weekly forecast rollup to Anthropic's sales leadership, and quarterly territory and prospect-list work across the full 4,000-account book. Each is a lot of work on its own and doing all three well used to be impossible.

I tried Claude Code, but never got comfortable with working with the terminal. Claude Cowork wraps the same engine in an interface I can work in. That was when it clicked: I finally had a way to hand off the work and trust it would get done.

What I run in Claude Cowork every day, week, and quarter

Most of the time I save with Claude Cowork falls into about 90 minutes of small daily wins, or micro-optimizations, that it runs for me.

Each morning, a scheduled task runs a skill that scans my Google Calendar and books a conference room for any external meeting that's missing one. A second skill runs customer call prep before each meeting, pulling spend from BigQuery and pipeline status from Salesforce into a brief that's waiting for me when I open my laptop. The scheduler was the bigger unlock than the skill itself. Once prep stops being a slash command I have to remember and starts running on its own, I stop forgetting it.

The Friday forecast is the next tier up and it saves me about three hours per week. A scheduled skill pulls opportunity records and submitted commits from Salesforce's Forecast tab, token spend from BigQuery, and notes from a handful of internal documents. It assembles a single-page web report in the exact format Anthropic's sales leadership wants to read: top-line metrics, top deals, movers and decliners, and the forecast snapshot rolled up from each first-line manager. The skill deploys the page to an internally shared link before Monday's forecast call. My Monday job is to add commentary: Claude builds the what; I do the why.

The biggest project I've run through Claude Cowork was account propensity scoring for the whole mid-market segment. Every fiscal year, every account in the book needs a score that helps the assigned AE prioritize the territory. In previous companies and roles, work like this ran for hundreds of hours across RevOps, FP&A, and marketing. I did it in one night.

I started by defining two five-dimension scoring rubrics with Claude: one for tech accounts and one for industries. The dimensions for tech were agent opportunity, internal transformation, AI commitment, white space against existing spend, and industry fit. Industries used a different rubric, with dimensions like knowledge-worker density (which can be very high at law firms, for example, and lower in manufacturing because so many employees are on the shop floor), and public AI commitments measured by mentions on the company's open jobs page.

Once the rubric was set, I pointed Claude Cowork at the 4,000-account list. Claude Cowork ran overnight, scoring each account one by one with deep web research, Salesforce data, and BigQuery data, producing a numerical score and a written rationale for every dimension. Then I asked Claude Cowork to build an interactive dashboard from the results. Each AE clicks into their territory's pie slice and sees their accounts ranked by score, with the rationale generated for each dimension. Hovering over an account surfaces potential use cases and comparable case studies for prospecting. The dashboard turned the scores from a data exercise into a working sales tool.

Territory scoring dashboard, shown here with demo data.

None of the prompts were technical. The pattern was: tell Claude what dimensions to score on, run a test territory, check the output, adjust the weights ("I think D4 is probably weighted a little heavy; bring it down a bit"), run the next territory.

Why Claude Cowork works for me

What made Claude Cowork stick for me is the interface. Prompts read like English sentences, outputs land in formats I already work in (docs, web pages, and Salesforce updates), and the human-in-the-loop pattern is built in so Claude proposes and I approve before anything ships.

Sales is full of people who got into the job for the customer conversations. Claude Cowork can give them back the hours to do just that.

Where sales teams should start

Two patterns from my own week are worth taking back to a sales team.

The first is to put prep on a schedule. Scheduled tasks run themselves; I don’t have to remember to do any of the small daily tasks that end up taking a fair bit of time collectively. Encoding the team's required format into the skill matters too: my forecast lands in the exact layout my leadership reads, so my Monday time goes to commentary instead of formatting. If you want a starting point for your setup, Anthropic's Sales plugin ships with baseline skills, including the call prep one. Those are meant to be customized to match how your team actually works.

The second is to run big strategic projects as overnight Claude Cowork routines. The 4,000-account scoring run is the showcase example, but the same shape works for TAM sizing, account research, comp benchmarking, anything historically deferred because no team had the hours for it. You can refine the prompt the next morning, if needed.

Before Claude Cowork, data assembly, report formatting, and the rebaseline when a number changes used to fill my week. Now, I have the hours back to dedicate to the strategic and customer-relationship work that pushes the needle.

Learn more about how sales teams use Claude Cowork and get started today.

Transform how your organization operates with Claude

Get the developer newsletter

Product updates, how-tos, community spotlights, and more. Delivered monthly to your inbox.

Please provide your email address if you'd like to receive our monthly developer newsletter. You can unsubscribe at any time.

How an Anthropic sales leader uses Claude Cowork to run a 4,000-account book | Claude by Anthropic