How Anthropic employees use Claude Tag

Producing customer-ready collateral, compiling weekly issue reports, and running legal review, all where the work already happens.

  • ProductClaude Tag
  • AuthorAleksandra Todorova
  • DateAugust 28, 2026
  • Reading time11 min
  • Share

Claude Tag brings Claude into chat tools like Slack, where you can tag @Claude in a thread the way you would a colleague and it picks up the context of the conversation, completes the task, and posts the answer or results back in the thread. It can also follow conversations and draw on available context, its memory, and standing instructions it’s been given to decide when to participate in the chat. Over the past several months, teams at Anthropic have been using Claude Tag to self-serve data analysis in shared channels, work through support tickets, or help find the root cause of tricky bugs.

We’ve assembled more than a dozen use case examples for Claude Tag inspired by our work at Anthropic, along with specific prompts and setup instructions. In this post, we highlight three ways Anthropic employees are making their workflows and processes more efficient with Claude Tag, with the prompts they used, so you can borrow or adapt the ones that best fit your work.

Turning a Slack thread into a polished document

During a recent feature launch, a sales rep asked for non-technical collateral that explains how the feature works to customers and prospects; Hema Thanki, on the product marketing team, turned the Slack thread that followed into a review-ready document in 45 minutes.

That Slack thread ran to more than 15 messages, with multiple people chiming in with suggestions or additional asks, and a touch of tension around what was actually needed and whether the existing technical material was enough. Rather than attempting to clarify ambiguity, Hema tagged Claude in the thread:

‍@Claude, go through this Slack thread and come up with a one pager that [the requester] is asking for.

‍

Asking Claude to generate marketing collateral based on a Slack thread. This image has been generated to illustrate a use case and does not contain real information.

Claude generated a two-page draft in about two minutes, covering what the feature does in plain terms, the business case for it, what implementation involves, and an appendix with more detailed information.

Next, Hema asked Claude to verify its responses:

‍@Claude, is everything in this doc factual and correct?

Claude sorted the document's claims into ones verified against public documentation and those that were its own framing, which it flagged for product-lead sign-off. Hema supplied two official resources with relevant information, and Claude rewrote one section to match the approved wording in those resources.

Follow-up instructions for Claude also happen in Slack. This image has been generated to illustrate a use case and does not contain real information.

At that point, Hema noticed the truncated thread had skewed the framing, so she pasted in the fuller context. She went back and forth with Claude for a total of four versions. About 45 minutes after the first ask, she shared the document with the feature's product lead for review. Rather than spend hours researching and drafting the document, Hema’s time went to challenging accuracy, supplying sources, and deciding what information to include, all tasks that required human judgment and made the customer asset even stronger.

Beyond generating briefs from Slack threads, Hema also uses Claude Tag across her day to day work. She keeps a private Slack channel with Claude where she makes requests in separate threads, @-mentioning Claude the way she'd tag a colleague. In that channel, Claude reads whatever she pastes or attaches, searches the Slack workspace and public documentation, and works in the background, posting a progress checklist it updates as it goes. Claude’s access is deliberately scoped: it only works from the channels and documents it has been granted access to, and will let her know when it does not have the access to these resources.

Consolidating and following up on requests scattered throughout Slack channels

When a new feature launches, sales reps typically keep track and communicate it to customers they support who have requested that feature. Those requests are communicated via Slack or in a product feedback hub, and can be scattered across months’ worth of history. Steph Soderborg, on the product strategy and operations team, was able to consolidate all asks related to an upcoming feature and directly notify each rep who had asked for it on behalf of a customer, in about 26 minutes.

To start, Steph messaged Claude with the search targets, a one-sentence definition of a match, and a pasted example of the output she wanted, a seven-entry list from a previous launch:

‍@Claude We are about to GA [a new feature]. Can you search Slack ... find me anyone who has asked for this functionality for their customer ... include their Slack handle and team, the account that asked for this, and link the ask from Slack.

‍

Claude ran about 20 search variants across several channels and the wider workspace. The product-feedback hub blocked its direct access, so it surfaced hub items through Slack cross-references instead, and it folded in a first-pass list another internal assistant had posted, deduplicating the two. The consolidated list came back in about 26 minutes and included roughly 24 accounts, with one line per requester containing their Slack handle, team, account, and a link to the original ask.

Asking Claude to generate a list of everyone who has asked for a specific feature in Slack. This image has been generated to illustrate a use case and does not contain real information.

Steph then put Claude on a bigger consolidation job that she wouldn’t have had the bandwidth to do on her own: she wanted a picture of every product problem enterprise customers had reported in the previous week, including what was broken, what was already fixed, and which, if any, reports pointed at the same underlying issue. She told Claude to read all Slack channels covering incident, escalation, support, and product-feedback, and roughly 50 minutes later Claude posted a write-up, organized by product area, that included 23 issues that were still open and 14 resolved ones, condensed from about 120 raw findings. Each issue included a summary and a link to the source thread. Steph then asked Claude to check its work, and it surfaced 15 more issues.

Steph estimates that combing through, analyzing, and synthesizing this much information would have taken her at least a week of full-time work, or would never have gotten done. Instead, with Claude Tag, she took a few minutes to shape up her ask, and Claude worked in the background.

Steph also works with Claude in a private channel, sending full instructions up front that include where to search, what counts as a match, and usually an example of the output format. Claude searches the workspace, reads the channels it has been invited to, and posts progress updates as it works. When the feedback hub blocks access, Claude attempts to gather related or relevant information via accessible docs and channels, or even asks for access to these channels.

Anthropic’s legal team reviews each blog, landing page, email, or any other collateral before it’s publicly released. In the days leading up to a product launch, the marketing team can queue up dozens of different assets for review, on a tight deadline. That’s on top of all other marketing collateral flowing through the review queue, ranging from one-paragraph social copy to 2,500-word blog drafts, planning documents with a dozen-plus tabs, and email series with multiple variants across multiple touchpoints. Molly Villagra, a product counsel on the legal team, created a dedicated Slack channel where Claude Tag examines every marketing asset first, compressing marketing legal review turnaround time from a day (or longer) to 30 minutes per asset.

To request legal review, marketers post a document link in the Slack channel, where Molly, who has no engineering background, has set up specific rules and instructions for Claude. Not only can Claude spot issues for legal (like unsubstantiated marketing claims), but it can also help check factual statements in the marketing content because it has access to the company Slack, an internal knowledge index, and the public web. If there are flags, Claude lists those with specific instructions on how to address them and works directly with the requester to do so. For remaining issues that need legal sign-off, Claude tags the appropriate product counsel, who can quickly review the flagged statements.

Marketers request legal review by posting a link to the document in a dedicated Slack channel. This image has been generated to illustrate a use case and does not contain real information.

In a recent newsletter review, for example, Claude flagged three key items, then just minutes later, unprompted, resolved one of them after finding the information it needed in internal documents. Molly asked it to make this the default by tagging @Claude in the marketing legal review channel:

‍Your three bullets are good callouts, but they can all be verified by you. Will you try to verify these things in real time when you flag them in the future?

At Molly’s request, Claude Tag added this new instruction to its set of instructions to follow in all future reviews, allowing it to improve with channel feedback in real time.

This feedback loop inspired Molly to create a new routine, instructing Claude to review the week’s counsel feedback each Friday and propose an update to the shared instructions for her approval.

Each of the workflows we’ve shared above is saving Anthropic employees hours or days of work, and enables projects that simply wouldn’t have happened before. What workflows or projects would your team hand over to Claude first?

Claude Tag, currently in public beta, is available on Team and Enterprise plans, on Anthropic’s first-party service. Set it up for your workspace at claude.ai/admin-settings/claude-tag or learn more at claude.com/docs/claude-tag.

Turnaround times in this post reflect individual employees' experiences with specific tasks; results vary with the task, the tools connected, and how Claude Tag is set up.

All images have been generated to illustrate use cases and do not contain real names or information.

Transform how your organization operates with Claude

Get the developer newsletter

Product updates, how-tos, community spotlights, and more. Delivered monthly to your inbox.

Please provide your email address if you'd like to receive our monthly developer newsletter. You can unsubscribe at any time.