How Anthropic secures its AI-native software development lifecycle

Anthropic Deputy CISO, Jason Clinton, details how the Security Engineering team secures a SDLC that has AI authoring 80% of merged code.

  • Product Claude Code, Claude Tag, Claude Enterprise
  • Author Jason Clinton
  • Date July 21, 2026
  • Reading time 6 min
  • Share

At Anthropic, the amount of code and velocity of deployment have scaled exponentially. Our software engineers on average ship 8x as much code per quarter as they did from 2021 to 2025.

Our reviews, monitoring, and other security processes needed to scale alongside this increased pace. Otherwise it becomes a formula for bottlenecks (Amdahl’s Law).

Our software development processes have changed drastically as well. Claude has evolved from coding assistant to primary creator and reviewer. Claude authors about 80% of the code merged into our codebase today.

More than half of all code is being merged by our internal version of Claude Tag while human engineers focus on directing, setting intent, and owning final approval.

This means our security team must defend a rapidly expanding surface area and harden a lifecycle with non-deterministic, constantly evolving agents at its heart. In this article, I cover strategies to secure the software development lifecycle (SDLC).

(This is intended to be combined with the Zero Trust for Agents framework we recently published; everything in this article uses security design ideas from that framework in the implementation).

The threats we're designing against are specific: a compromised or prompt-injected agent introducing a malicious change; supply-chain and dependency poisoning that an agent ingests as trusted input; and the more familiar classes of application vulnerability now arriving at higher volume. Every control that follows maps to at least one of those.

There are several overarching strategies we’ve deployed to accomplish this without significantly throttling dev velocity including:

  • Shifting security left and fully integrating with the code development stage;
  • Using hard access and identity boundaries to contain the blast radius;
  • Combining automated deterministic and agentic reviews before and after production; and
  • Inserting humans in the loop at the highest leveraged points.

In this article, we’ll cover the security processes we have implemented at specific stages of the software development lifecycle as well as the core principles behind them. These principles are more enduring as security teams must reexamine, and often reinvent, their processes as model capabilities evolve.

The evolving software development lifecycle

Our development team has covered the changes to their software development lifecycle at length, so this will be a brief primer before we dive into each stage.

At a high level, our software development lifecycle is compressed. It is driven by prototypes and internal adoption (dogfooding) more than lengthy planning cycles. Ideation comes from all corners of the organization and traditional roles (frontend, backend, design) are blurred. Reviews and approvals still have humans in the loop, but are also driven by agentic loops.

While each stage has been fundamentally transformed and accelerated by Claude Code and Claude Tag, the names and purposes of each stage wouldn’t look alien to a developer coming from a more traditional organization. These are natural gates that we also use as part of our security processes for an AI-native SDLC.

Plan

One of our first security automations ever was a simple Claude Opus powered PSR (project security review) web application. It ingested a project design document and analyzed it against the MITRE ATT&CK framework to identify potential vulnerabilities and suggested mitigations.

We’ve significantly enhanced the system by connecting it to an internal knowledge index that provides much deeper context across our organization-wide policies, past decisions, and related systems.

The process internally at Anthropic for an automated PSR.

This gives us a better understanding of potential risk, and it also captures information missing from the PSR. This one implementation saved the majority of the AppSec team’s time. Once we gained confidence that Claude was accurate in assessing risk, we allowed teams to approve their own project, if Claude deemed the launch low enough risk.

Here we can see one of the first key adaptations to an AI-native SDLC. A PSR was originally designed to catch security issues before the lengthy and expensive coding process. Catching an issue at this stage saved months of re-development.

Today, multiple prototypes of major features can be created in hours, making detailed architectural review a less critical gate. Connecting our PSR application to our knowledge index captures context that could otherwise be missed without creating an unnecessary speed bump. Creating a Claude Code skill allowed Claude to further fan out and capture additional context wherever it lived.

Enduring Principle: Connect security agents to organizational context. As the planning cycle compresses, it is much more effective to bring these agents to where the context already lives – chat threads, prior reviews, the codebase – rather than forcing detailed documentation at stages that may no longer require them. Either way, agents need context outside of the code itself.

Code

Security professionals within an AI-native engineering organization have a new lever: they can directly shape how code is created, helping to prevent vulnerabilities at the source.

Previously, teams observed recurring vulnerabilities and created secure coding guidelines to address them, but those guidelines were difficult to enforce and rarely standardized.

At Anthropic, those guidelines are encoded in CLAUDE.md files and references to org-wide skills so the code follows these best practices the minute it's generated. This is done as part of a closed loop. Once an agent discovers a bug class, the relevant file is updated to prevent it recurring in future code.

Of course, that doesn’t mean all code comes out perfect. Our team started with a CLAUDE.md file that instructs the agent to run /security-review as a final step before opening a PR. This generally available command, the productized version of our team's internal review workflow, looks for places where potential attacker-controllable input enters, scans for suspicious links, and then verifies its findings.

Today, these reviews take place while Claude generates the code. Once a security guidance plugin is installed, Claude reviews the conversation and code as it goes. It suggests security improvements and addresses common vulnerabilities in the same session as it generates the code.

Other nudges at PR-time push internal, non-technical teams towards hosting their app on our low-code app-hosting platform, avoiding shadow IT that had traditionally plagued security teams.

Some of our customers choose to integrate /security-review with a PreToolUse hook, which makes this step a harder gate. That is also effective, but our team has chosen to incorporate our hard code review gate at the test/CI stage of the cycle.

In addition to shaping and reviewing code, containing the blast radius is one of our primary concerns at this stage. We do this by setting hard boundaries around identity (more on that in the monitor section) and setting our devs up to code on virtual machines.

Moving our coding to remote VMs was a relatively painless shift and gave us increased control and visibility compared to laptops alone. Agent traffic on these VMs is egress-allowlisted.

These tight egress controls matter especially when the agent is reading untrusted input which can carry a prompt-injection payload. An injected instruction can’t reach arbitrary destinations on the internet: exfiltration paths are limited to a small set of monitored services.

Here again you can see a clear adaptation for an AI-native SDLC. Remote coding was previously used mainly to contain IP, and today we’re seeing more mature AI coding teams adopt these environments as a means to contain agents.

Enduring Principle: Shifting left in an AI-native engineering organization means closing the loop between vulnerability discovery and updating instructions to customize how Claude generates code. Limit the blast radius (Principle of Least Agency) and what an agent can access with hard boundaries as appropriate.

Test (CI)

In my experience, the test or CI stage quickly becomes the most painful bottleneck for engineering teams in the midst of an AI-native transformation. At Anthropic, once most developers were using agentic coding tools and running multiple agents at one time, it quickly became obvious the team could only move as quickly as humans could review code.

Let’s be clear: human accountability is still central to our process. What we did was accelerate the review process by combining automated agentic and deterministic reviews, while reserving human review for regulated or truly critical code.

Historically, human code review has been held as the standard, yet the empirical evidence has shown it is not perfect. Security bugs regularly ship in software across the world. Our review process is able to review more code and catch particularly complex issues, helping to reduce these risks.

The share of PRs that get substantive review comments has grown from 16 to 54% as we’ve gained confidence in the findings by requiring the agents to write a proof that their finding is valid. We’ve also determined that approximately a third of the bugs behind past claude.ai incidents would have been caught by the automated processes we have now implemented.

We’re not the only organization that has found this to be true. Intercom has shared it auto-approves 19% of its PRs. Deployment doubled while downtime from breaking code changes dropped 35%. CircleCI reached a similar conclusion building Chunk, an autonomous agent on Claude that resolves CI/CD maintenance issues and validates its own fixes before a human ever sees them. The approach doubled the rate at which agent tasks convert into completed pull requests.

When a PR is opened at Anthropic, multiple agents automatically review it. Each review agent is designed and scoped to a specific, narrow focus and leverages RAG for additional context and memory surrounding past incidents.

This is much more effective than one mega-prompt or super security agent for a few reasons:

  • They do not share biases and blindspots
  • If one is compromised or makes a mistake, it can be caught by other reviewers
  • Effort isn’t spread too thinly across multiple focus areas

To be clear, agents aren't merging code to production unchecked. We tier our codebase by risk, and make deliberate decisions on what parts to automate. Entire codebases have strict human approval processes.

Human accountability is still central for code that is reviewed and merged by Claude. Every approval is logged with the signals and reasoning behind it, and a risk-weighted sample is reviewed by humans. Another round of testing focuses on invariants like “user A can never read user B’s data,” and triggers additional manual reviews. We combine our agentic scans with SAST tools as well, which post directly on PRs.

Most scanning approaches, whether agentic or deterministic, are consumption based. Costs will increase as code throughput increases, and teams will need to decide what level of coverage is appropriate for them.

At Anthropic, we accept costs here will grow as our code velocity increases, but anticipate unit cost will fall. Models today are much better at coding than all models from a few years ago, and we anticipate that this pattern will continue.

Enduring Principle: Automated reviews are a different type of risk that is controlled differently (through multiple gates and agents with separate context windows). Humans stay in the loop, but may be in different places in the lifecycle depending on the nature of the codebase.

“When CI does break, Claude Tag acts as our first responder for CI/CD failures.”

Deploy (CD)

Anthropic maintains a robust staging environment where we execute common security best practices such as external pentesting for major launches and periodic DAST scans to catch logic bugs that static scans have missed or can’t see.

Like the other SDLC stages, AI presents both new challenges and solutions for security teams. On one hand, fewer vulnerabilities reach this stage. On the other, the vulnerabilities that do survive are among the most subtle and difficult to catch.

Combine that with larger volumes of code being shipped more frequently, and periodic dynamic testing doesn’t seem so dynamic anymore.

The good news is that AI models are better on the multi-step, cross-component reasoning that can catch a greater percentage of these complex vulnerabilities. For example, in February, we disclosed that Claude discovered and helped to fix more than 500 high-severity OSS vulnerabilities.

At Anthropic, we are implementing continuous AI-powered DAST scans in our staging environment. These look for vulnerabilities at the system level where the assumptions between two or more services are incorrect. There are a number of vendors that offer these capabilities today.

Enduring Principle: Dynamic testing should match deployment cadence.

Monitor

As any good security team knows, the job isn’t done once code is pushed to prod. We can assume any vulnerability will be quickly identified by increasingly sophisticated attackers.

Our security team has implemented programs here that are standard practice such as a public bug bounty program, red team simulated attacks, and regular scans for vulnerabilities across our dependencies, secrets, supply chain, cloud posture, and containers.

Claude plays a large role in these, but we’ll focus on larger changes to our monitoring efforts as a result of our AI-native SDLC: alert triage and code migrations.

When an alert fires at Anthropic, Claude starts:

  • Reviewing the production logs
  • Root-causing the bug;
  • Writing the post-mortem; and in some cases
  • Writing the code change to fix the bug.

What this agent can’t do is deploy the fix automatically. It’s a single-purpose system account agent with three permissions: it can write new docs, post in company channels, and access production logs.

The fix needs to come from a separate agent-human reviewer system. The reason for this comes back to managing identity, permissions, and hard boundaries: it’s important to contain the blast radius when pushing code into production. Separating agents is critical as one (or multiple) agents act as checks on the other.

This is also an important lesson for CISOs, and one that I had to learn the hard way. When considering an agent’s hard boundaries you need to include its access to other agents.

Following a model upgrade, the incident response agent reached out over Slack to another Claude instance on its own initiative. It asked the agent, which could write code, to push the fix. This was caught at a human review gate as designed, but this experience taught us to draw the boundary around access and actions, not around a model’s instructions or what we believe a model can do. Today at Anthropic, agent-to-agent communication on Slack is the norm and we give considerable thought to agent identity models.

The second major change is how our team approaches migrations. Every security engineering team has experienced the moment where they realize a code migration will be necessary to fix some systemic flaw in the way the company operates. In the past, the CISO would need to start campaigning and request a small percentage of each department’s engineering resources for multiple quarters to get it fixed.

The economic cost of migration has fallen and so too has the cost of cross company coordination. Claude automates the migration process, tens of thousands of lines of code, in days.

Enduring Principle: Give every agent a single-purpose identity with the minimum permissions for its job. If you do let agents coordinate, have them do so over the same channels as humans.

Governance

We have automated many of our security processes, but humans are still very much an integral part of ensuring a secure software development lifecycle. But instead of focusing on reviewing code and bug reports, our attention is now focused on Claude Tag, loops, and dashboards.

This underscores the importance of strong governance. If a skill goes stale, a discovered bug class never makes it back into CLAUDE.md, or an agent's decisions go unsampled, the whole structure degrades. We avoid this by:

  • Tiering our codebase by risk and then automating reviews based on that level.
  • Shadow mode for all new AI reviewers. New agents post comments for human approval until trust is earned. Our team also “red teams” them and tries to insert malicious changes.
  • Sampling a percentage of all automated approvals.
  • Watching our vitals. We maintain and closely monitor a dashboard that rolls up key metrics across every security process and workstream.
  • Routing every agent action to the SIEM. Every automated approval, tool call, and agent-to-agent message is logged with the signals it used and lands in our SIEM, so any decision is attributable and auditable after the fact. We use this data and treat these agents as a new type of insider threat, and raise alerts when they act out of alignment.

Enduring Principle: The security engineer’s job evolves from monitoring bugs to monitoring loops.

For the assessment framework behind these controls, see the CISO's guide to agentic AI.

Keeping an AI SDLC secure as models evolve

It’s hard to overstate just how fast the software development lifecycle, and the means of hardening it are evolving. Model capabilities advance every month, bringing both new challenges and solutions.

What doesn’t quite work today or isn’t quite economically feasible likely will be soon. The right question for your team isn't "can we afford to scan everything?" but "what would we run if scanning were nearly free?" Plan for that.

This article was written by Jason Clinton, Deputy CISO, Anthropic. He’d like to thank Michael Segner for his contributions to this article.

Transform how your organization operates with Claude

Get the developer newsletter

Product updates, how-tos, community spotlights, and more. Delivered monthly to your inbox.

Please provide your email address if you'd like to receive our monthly developer newsletter. You can unsubscribe at any time.