How Anthropic teams use Claude Code

Teams across Anthropic use Claude Code for everything from debugging production issues and navigating unfamiliar codebases to building custom automation tools. Here's how.

  • ProductClaude Code
  • DateJuly 24, 2025
  • Reading time9 min
  • Share

Agentic coding tools like Claude Code help developers accelerate workflows, automate repetitive tasks, and tackle complex programming projects. As the field evolves, we're learning about new applications everyday from users, including our own employees.

To learn more, we sat down with employees across Anthropic to understand how they use Claude Code at work.

While many of their use cases were predictable—debugging, navigating codebases, managing workflows—others surprised us. Lawyers built phone tree systems. Marketers generated hundreds of ad variations in seconds. Data scientists created complex visualizations without knowing JavaScript.

The pattern became clear: agentic coding isn't just accelerating traditional development. It's dissolving the boundary between technical and non-technical work, turning anyone who can describe a problem into someone who can build a solution.

Here’s what we learned.

Codebase navigation and understanding

Teams across the company use Claude Code to help new hires and even long-time employees get up to speed on our codebases.

New data scientists on our Infrastructure team feed Claude Code their entire codebase to get productive quickly. Claude reads the codebase’s CLAUDE.md files, identifies relevant ones, explains data pipeline dependencies, and shows which upstream sources feed into dashboards, replacing traditional data catalog tools.

Our Product Engineering team refers to Claude Code as their "first stop" for any programming task. They ask it to identify which files to examine for bug fixes, features, or analysis, eliminating the time-consuming process of manually gathering context before building new features.

Testing and code review

Agentic coding tools are particularly popular for their ability to automate two critical but tedious programming tasks: writing unit tests and reviewing code.

The Product Design team uses Claude Code to write comprehensive tests for new features. They've automated Pull Request comments through GitHub Actions, with Claude handling formatting issues and test case refactoring automatically.

The Security Engineering team transformed their workflow from "design doc → janky code → refactor → give up on tests" to asking Claude for pseudocode, guiding it through test-driven development, and checking in periodically. This results in more reliable, testable code.

Agentic coding can also be used to translate tests into other programming languages. For instance, when the Inference team needs to test functionality in unfamiliar languages like Rust, they explain what they want to test and Claude writes the logic in the native language of the codebase.

Debugging and troubleshooting

Production issues demand quick resolution, but trying to reason about unfamiliar code under pressure often leads to delays. For many teams at the company, Claude Code accelerates diagnosis and fixes by analyzing stack traces, documentation, and system behavior in real-time.

During incidents, the Security Engineering team feeds Claude Code stack traces and documentation to trace control flow through the codebase. Problems that typically take 10-15 minutes of manual scanning now resolve 3x as quickly.

With Claude Code, the Product Engineering team gained confidence to tackle bugs in unfamiliar codebases. They ask Claude: "Can you fix this bug? This is the behavior I'm seeing" and review the proposed solution without needing to rely on other engineering teams for assistance.

In one instance, when Kubernetes clusters stopped scheduling pods, the Data Infrastructure team used Claude Code to diagnose the issue. They fed it dashboard screenshots, and Claude guided them menu-by-menu through Google Cloud's UI until they found pod IP address exhaustion. Claude then provided the exact commands to create a new IP pool and add it to the cluster, saving them 20 minutes of valuable time during a system outage.

Prototyping and feature development

Building new features traditionally requires deep technical knowledge and significant time investment. Claude Code enables rapid prototyping and even full application development, letting teams validate ideas quickly regardless of their programming expertise.

Members of the Product Design team would feed Figma design files to Claude Code and then set up autonomous loops where Claude Code writes the code for the new feature, runs tests, and iterates continuously. They give Claude abstract problems, let it work autonomously, then review solutions before final refinements. In one case, they had Claude build Vim key bindings for itself with minimal human review.

With Claude Code, the Product Design team discovered an unexpected use: mapping out error states, logic flows, and system statuses to identify edge cases during design rather than discovering them in development. This fundamentally improves their initial design quality and saves them hours of debugging later on.

Despite not being fluent in TypeScript, data scientists use Claude Code to build entire React applications for visualizing RL model performance. After one-shot prompting in a sandbox environment, the tool writes entire TypeScript visualizations from scratch without understanding the code themselves. Given the simplicity of the task, if the first prompt isn’t sufficient, they’ll make slight tweaks and try again.

Documentation and knowledge management

Technical documentation often sits scattered across wikis, code comments, and team members' heads. Claude Code consolidates this knowledge via MCP and CLAUDE.md files into accessible formats, making expertise available to everyone who needs it.

Inference team members without ML backgrounds depend on Claude to explain model-specific functions. What normally requires an hour of Google searching now takes 10-20 minutes—an 80% reduction in research time.

The Security Engineering team has Claude ingest multiple documentation sources to create markdown runbooks and troubleshooting guides. These condensed documents become context for debugging real production issues, which is often more efficient than searching through full knowledge bases.

Automation and workflow optimization

Agentic coding tools help teams build custom automation that would traditionally require dedicated developer resources or expensive software.

The Growth Marketing team built an agentic workflow that processes CSV files with hundreds of ads, identifies underperformers, and generates new variations within strict character limits. Using two specialized sub-agents, the system generates hundreds of new ads in minutes instead of hours.

They also developed a Figma plugin that identifies frames and programmatically generates up to 100 ad variations by swapping headlines and descriptions, reducing hours of copy-pasting to half a second per batch of ads.

In a particularly unique use case, the Legal team created prototype "phone tree" systems to help team members connect with the right lawyer at Anthropic, demonstrating how departments can build custom tools without traditional development resources.

Unlocking new possibilities with Claude Code

These stories reveal a pattern: Claude Code works best when you focus on the human workflows that it can augment. The most successful teams treat Claude Code as a thought partner rather than a code generator.

They explore possibilities, prototype rapidly, and share discoveries across technical and non-technical users. This collaborative approach between humans and AI creates opportunities we're only beginning to understand.

Transform how your organization operates with Claude

Get the developer newsletter

Product updates, how-tos, community spotlights, and more. Delivered monthly to your inbox.

Please provide your email address if you'd like to receive our monthly developer newsletter. You can unsubscribe at any time.