How Anthropic's cybersecurity team built a threat detection platform with Claude Code

Jackie Bow, technical lead for Anthropic's Detection Platform Engineering team, shares how her team uses Claude Code to build tools that automate alert triage, accelerate investigations, and transform how security analysts work.

For her entire career, Jackie Bow imagined tools that could tap into the context that actually matters—not just logs and alerts, but the Slack conversations, internal docs, and institutional knowledge that tell you whether something is a real threat or just noise—without needing humans to take the load of combing through the data manually.

When she joined Anthropic, she finally got the chance to build them—with Claude as her collaborator. Jackie leads Anthropic's Detection Platform Engineering team, which focuses on defensive cybersecurity: detecting threats and responding to potential breaches rather than probing for vulnerabilities. The work involves monitoring systems for suspicious activity, triaging security alerts, and investigating anomalies before they become incidents.

For a company building increasingly capable AI models, this work is foundational. Anthropic's Responsible Scaling Policy ties product releases directly to security commitments, meaning Bow's team helps determine what the company can safely ship.

"I feel like it's the golden age of the security engineer," says Bow, who serves as Technical Lead for Anthropic's Detection Platform Engineering team. "I can finally build the tools I always wished I had."

The problem: Drowning in data and alerts

Security leaders know the pattern all too well.

An alert fires. An analyst opens their terminal and begins the familiar ritual of jumping between five or six different tools, each requiring its own query language and mental model. They must maintain expertise across multiple platforms while constantly context-switching between different interfaces and query syntaxes.

Each investigation becomes an exercise in data archaeology, piecing together fragments scattered across disconnected systems. For most teams, simple investigations consume hours, and complex ones can stretch across days.

"There's only so many alerts a human can look at in a day before they start to drop off in how detailed they're going into it," Jackie explains.

Her team decided to do something about it. They asked themselves: what's draining our energy? What feels repetitive? What prevents us from doing impactful work?

The answers were clear. Alert triage could eat up hours before analysts could determine if threats were real. Manual correlation across disconnected systems slowed everything down. And the constant context-switching between query languages and interfaces created cognitive overhead that compounded throughout the day.

As the company grows, so does the attack surface, and so do the demands on the security team.

"We can't scale to meet the needs of Anthropic without augmenting with something like Claude," Jackie says.

The solution: Claude Looks Up Evidence (CLUE)

Over several months, Bow's team built CLUE, a detection and response platform that reimagines how security teams investigate threats. Rather than adding another dashboard to the stack, CLUE provides a natural language interface powered by Claude that connects directly to Anthropic's internal systems via tool use.

Building CLUE with Claude Code collapsed the traditional software development timeline exponentially, freeing them up to build this system in addition to tackling their day-to-day work. Bow's team had a proof of concept running in a day. Design documentation, development steps, and implementation finished within a week.

"So much of what we built was us talking to Claude Code," Jackie recalls. "It was both a design partner and collaborator."

The moment that shifted her perception came when she asked Claude Code to add a button to the CLUE interface. She expected the familiar slog of JavaScript frameworks and CSS debugging. Claude Code implemented the feature immediately, and did it better than she would have.

"That was when I realized I'm not bound by my own technical limitations anymore. I can build whatever I can think of," she says.

CLUE Triage

When alerts flow in, CLUE Triage performs the first-pass triage before a human analyst ever sees them. Claude uses tools to enrich each alert with additional context from across Anthropic's systems, including Slack messages, internal documentation, code repositories, and data warehouses. It assigns dispositions: false positive, true positive, malicious, or expected behavior. Each alert receives a confidence score so analysts know where to focus their attention.

This enrichment step solves a problem any security analyst recognizes: alerts arrive as isolated signals. A failed login attempt. An unusual API call. A configuration change. Without context, these events are just noise. With context (who the user is, what they were working on, whether this matches patterns from their team) clear signals emerge.

"That internal context is the missing piece that really helps alerts be contextualized for your environment," Jackie explains.

CLUE Investigate

With CLUE, security analysts can now query all security-critical logs using natural language. Want to know "What are all the failed logins for this system over the past day?" Just ask CLUE, and Claude executes the necessary SQL queries.

"Claude is much better at writing precise queries than humans are," Jackie says. The tool runs an agentic loop: an orchestrator issues commands to sub-agents that execute queries in parallel, gather findings, and synthesize results into coherent investigation summaries. What would take hours of manual correlation work now runs in three to four minutes.

The numbers bear this out. Across investigations, CLUE averages 25 tool calls and nearly 11 queries per session—far more than an analyst could reasonably execute manually, and with higher precision. Each of those tool calls would otherwise require opening a separate console or switching to a different interface.

The real differentiator, however, is internal context. CLUE connects directly to Anthropic's systems via tools, giving Claude access to institutional knowledge that external security platforms would never be able to access. When an alert fires, Claude can check Slack to see if the team discussed planned maintenance. It can query the data warehouse to understand baseline behavior. It can examine code repositories to understand what a service actually does.

Data governance review

The team demonstrated CLUE's capabilities with a common data governance scenario: checking whether three contractors had accessed any documents they shouldn't have over the past two months.

According to Bow, this type of investigation would typically take at least half a day of manual work, including querying access logs, cross-referencing permissions, and reviewing document classifications. With CLUE, Claude reads the request, formulates a plan, and generates verbose queries that abstract the technical complexity. The investigation is over in minutes, producing a summary and recommendations with full transparency into every query run.

Measuring the impact

When the team set out to build CLUE, they wanted to understand not just whether it felt faster, but whether they could quantify the results.

Fewer false positives: Before CLUE Triage, roughly one in three alerts turned out to be false positives. That rate has dropped to 7%, meaning analysts spend their time on signals that matter.*

Broader coverage: Perhaps more important than speed is what the team can now examine. Before CLUE, lower-confidence signals went unexamined because there simply wasn't time. Now, CLUE Triage processes every incoming alert with enrichment, and batch processing handles thousands of signals that would have previously been noise in a dashboard.

Time savings at scale: Based on 30 days of usage, CLUE automated roughly 12,000 queries and 27,000 tool calls—work that would have taken an estimated 1,870 hours (234 person-days) to complete manually. That translates to 5-10x time savings compared to manual triage.*

What they're still learning to measure: Accuracy is harder to quantify than speed. The team reviews CLUE's dispositions and tracks disagreements, but they're still building the feedback loops to understand how often Claude catches something analysts would have missed—and vice versa. The transcripts help: every investigation can be audited for exactly what Claude examined and how it reached its conclusions.

Where we're headed: letting Claude investigate like Claude

There's a concept in AI research called "the bitter lesson"—the observation that encoding human-specific reasoning into models consistently underperforms compared to giving models general capabilities and letting them find their own approaches. Bow and her team have been thinking about what this means for detection and response.

"Early in CLUE's development, the team debated how much to constrain Claude's investigation paths," says Bow. "The SOAR-era instinct said: build playbooks, define every step, make the process deterministic. But we kept noticing something. When we gave Claude latitude to explore—access to tools and a goal, rather than a rigid sequence—it often took investigation paths we wouldn't have prescribed. Sometimes those paths surfaced context we'd have missed."

The key is giving Claude boundaries (what tools it can use, what data it can access) while leaving the strategy open. This insight shapes where they're taking CLUE next.

From reactive to proactive: Today, CLUE responds to alerts. An event fires, Claude investigates. But the architecture supports something more ambitious: continuous exploration. Instead of waiting for detection rules to trigger, Claude agents could actively hunt for suspicious patterns—anomalies that don't match any rule the team has written, behaviors that look normal individually but unusual in aggregate.

Learning from itself: The team stores every investigation transcript. That corpus is becoming a knowledge base Claude can query for patterns in how past investigations unfolded. Over time, CLUE develops organizational memory that no human analyst could maintain.

Embracing non-determinism: Traditional security tooling treats inconsistency as a bug. CLUE treats it as a feature. The same alert might get investigated differently on different days, and that's fine—sometimes the second path finds something the first missed. The team is experimenting with running multiple investigation strategies in parallel and comparing results.

"The bitter lesson for security operations? We spent years building systems that encoded how humans investigate. The next generation of tools should give models the capability to investigate and let them find better approaches than we would have prescribed," Bow adds.

Check out our best practices for preparing your security program for AI-accelerated offense.

Get started with Claude Code today. Stay tuned for more stories in the "How Anthropic uses Claude" series.

*These results were generated using Claude Sonnet and Opus models.

Transform how your organization operates with Claude

Get the developer newsletter

Product updates, how-tos, community spotlights, and more. Delivered monthly to your inbox.

Please provide your email address if you'd like to receive our monthly developer newsletter. You can unsubscribe at any time.