How one Anthropic seller rebuilt his team's workflows with Claude Code

Before he joined Anthropic, Jared Sires, GTM product manager, had never opened a terminal. Now Anthropic’s Sales team uses his tools.

  • ProductClaude Code, Claude Cowork
  • DateJune 5, 2026
  • Reading time10 min
  • Share

Before joining Anthropic in 2024, Jared Sires had never written a line of code. And why would he? He was a startup account executive.

As is often the case at fast-growing companies, Jared’s book quickly grew to 600 or 700 accounts. With 10 to 15 customer calls a day and an expanding account list, Jared found himself at his desk, answering customer emails until 9 or 10 p.m. every night.

"It was almost impossible to manage my inbox," he says. "And doing outbound on top of that, you don’t really know where to focus."

Jared turned to Claude Code for help. With no coding experience, he created CLAFTS, short for Claude Drafts: an application that lives inside Gmail and uses the Claude API to draft replies to customer emails. It took multiple iterations, but eventually Jared estimates CLAFTS was saving him two to three hours a day. He shared it in Slack the next morning, and within 24 hours, others from the sales organization had started using it with similar results.

That led to a shift in Jared’s role at Anthropic: today, he is product manager of the go-to-market team, a role focused exclusively on identifying problems in how the Anthropic sales organization operates and building Claude-powered solutions to fix them. In this new role, Jared has built tools that automate customer communications, research customer backgrounds before calls, and generate follow-up emails from meeting transcripts. He then packages them as a plugin inside Claude Cowork so the whole sales team can use them.

He describes the shift in his career as “the most empowering thing I’ve ever experienced.”

Here's how Jared used Claude to handle his inbox at scale, what he's building next, and best practices GTM teams can take from his approach.

A sales rep buried in administrative tasks

Email volume wasn’t the only challenge Jared faced as an account executive. Anthropic ships product changes every 24 to 48 hours, and customer questions tend to land on the most recent details: batch API SLAs, prompt caching discounts, model pricing, SDK behavior. Answering them well meant searching across Slack, Google Docs, internal knowledge bases, and the developer documentation—and doing it again day after day, with a slightly different set of facts.

"Having to relay technical documentation to customers is pretty hard, especially here at Anthropic when your products evolve so quickly," Jared says.

One of his first experiments with Claude was narrow and practical. Using Apps Script (Google's lightweight development platform) and Claude, Jared pulled product usage data from internal systems and had Claude rank his accounts each morning by how fast they were growing.

"Each day Claude would give me a brief on who I needed to focus on based on how much they were using," he says. With 700 accounts in his book, the daily brief helped him determine where to spend his outbound time.

Developing CLAFTS

The harder challenge was Jared’s inbox and the late hours he had to spend responding to emails.

With Claude Code, he started to develop a system that drafts replies to customer emails in his voice. "Claude Code, having the terminology 'code' at the end of it, made me feel a little bit intimidated just to even start," he says. "But after a certain time frame, I understood the power of it being able to hook up to my computer and answer things about files on it."

CLAFTS is built on roughly 4,300 lines of code, almost all of it written by Claude Code. It pulls context from a shared Google Drive folder and other third-party tools, references Anthropic's public documentation through web search, and matches Jared's writing style. By the time he opens his drafts folder at the end of the day, the responses are waiting for review.

Whenever Anthropic ships a product change, the documentation reflects it and Claude picks up the change on the next draft. "Claude is able to use web search to understand our latest documentation from our website and reference that material when generating emails," Jared says. "I don't need to keep all of that in my head."

Out of the box, Claude’s writing tended to be longer and heavier on hedging phrases, so Jared reworked the system prompt until the drafts matched his own writing style. "I've probably gone through hundreds of iterations with CLAFTS in the system prompt to generate different pieces of writing for me," he says.

Next, he developed the CLAFTS Tones feature, which uses pattern matching to mimic his voice across different relationships. Customers, peers, and family threads all read differently, and the drafts adjust to each.

Jared tested the feature by writing himself a sequence of increasingly angry emails on his personal account. Claude picked up the tone, then refused to keep going.

"Claude started to mimic that, and at some point I started to have refusals because Claude didn't want to generate angry emails to customers," he says. "That was when I knew CLAFTS Tones was working."

Measuring the impact of CLAFTS

While CLAFTS saves Jared 10-15 hours per week, the shift he cares about most is the accuracy of the work. With Claude pulling current product details from documentation on every draft, the answers customers receive are tied to whatever shipped most recently rather than to whatever Jared happened to remember.

"Before CLAFTS, I felt like I was doing more administrative work than actually spending time with customers," Jared says. "After CLAFTS, I was actually able to do more of what I wanted to do, which is sales."

Scaling Anthropic’s GTM toolkit

Beyond Jared, a BDR regularly working past midnight emailing customers, John Albert, helped co-build Clafts. The rest of the business development team came on board once they saw their teammate was getting hours back each day. From there, they did most of the evangelism themselves.

The next set of tools Jared built was a set of skills bookending his calendar: daily brief and daily recap.

Each morning, the daily brief skill reads his calendar, runs a web search on whoever he's meeting with, and produces talking points before the first call. The skill connects to Google Calendar and CRM data through MCP servers, pulling relevant information about each customer.

And at the end of the day, the daily recap skill pulls from Google Docs and meeting notes to draft follow-up emails, similar to CLAFTS.

"You couple those together and you get Claude managing your daily tasks, which essentially becomes an agent," he says.

Jared’s work now pushes further into agent territory as he’s experimenting with the Agent SDK and chaining workflows where the output of one Claude run feeds the input of the next.

To make sure the tools he builds with Claude Code scale across the wider team he supports, he ships them with Claude Cowork, packaging skills and MCP connectors into a plugin anyone can install in minutes.

Within months of launching the Sales plugin, roughly 80 percent of Anthropic’s sales org was using it. The remaining 20 percent are largely new hires, which Jared considers the next challenge to tackle, since the skills were built specifically to help people ramp faster.

Before the plugin, every new hire used to spend weeks figuring out their own workflow. Now a new hire can install it on day one and have 20-plus skills already wired into the tools they use: Salesforce, Intercom, Gong, Google Calendar, Gmail, Google Drive, and BigQuery.

Two skills anchor the sales team plugin:

  1. /customer-context pulls a 360-degree account view across all those sources in about 90 seconds.
  2. /pipeline-management surfaces at-risk deals, forecasting guidance, and progression recommendations.

The package also integrates with Cowork's scheduling feature, which lets reps queue skills to run automatically.

"Our sales people can get back to having meaningful conversations instead of going to update all these different applications,” he says.

Architecting what’s next

Jared’s role has changed alongside the tooling. As a GTM Architect, he now sits in design conversations with product engineers and helps shape new tools for Anthropic’s sales team.

"I feel like with the technical barrier dissolving, I'm almost able to design more products and have senior engineers help me implement to the final stretch," Jared says. "I'm able to augment and do more things."

For sellers wondering whether they could build something similar, his advice is to open Claude Code, find one task that's slowing them down, and ask Claude how to build a solution for it.

"If you told me I was going to be a go-to-market product manager at Anthropic a year ago, I would be pretty surprised," he says. "I never had the technical chops to be in these conversations. With Claude, I'm able to design and build things that don’t just improve my own day-to-day workflows, but also those of my broader team. I have space to work more creatively and strategically, and there’s no turning back."

Get started with Claude today. Stay tuned for more stories in the "How Anthropic uses Claude" series.

Transform how your organization operates with Claude

Get the developer newsletter

Product updates, how-tos, community spotlights, and more. Delivered monthly to your inbox.

Please provide your email address if you'd like to receive our monthly developer newsletter. You can unsubscribe at any time.

How one Anthropic seller rebuilt his team's workflows with Claude Code | Claude by Anthropic