How Anthropic's legal team cut review times from days to hours with Claude

Mark Pike, Associate General Counsel, shares how our legal team uses Claude to build workflows that automate repetitive tasks like reviewing marketing content and redlining contracts—no coding required.

  • ProductClaude Enterprise
  • DateDecember 8, 2025
  • Reading time10 min
  • Share

There's a comically anachronistic vintage payphone on Mark Pike's desk at Anthropic. Tap a "legal challenge coin" against it—yes, really—and it rings. An AI bot answers, figures out what you need, and routes you to the right attorney.

Mark built it. He doesn't know how to code.

"I wouldn't say what I'm doing is learning to code," says Mark, a product lawyer at Anthropic. "I partner with Claude to tackle certain projects that involve coding, but I am not the one coding. I'm just very good at troubleshooting."

The problem: Drowning in tactical work

Before Claude, Mark's day looked like any other in-house lawyer's. Responding to compliance documents and customer questionnaires. Drafting and updating terms of service and privacy policies. Reviewing blog posts and email copy in the hours before a launch.

"Before Claude, I had a ton of tactical busy work," Mark says. "Things I would put off until the end of the day because I just knew it would take a lot of time, but not using the best parts of my brain."

The flow was always the same: get a ping on Slack or an email, pull up the Google document, read it, insert comments, go back to the client to let them know what they need, then do two or three more back-and-forths to get things to a good place.

Anthropic’s Legal team decided to do something about it. They got into a conference room and whiteboarded their pain points: What's draining our energy? What feels repetitive? What prevents us from doing impactful work?

The list was long. Marketing review turnaround that stretched for days. Contract redlining that ate up hours of manual comparison. Privacy impact assessments that followed similar patterns but required recreating formats from scratch. Even physical mail triage.

"The goal was to turn the legal team from 'the department of no' into cross-functional thought partners," Mark explains. "When legal teams get excited about AI, we stop being the blocker for wider adoption. Other teams see what we're doing and they realize they can do it too."

The solutions: Four workflows in action

Over the course of several months and lots of experimentation, some of the legal team's biggest pain points have evolved into repeatable workflows.

Marketing review workflow

The Legal team's Marketing Material Self-Review Tool allows go-to-market employees to self-review their own content before sharing with Legal for a final pass.

The problem was familiar to any legal team supporting marketing: last-minute blog post reviews with tight turnarounds.

The solution Mark and his team built is a self-service review tool pinned in Slack. Marketers paste their content, and Claude analyzes it using a "skill" (a file containing the legal team's historical guidance and review framework). The tool identifies issues like publicity rights concerns, overstated claims, and statistical accuracy problems, flagging them as low, medium, or high risk. It suggests fixes before the marketer even submits a ticket.

"It flags things like 'Hey, do you have rights to this logo? Is this statistic accurate? This trademark needs a symbol,'" Mark explains. "Once you've done that, submit a ticket in the legal queue."

When content does get submitted for formal review, it's triaged to the right lawyer with pre-flagged issues. Since implementing this tool in their queues, turnaround dropped from two to three days down to 24 hours.

"I still read the blog post. I'm still reviewing the work," Mark notes. "But this is helping us move with more speed."

Contract redlining tool

Comparing contract versions and suggesting fallback language is time-consuming work.

Claude now compares document versions in tools like Google Docs and Office 365, highlights changes, and recommends language from the commercial playbook. Team members figured out how to have Claude work inside Google Docs, commenting with suggested edits in real time. Someone reviewing a contract can ask directly in the document: "Hey Claude, do you think this language would meet our needs?" and get immediate feedback.

"Contract redlining is the use case everybody expects from AI," Mark says. "And Claude's really good at it – it saves us hours of manual comparison."

Mark and his colleagues also write Skills – specialized instructions and best practices stored in files Claude reads depending on the task – to further streamline the review of specific types of documents, from NDAs to third-party vendor agreements.

Outside business activity review

The Legal Team's Outside Business Activity Request Form expedite the process of assessing conflict-of-interest reviews for Anthropic employees.

At Anthropic, if an employee wants to consult or join a nonprofit board, they fill out a form to clear conflicts. Employment lawyers were spending significant time on routine conflict-of-interest form reviews.

Their Claude-powered workflow has employees fill out a form with their department, manager, and description of the proposed activity. Claude analyzes submissions against the COI policy framework and sends recommendations to lawyers via Slack for approval.

"It used to be that you'd have to interview employees with a bit of back-and-forth to figure out the details and what conflicts might exist. With this workflow, Claude reads the form, asks for more information if it needs to, and suggests an outcome," Mark explains. "Then it goes to our queue with a recommendation."

Privacy impact assessments (PIAs)

Writing privacy impact assessments from scratch was tedious, even when they followed similar patterns. The team now uses MCP (Model Context Protocol) servers to connect Claude to a Google Drive folder of previous PIAs and a Skill to instruct Claude on format and concerns.

For instance, a lawyer might ask Claude to write a new PIA based on a folder of previous ones.

"Claude is so good at reading that context and using that skill to create a new template and help me move on with my day,” Mark says.

Mark's experience offers practical guidance for lawyers and legal professionals adopting AI.

Start with pain points, not technology

Ask yourself: what’s the busiest work we're dealing with? What's draining our energy? What feels repetitive? "Don't start with 'what can AI do?'" Mark advises. "Start with 'what do we wish we didn't have to do?'"

Use natural language to describe what you need

"The first time I saw Claude Code, it looked like something from the Matrix," Mark recalls. "Lines of code scrolling by, intimidating at first glance. But then I just typed a normal sentence, describing what I wanted. And it worked."

Build in human oversight

AI can still hallucinate. Always verify citations and outputs. Use AI for the first pass, triage, and drafting, not final judgment. Mark's workflows route to lawyers for approval, not around them. "We know that AI systems can still hallucinate, and we want to make sure that we're verifying and checking citations to make sure the AI is not making things up."

Use Skills for consistency and voice

Skills are files containing instructions, scripts, and resources that Claude loads dynamically when relevant to a task. They package expertise into reusable workflows that make Claude better at specialized tasks.

Mark uses Skills in two ways. First, for workflow consistency: his marketing review skill contains the legal team's guidance, helping Claude identify issues and coach marketers on how to fix them before submitting to legal.

Second, for voice and writing style: Mark had Claude analyze ten of his recent memos to learn his formatting preferences and what he typically includes in a product legal brief. Now he can upload a product roadmap into a Claude project, invoke his skill, and get a first draft in his voice.

Different skills serve different specialties: employment, commercial, privacy, corporate. A skill can teach Claude to write like an employment lawyer or format memos the way a product lawyer would.

Leverage MCP to connect your knowledge sources.

MCP allows you to pull information from other systems into Claude. The Anthropic legal team uses MCP to connect Claude to Google Drive, JIRA tickets, Slack messages, and Google Calendar. Pulling in all this information means surfacing the right context at the right time.

The bigger picture

Mark envisions a future where new lawyers inherit their team's accumulated knowledge through prompt libraries and skills. Instead of reading through old memos to learn the house style, a new hire could invoke a skill that teaches Claude how to write like the team's product lawyer or format board minutes the way the corporate group prefers.

"We're not replacing lawyers," he says. "We're pushing out the frontier of what's possible. We're empowering them with the skills and tools they need to get their best work done."

Get started with Claude for Enterprise today. Stay tuned for more stories in the "How Anthropic uses Claude" series.

Legal teams can now start from ready-made artifacts

Transform how your organization operates with Claude

Get the developer newsletter

Product updates, how-tos, community spotlights, and more. Delivered monthly to your inbox.

Please provide your email address if you'd like to receive our monthly developer newsletter. You can unsubscribe at any time.