How Anthropic's Growth Marketing team cut ad creation time from 30 minutes to 30 seconds with Claude Code

Austin Lau, growth marketer at Anthropic, shares how he went from never having opened a terminal to building Figma plugins and automated ad generation workflows, without writing a single line of code.

  • ProductClaude Enterprise
  • DateJanuary 26, 2026
  • Reading time11 min
  • Share

Before Claude Code, Austin Lau had never written a line of code in his life. When the product first launched, he had to Google how to open a terminal on his computer.

"My first reaction when we launched Claude Code was, I have zero idea what this product is for," says Austin, a growth marketer at Anthropic. "As a marketer, it just didn't really click—the use case wasn't obvious to me yet."

But curiosity won out.

An Anthropic colleague had posted a guide in the company’s Slack workspace on how to install Claude Code as a non-technical employee. Austin decided to follow its guidance.

One week later, Austin had built two workflows that fundamentally changed how he works: a Figma plugin that generates ad creative variations with a single click, and a Google Ads copy workflow that helps him brainstorm and refine ad copy, then exports it to upload-ready CSV files. What used to take 30 minutes per ad now takes 30 seconds.

Here's how he did it, and what marketers can learn from his experience using Claude Code.

‍

The problem: Drowning in copy and creative variations

Running performance marketing at scale requires producing a constant stream of fresh creative. Google's responsive search ads alone demand 15 unique headlines. Every few weeks, that copy needs refreshing - all while maintaining brand voice and conveying value propositions.

"The challenging part of this is when you're operating at this level, you need to refresh your copy very, very frequently," Austin explains. "And the copy requirements for Google are less flexible due to the strict character counts."

The old process looked like this: open Google Sheets, brainstorm headlines and descriptions, manually check character counts, copy and paste into Google Ads, and repeat.

For visual ads, the process was even more involved. Austin would open Figma, copy an existing frame multiple times, switch to a Google Doc to grab his headline copy, switch back to Figma to paste the copy in, repeat - all across ten or more variations and multiple aspect ratios.

"All that time adds up very, very quickly," Austin says.

The solutions: Two workflows that eliminated marketing busywork

Using Claude, Austin eventually built two work streams that changed his day-to-day life. But Austin's first project involved building a simple calculator app.

"The very first thing that I actually got Claude to do was make me a very simple calculator app just to see how it would respond," he recalls. "Claude basically created the back end, a little simplistic front end for me. And then it basically told me, "Here's how you actually would run it."

That small experiment changed his perspective on what he could achieve across his work tasks.

Figma plugin for creative variations

Creating ad variations meant endless copying, pasting, and switching between Figma and Google Docs.

So Austin built a Figma plugin with Claude Code, a project that took about 45 minutes to an hour to build, but now saves him nearly 30 minutes every time he updates a large batch of creatives across multiple aspect ratios.

To start, he opened Claude Code and described his problem through a prompt: "Claude, I'm working in Figma. I really want to be able to solve this challenge of this repetitive copy and pasting. Can you help me build a Figma plugin to help me solve my challenge?"

Claude went out and did the research, evaluating how to best build a plugin, what the limitations were, and then started prototyping. After some troubleshooting, Austin had a working plugin installed in Figma.

Austin's plugin lets him paste headline copy from a Google Sheet and generate dozens of ad variants with a single click.

"All I would have to do is specify the frame of the creative, and then copy and paste just once all the different variations and copy that I wanted to update, and with the click of a button, the Figma plugin will create all the different permutations for that single image," Austin explains.

Google Ads copy generation

For responsive search ads, Austin built a workflow that helps brainstorm and create upload-ready ad copy using existing campaign and ad performance data to help inform what types of messaging resonate with prospects. This workflow saves hours per week on copy creation and character validation. With the time saved on mechanical tasks, Austin can now run more copy experiments and iterate faster on what actually performs best.

To get started, he types /rsa, a custom slash command he created for responsive search ads, into Claude. Claude Code asks for campaign data, existing copy, and keywords, then cross-references his inputs against Agent Skills he created for Anthropic's brand tone and voice, product accuracy, and Google Ads RSA best practices.

But the output is just a starting point.

"Claude is a great brainstorming partner, but sometimes it doesn't get it right on the first try," Austin explains. "A lot of the work I do is riffing and going back and forth to help refine the copy over time."

That refinement matters because Austin is evaluating each headline against what he knows resonates with Anthropic's audiences. Does the value prop land? Is the tone right? Does it stand out from competitors? Once the copy feels right, Claude Code combines everything into a CSV file ready for upload.

And all of this builds on a human foundation. "All of the copy and examples that we provide Claude were written in partnership with the product marketing and copywriting teams," Austin says. That strong starting point means there's human judgment baked in before Claude even starts brainstorming.

The workflow exports the relevant campaign and ad group columns, along with 15 headlines, and 4 descriptions per ad into a CSV file ready to upload directly into Google Ads (after undergoing manual review).

Best practices for building your own workflows

Austin's experience offers practical guidance for marketers - or really anyone without a technical background - looking to build custom tools with Claude Code.

Start with small, repetitive steps

"My advice would be: if you want to try a tool like Claude Code is to just think through, what are the areas of your work that you've identified that are either repetitive or you think could automate, and just start with a very, very small and easy thing,” explains Austin.

For instance, Austin's first project was to build his calculator app to first see how Claude worked.

Let curiosity drive your work

Austin describes himself as "the type of person who, if I'm very curious about something, it gets to the point of almost stubbornness where I have to find out the answer." That persistence is what turned a blank terminal he didn’t know how to interact with into functioning working tools he uses daily.

Talk to Claude like you're explaining a problem to a colleague

"You don't need to know how to code. All you need to know is how to explain your challenge and what you're trying to solve in a very clear, concise manner,” says Austin.

Non-technical employees are already subject matter experts in their own domains. They understand their workflows, feel the friction points, and know exactly what they need from an output. Claude Code gives them the ability to fix any recurring technical problems themselves.

Build on what resources already exist

For the Figma plugin, Austin pointed Claude Code to existing Figma API docs. Using the existing documentation, Claude conducted its own research and built a prototype for Austin to experiment with. A prototype that barely worked was enough to prove the concept Austin had in his mind, eventually leading to a functional product.

The bigger picture

For most of his career, Austin assumed certain things were out of reach. If he needed a tracking pixel installed, he would have to ask an engineer to install it. If he needed a custom workflow built, he would have to file a ticket with support.

"I would say a few years ago, if you had an idea to build something like this workflow, you would probably need a team of engineers to help support you on it," Austin says. "Now, with a tool like Claude Code, as a non-technical marketer, I can actually go out and build these things. So the gap between 'I wish this existed' and 'I can actually build this myself' is actually much smaller than people realize."

He's now demoed his workflows to colleagues and customers and they all have the same reaction: why haven't we done this?

What's next for marketers

Austin sees the role of growth marketer evolving rapidly. "I think growth marketing is going the way of almost like a product manager," Austin says. "We're not only able to execute on campaigns, we're able to actually build products in order to help us achieve our targets."

Austin isn't the only marketer at Anthropic building with Claude. Across the marketing organization, teams are finding similar results:

  • Influencer Marketing uses Claude to write scripts for influencers and podcasts, freeing up 100+ hours per month to focus on higher-value work
  • Customer Marketing drafts case studies in 30 minutes instead of 2.5 hours, saving 10 hours per week
  • Digital Marketing built web development workflows that increased team productivity by 5x year-over-year
  • Product Marketing uses Skills and Projects to create launch briefs, saving 5-10 hours per launch
  • Partner Marketing built self-serve event enablement for Sales, reducing time spent on trade show prep by 40%

"Most marketers probably approach AI in the same way, where they just see it as a way to help streamline things like writing copy or brainstorming," Austin says. "But they haven't really thought through what are the actual areas that they can truly embed tools like Claude into their workflow."

There’s an opportunity developing for teams that adopt tools like Claude Code to spend less time on repetitive execution and more time on the things that matter to their job.

Get started with Claude Code today. Stay tuned for more stories in the "How Anthropic uses Claude" series.

‍

‍

Transform how your organization operates with Claude

Get the developer newsletter

Product updates, how-tos, community spotlights, and more. Delivered monthly to your inbox.

Please provide your email address if you'd like to receive our monthly developer newsletter. You can unsubscribe at any time.