How Anthropic's business development team uses Claude to run inbound and outbound at scale

John Albert, a business development rep at Anthropic, shares how his team uses Claude to research account books, draft customer replies, and address the ad-hoc requests that used to queue behind data teams.

  • Product Claude Cowork
  • Author John Albert
  • Date August 7, 2026
  • Reading time 9 min
  • Share

Early in my career in business development, account executives would hand me lists with hundreds of accounts and I’d have to investigate each company, find the right contacts, hunt down emails, and draft outreach. The inbound side had similarly manual and time-consuming workflows.

When I joined Anthropic last summer, I took over the responsibility of managing our sales inbox. I would spend around 5 hours per day manually responding to inbound interest from prospects, often answering the same or similar questions about our products, on top of managing my own book of business.

A lot of that work is now set up as skills and scheduled tasks in Claude. (opens in new tab) Personalized customer emails are prepared as drafts that I need to review and customize before sending. My outbound work begins with detailed research that I didn’t need to spend hours compiling.

As a result, my teammates and I spend less time on manual, repetitive work and more time on what matters: helping our customers.

Here’s how Claude is upleveling the business development function at Anthropic, allowing us to dedicate more time to strategic work, understanding customer problems, and helping educate them on how Claude can solve them.

Automating administrative and repeatable tasks

BDRs sit at the beginning of the sales process, qualifying inbound demand and building outbound pipeline for the business. At Anthropic, those motions now run through Claude first.

A foundational piece of our inbound setup is a document where I’ve collected the questions we most commonly receive in our sales inbox, along with our best answers to those questions. This document functions as our sales knowledge base, which Claude reads before drafting any replies we send. Claude helped me create that document (I simply pointed it to the relevant sources of information), and now continuously verifies that it is up to date by flagging information that might potentially be stale, which users can validate.

The heaviest workflow built on that document is an inbox skill that runs every hour: it scans a rep's inbox, finds every thread that the rep needs to answer, and drafts a reply for the rep to read, edit, and send. This skill is made of a thin system prompt, the knowledge base as context, and a profile of the rep’s writing style (which each of us also creates using a voice skill that reads through documents, messages, and emails we have written).

a screenshot of a skill
The inbox skill runs on a thin system prompt, the team's sales knowledge base as the source for product facts, and a customized voice profile for each rep.
a screenshot of an inbox scan
The inbox skill scans a rep’s inbox and leaves drafted replies for review. All information in this preview has been anonymized for publication.

I also lean on two lighter skills that help with my administrative workload. Every BDR knows the pain of meeting no-shows and prospects going dark. To address this, I built a skill that watches Gmail and Google Calendar to notify me when that happens, so I can follow up quickly.

The other skill uses our CRM connector to scan for all new leads and draft a personalized first touch. It runs on a schedule throughout the day to ensure we don’t leave leads waiting.

We also have a skill that keeps Salesforce current by reading our internal guidance on opportunity stages and checking it against what's actually happening in Gmail and Gong. If we've met with a customer and moved on to pricing questions, the opportunity should probably progress a stage. Claude proposes each Salesforce update with the evidence behind it and waits for approval. When I edit or reject a proposal, it records the reason why so it doesn’t repeat the mistake.

a screenshot of a skill
The pipeline scanner skill proposes Salesforce updates for approval by the rep. Shown here with demo data and all information anonymized for publication.

Optimizing outbound and revenue work

On average, I work upwards of a hundred accounts at any given time. I’m able to cover all these accounts thanks to a skill that runs as a scheduled task overnight. It prospects across my entire book, observing the current state of each account; for example, who are we in touch with, how do they use Claude today, and what signals are relevant. To accomplish this, Claude connects to Salesforce, sales tools like Apollo and Common Room, Gong, and our data warehouse, performs deep research, and validates it against outbound guidance and ICP criteria that our team has curated.

These pieces of the skill add context to help Claude work more like a BDR at Anthropic. In the morning, I open up Claude to a brief, a score, and an outbound play for each account.

This workflow becomes increasingly useful over time as each BDR can provide feedback on Claude’s results, which then feeds back into the skill. The skill keeps a small memory file and ledger, preventing repetitive or duplicative work.

We use this research in follow-up conversations, so our outreach is tailored and when we talk to customers we're informed on their business and close enough to their problems to have a deeper strategic discussion.

Discovery calls are another part of our outbound motion we are working to improve with Claude. We use a skill that evaluates Gong transcripts against our discovery call playbook and builds a scorecard for each call, with specific feedback based on the conversation. The feedback includes top three things done well, top three areas to improve, an explicit pass or fail score on our criteria, and a single highest-leverage thing to practice next.

a screenshot of a skill
The call coach skill provides a scorecard for our discovery calls, along with specific recommendations on improving them. Shown here with demo data and all information anonymized for publication.

Streamlining one-off requests

Often, requests come to the BDR team in an ad-hoc manner and Claude makes it possible for us to partner with our AEs in a more strategic way. If an AE is curious about usage trends for a top account, we are a prompt away from providing a legible and descriptive dashboard that highlights the relevant trends.

a screenshot of a dashboard
A spend analysis report generated for target accounts.

Working with Claude on data analysis and reporting comes into play in outbound work, too. One of my favorite workflows is running an undiscovered usage prompt. It considers an AE’s full book and finds usage signals on the account level where we do not yet have a sales opportunity. Often, this is a great signal for us to begin reaching out and working together with a customer to optimize their usage and experience with Claude.

a screenshot of a skill
A product-focused sweep of one AE's book returns every account already using the product with no matching opportunity. Shown with demo data and all information anonymized or modified for publication.

We also use Claude for event outreach. One of my AEs recently flagged that we have an upcoming Claude Code for Data Engineering (opens in new tab) webinar and asked if I could find accounts in his book that would be interested in attending. I don’t have a skill for that, but for this type of request a prompt was enough. Claude checked usage data and CRM history across the book, scored each account against our ICP, and flagged the best fits with contacts worth inviting.

a screenshot of a task
Asked to find the right accounts for a webinar invite, Claude sweeps the books and scores each account against the team's ideal customer profile.

Together, these skills, scheduled tasks, and the context we've curated turn Claude into an always-on business development partner.

“The same governed foundations that power BD's reporting are described in how Anthropic enables self-service data analytics with Claude.”

Advice for business development teams on getting started with Claude

Below are some tips for business development teams on getting started with Claude:

  • Build the knowledge base before the workflows. Collect the questions your team answers repeatedly, and your best answers, into a single external-facing document. You don't have to write it by hand: point Claude at your relevant product docs and team channels and have it build the first version.
  • Give Claude examples of how your team works. Claude drafts against the context you give it. For outbound, this can include examples of messages that worked and your ideal customer profile. Each rep can also have Claude learn their writing style, so drafts arrive sounding like the sender.
  • Keep a person on every send. Claude can generate drafts, but we still read, edit, and send them.
  • Share skills across the team. Our team keeps its most-used skills in a shared plugin, promoting a skill there once we establish that reps use it consistently in their daily work.
  • Make skills general enough to adapt to the whole team’s way of work. Segments, books, and workflows differ across reps, so we keep shared skills general enough to adapt rather than scoped to one person's routine.
  • Write feedback back into the skills. When you dismiss a hook or correct a draft, have Claude record the reason in the skill so it doesn’t make the same mistake again.

My best advice? Just start experimenting. The more context and tools you give it, the more you can get done.

Watch John demo these skills during our Claude for Business Development Representatives (opens in new tab) webinar.

Get started with Claude (opens in new tab) today.

All UI mockups in this article are depicted with synthetic data and do not represent real companies or individuals.

Transform how your organization operates with Claude

Get the developer newsletter

Product updates, how-tos, community spotlights, and more. Delivered monthly to your inbox.

Please provide your email address if you'd like to receive our monthly developer newsletter. You can unsubscribe at any time.