How Anthropic's engineers turn ideas into AI agents

The process our forward deployed engineers use to get agents through use case intake, design, evals, and sign-off, and into production in large enterprises.

  • Product Claude Platform
  • Author Abby Sticha
  • Date December 7, 2026
  • Reading time 28 min
  • Share

In our Notes from the Field series, Anthropic forward deployed engineers and technical deployment leads share best practices from real customer deployments. In this article, we share the process we run with customers to take a single agent from an idea to production. Our goal is to enable enterprises to run this process with their own technical and business teams.

Today, an enterprise team can build a working agent prototype in days. In our experience, getting that prototype into production takes much longer, especially in regulated industries, and most of that time goes to the work around the agent rather than the agent itself. For example, the working team needs:

  • Access to the systems the agent reads from and writes to;
  • Time from subject matter experts to review whether its outputs are right; and
  • Sign-off from the risk and compliance stakeholders who own the outcome if something goes wrong.

Without a clear methodology, that path can feel daunting.

Stakeholder groups across the organization often have different expectations of what the agent needs to do and what evidence they need before it goes live. As a result, the working team tends to face repeated setbacks as issues surface late. These include gaps in data access, a moving acceptance bar, and a first security review the week before go-live. A repeatable playbook lets the team anticipate those steps and keep momentum toward production.

Building agents is a new discipline, and many enterprises are still building this operational muscle. The goal of this post is to share the playbook our forward deployed engineering (FDE) team built, so that enterprise teams have a clear set of steps from idea to production.

The methodology has five phases and 13 steps. The phases are:

  • Phase 1: Prioritize the use case: decide whether the work is agent-shaped, whether it is worth building, and whether the organization is ready to build it.
  • Phase 2: Discover and design: run discovery on how the work is done today. Design the agent architecture, the agent platform, and the acceptance criteria.
  • Phase 3: Build, evaluate, and prove it in production: build an agent prototype, create the evals, and hillclimb the agent against them. Set up production and run the agent in production shadow mode alongside the team that does the work today.
  • Phase 4: Go live: make the go/no-go decision based on the evidence and finalize go-live sign-off.
  • Phase 5: Sustain: roll the agent out, reduce human review as it earns trust, and name an owner who keeps measuring it.
The build loop of 13 steps, with a use case moving through it and out to Sustain. Each new use case starts again at Step 1 on the same platform.
Figure 1: The build loop, from idea to go-live and ongoing maintenance.

Phase 1: Prioritize

Before prioritizing use cases, a company needs to define its AI strategy and its expected place in the AI ecosystem. Successful agent programs start with a clear ambition and alignment between company leadership and the transformation office: how far and how fast do you want to go, and how will you prepare your organization for that type of transformation?

Your ambition shapes the use cases you prioritize and how close to the frontier they are. Your pace shapes your approach: you can transform the organization piece by piece, run transformation in multiple places at once, or even spin up a mirror of the organization, built from the ground up in an AI-native way.

In this article, we focus mostly on what happens after ambition and strategy are defined.

01 Prioritize the use case

Most enterprises we work with have anywhere from tens to hundreds of proposed agentic use cases, and our FDE team's first job is to help them narrow that backlog down to the use cases that are high value and ready to build.

We put each use case through two checkpoints. Checkpoint 1 asks whether it is agent-shaped, through both a technical and a commercial lens. Checkpoint 2 asks whether it is ready to build.

Based on the two answers, we sort the use case into one of four buckets, one of which advances the use case to the next phase, Discover and design (Figure 2).

The two prioritization checkpoints: a candidate use case passes the agent-shaped checkpoint and the readiness checkpoint to Build, or routes to Delay, Redirect or Backlog
Figure 2: The two prioritization checkpoints and the four routes out.

Checkpoint: is this use case agent-shaped?

A good agent-shaped use case is one that both leverages the reasoning capabilities of models and provides the business with real impact.

Rule out the other solutions first

Before scoping an agent, we ask whether another solution would handle the work better. For example, if an existing Claude product already covers the task, we suggest starting there.

Or a non-AI tool may be better for the job. An ML model is often better for prediction, an OR solver for optimization, plain code for fully deterministic workflows, and a single API call for a one-pass classification or summarization task.

Most real processes use a mix of solution types. A claim review, for example, usually has deterministic steps, a few judgment calls, and a lot of fetching and formatting in between.

So we judge the process step by step. Where deterministic rules are enough, we recommend writing code (Figure 3). A common failure is building an agent for work that turns out to be fully deterministic once someone writes the rules down.

Once simpler options are ruled out, we move on to the checklist.

Deterministic workflow versus high-judgment agent
Figure 3: A deterministic workflow compared with a high-judgment agent.

The "should this be an agent?" checklist

If the answer is yes, or mostly yes, across this checklist, we advise an agent build.

Technical shape: can an agent do this work well?

Commercial shape: should we build it?

Together, the two halves of the checklist place a use case on the grid in Figure 4.

Technical fit and commercial fit grid
Figure 4: How a use case fits technical and commercial criteria for agent development.

Checkpoint: is the use case ready to build?

A use case can be agent-shaped and valuable, but still not ready to build. This checkpoint looks at what the build will require and asks whether each of the items below is in place or has a firm date. Only then is a dedicated team assigned:

  • Systems and environments: source systems and APIs named, credentials and network paths confirmed, and a test environment that mirrors production, so neither the MCP servers nor the prod environment is blocked later.
  • Process knowledge: current standard operating procedures (SOPs), documented decision logic, and the edge cases experienced people handle by instinct.
  • Data access: read access to live production data, ideally with a way to snapshot it. This lets the team build evals from snapshots of live systems rather than hand-picked historical cases, and reach production shadow mode sooner.
  • People: a business DRI with the authority to settle disputed cases, SMEs with dedicated weekly time for review, an engineer who can build and deploy the connectors, an executive sponsor who can unblock, and teams that are ready to adopt the new ways of working. Even a strong agent will have little impact if the organization is not ready to change its ways of working.
  • Security and compliance: the review path identified and started early enough to run in parallel with the build, rather than at go-live.

In our experience, most of the schedule risk in a build sits in this list. We suggest starting access requests, environment provisioning, and security and architecture reviews on day one, since they often depend on other teams and can take longer than the build itself.

A use case that is agent-shaped but not yet ready goes to Delay (Figure 2), with a short list of what needs to change. Use cases that pass both checkpoints get a dedicated team and move on to Phase 2: Discover and design.

Phase 2: Discover and design

Once a use case has passed prioritization, the next phase is discovery and design. Discovery and design run together because each sharpens the other.

02 Discover the use case

The reality is that in most enterprises, the knowledge of how the work is done today is not written down, and where it is, it is often out of date. It sits with the time-constrained people who do the work, so discovery needs to use their time well.

Discovery moves fastest when you have:

  • Well-defined SOPs;
  • Clearly articulated edge cases;
  • One business DRI who settles conflicting information;
  • SMEs with dedicated review time; and
  • Recordings of discovery sessions for Claude to analyze.

We suggest running discovery as a series of deep-dive sessions with business subject matter experts (SMEs) and engineers. In these sessions, we observe the workflow end to end, capturing each step as well as the systems and tools used.

We also recommend recording baseline metrics (volume, cycle time, error rate, and whatever quality measure the team uses), which become the value baseline for the use case.

These sessions produce an Agent Requirement Document (ARD), similar to a product requirement document. It covers:

  • Business problem and impact
  • Current-state workflow
  • Proposed agent scope
  • Guardrails and human review
  • Evaluation and success criteria
  • Security and governance
  • Roles, risks, and timeline

Surfacing the risks and dependencies in each of these sections during discovery gives each one an owner and time to resolve it alongside the build. The same issues found the week before go-live are the unwelcome surprises that typically push the timeline out.

The draft is also an early indication of whether the scope is too narrow to scale or too wide to be technically feasible. By the end of discovery, the ARD is the working document the agent design starts from.

03 Design the agent architecture

The agent architecture design starts from the current-state process captured in discovery.

Before designing the agent, we suggest reimagining the process: what should the end-to-end workflow look like with an agent in it? Some steps will go away, some will be added, and the flow itself may change.

It helps to plan early how the new process will fit with the related workflows that depend on it. The target state then sets out which steps the agent takes, which stay with people, what those people will do differently, where a person reviews the agent's work, and what happens to a case the agent cannot handle.

Then design the agent architecture for that workflow: the triggers, the tools, the decision points, the escalation paths, and how the work splits into sub-agents and tools. Building effective agents lists the composable patterns we reach for first.

04 Design the agent platform

Next, we design the agent platform, which includes the MCP servers that connect the agent to the company's systems, the runtime the agent runs in, and the supporting infrastructure around them.

On a first build, we typically design these platform components alongside the use case, because they are hard to get right in the abstract. After that, the platform should carry over, so each new agent in the same business unit builds on it rather than redesigning it.

MCP servers. We decide how each tool in the architecture connects to the company's systems, which in practice means designing the MCP servers. List the reads and writes each step needs, group them into servers (usually one per source system), and design tools around the agent's tasks rather than mirroring every API endpoint. Writing effective tools for agents goes deeper on tool design.

Agent runtime. The agent runtime is the sandboxed environment where the agent runs and its tools execute, and its design must account for isolation, credential handling, and network access. Securely deploying AI agents goes deeper on sandboxing options.

Supporting infrastructure. Alongside the runtime, the platform must cover container lifecycle management, session state storage, and observability. Investing time in setting up these components early will reduce time spent on production setup later.

The runtime and infrastructure can be hosted by Anthropic (see Claude Managed Agents in public beta), a third-party provider, or inside your own infrastructure (see Self-hosted Claude Managed Agents, which keeps the managed harness while the agent runs on premises).

In our experience, teams usually decide based on existing constraints such as where the data can go, what the platform team already operates, and who will maintain the agent after handover, rather than on the agent itself. They also weigh how much infrastructure they want to manage, and have the capacity to manage, themselves.

05 Design the acceptance criteria

This is everything the approvers will judge the agent on. It includes the most critical components that define the agent's value, risk, and functionality. The criteria cover:

  • Accuracy targets: how they are measured, including sampling coverage and the approach to regression testing.
  • Critical errors: a short list of mistakes, agreed upon with risk and compliance, that the agent must never make or that must always be caught. Tiering types of risk allows the team to set accuracy targets per risk tier.
  • Human-in-the-loop checkpoints: guardrails on high-risk or irreversible actions.
  • Entitlements: which systems and data the agent can read, which it can write to, and what stays human-only.
  • Interaction: how the agent is triggered, where users see its output, and how they escalate or override it.
  • Business metrics: the leading and lagging measures, and how each will be baselined.

We recommend agreeing to these criteria in writing, with the teams who will sign off on them, before the build starts. Treat specific quality targets as a starting point, and adjust them once you have run real experiments with real data, since it is often hard to know what is achievable before then. Then lock the targets before production testing, because a bar that keeps moving is a common reason a go-live is delayed (Figure 5). The agreed bar is a gate for go-live, not a ceiling: the team can continue improving the agent after it is live.

A bar set after the results keeps moving, while a bar agreed at design time turns go-live into a go/no-go decision
Figure 5: An acceptance bar set after the results compared with one agreed at design time.

Phase 3: Build, evaluate, and prove it in production

A team building agents typically runs the build in five steps:

  • Build a prototype of the agent;
  • Create the evals that define what good looks like;
  • Hillclimb the agent against those evals;
  • Set up production; and
  • Run the agent in production shadow mode alongside the team that does the work today.

In practice, the steps overlap, as we keep adding to the evals and hillclimbing through production shadow mode, but we find it useful to start them in this order.

06 Build the agent prototype

Here we build the day zero prototype, using the SOP and the ARD as the basis of the first agent spec. The prototype brings together the agent's core building blocks: the system prompt, the skills that capture how the work is done, the tools it uses to reach company systems, and the knowledge it draws on. These are the same pieces the team will refine during hillclimbing.

Once the SMEs have reacted to the demo, we build the first working version of the agent on the chosen runtime.

07 Create the evals

We measure the agent against a golden dataset: a set of real cases, with the inputs the agent sees and the outputs the work should produce.

The closer the eval data is to production, the better. An agent improves by learning from the work it will actually do, and the longer it is built on data that differs from production, the longer its performance will remain suboptimal. The best starting point is a snapshot of every production system the agent reads, for all cases in a period, rather than a set of past cases that SMEs pick and export by hand.

Using production data has two benefits. First, it removes an intermediate step: the team does not need to hillclimb on historical offline data first and then rework the agent once it meets live data. Second, it front-loads the work of setting up the prod environment before the build rather than after it.

This approach avoids asking SMEs to craft test cases and instead keeps their bandwidth for reviewing the agent's output, marking where it went wrong, and giving plain-text feedback on what it should have done.

We usually recommend building a simple review UI so SMEs can do this without touching code. Behind it sits an evaluation harness: one command runs every test case through the agent, grades the results, and reports a score, so each round of feedback can be compared with the last.

An agent turns that feedback into proposed prompt or skill changes for an engineer to review, and each correction becomes a new eval case.

If read access to live data is not available early, the team can start from historical cases, with SMEs annotating the reasoning behind each outcome. This gets the build moving, but usually creates more work in production shadow mode, because historical records lean toward the common paths and rarely include the reasoning.

Synthetic data can also sound like a good workaround, but we advise against relying on it beyond first prototypes, since it is hard to reach good eval quality with it. A better option is sanitized and masked historical data that keeps the structure and messiness the agent will actually face.

Whichever source the team uses to create evals, a few rules hold:

  • Freeze inputs as the agent sees them. No pre-cleaning or cherry-picking: if production data is messy, the eval data should be messy too.
  • Match production proportions. Cover common paths, edge cases, and known hard variants in roughly the same mix the team sees today.
  • Keep the rationale, not just the label. A pass or fail with no reasoning tells you the agent is wrong, but gives no context to help fix the issue.
  • Version and lock the set. Hillclimb against a frozen version and add new cases to the next one. Sometimes a case turns out to be wrong and needs to be removed or corrected, especially when the set is small. When that happens, account for it before comparing two agent runs to ensure that a score change reflects a change in agent performance and not the eval set.
  • Keep a held-out set. Repeated changes to prompts and skills can tune the agent to the eval set rather than the task. Keep a set of cases the team does not use for hillclimbing and check against it before each release.
  • Agree on sensitive data handling. Settle how sensitive data is handled before any of it moves.

Next, we recommend turning the acceptance criteria from Phase 2 into graders. These are either code-based checks where an answer can be matched, or a model score against an SME-drafted rubric for judgment calls (with SMEs reviewing a sample).

We typically weight the graders by what an error costs. In most regulated workflows, a missed error matters far more than a false alarm. Demystifying evals for AI agents is the reference we work from.

08 Hillclimb on the evals

We refer to hillclimbing as the iterative process of refining agent instructions to improve task performance on a benchmark until it meets the acceptance criteria. The team typically leverages Claude Code-based workflows to review agent runs, identify failure modes, and propose improvements. A typical hillclimbing iteration looks like:

  1. Run the full set. Run every case, ideally with several trials each.
  2. Read the traces. Have SMEs look at the output and the full transcript (the tool calls, reasoning, and intermediate results) to identify the positive and negative steps the agent takes.
  3. Cluster the failures. The team uses Claude Code to parse large numbers of agent trajectories and SME feedback. This helps identify root causes and report clusters of failure modes, such as stopping before verifying the output or choosing the wrong tool. We typically fix the most common mode first, rather than the most recent case. Clustering before patching is what keeps the agent tuned to the end-to-end workflow rather than to individual cases.
  4. Patch the primitives. Change the system prompt, tools, or skills to close that failure mode, then rerun the full set to confirm it improved and that nothing else regressed.

We often fix the ground truth as well as the agent. For example, a claims reviewer might have labeled a case "approve," while the agent correctly denied it because the policy was updated last quarter.

We also recommend shipping versioned releases so there is a clear record of which version produced which result, and continuing until the agent meets the acceptance criteria on the golden dataset.

Before starting, teams may set a budget and a stop rule for hillclimbing, since each round runs every case along with the graders, and the cost of long agent runs can add up quickly. Teams can use a smaller subset of cases for quick checks outside of the hillclimb loop, and save full runs for changes worth confirming.

The hillclimb loop of four steps, next to versioned releases rising toward the acceptance bar
Figure 6: The hillclimb loop and versioned releases toward the acceptance bar. Figures are illustrative.

09 Set up the prod environment

Once the agent clears the bar on the golden dataset, we promote the stack into the production environment. The internal build team:

  • Deploys the MCP servers, containers, and agent runtime from the test environment into production;
  • Repoints each tool at the production systems of record with production credentials;
  • Integrates the agent with the surrounding systems it reads from and writes back to, such as case management, ticketing, or document stores;
  • Implements the trigger workflow that starts the agent, such as a schedule, an event from an upstream system, or a user request;
  • Deploys the agent UI where users and reviewers see its output and act on it; and
  • Implements the agent identity, access controls, and entitlements agreed in the acceptance criteria.

Once the environment is set up, we recommend running a production smoke test to confirm the agent reaches every tool and can complete a case.

10 Run in production shadow mode

With the production stack in place, we run the agent on live cases alongside the current process, without acting on its outputs. SMEs grade the agent and the current process on the same rubric.

Any agent errors found through this process are added to the golden dataset, and the team continues hillclimbing. Shadow mode also builds confidence in the agent before go-live, measures cost and latency, and surfaces the integration problems that never appear in a test environment.

Phase 4: Go live

11 Finalize go-live sign-off

By this point, the go-live decision should be close to mechanical: stakeholder teams have already agreed to the criteria set in Phase 2. Evidence against those criteria has already been gathered in Phase 3.

The team records the go/no-go decision with the evidence and finalizes sign-off from the business sponsor as well as any required governance stakeholders.

Two failure modes are still common at this phase:

  • No single decision owner. Several stakeholders each hold part of the decision, so go/no-go stalls with no one able to make the call.
  • Operations are not ready. There is no named owner, rollback trigger, or trained team yet. In regulated settings, the governance documents may not reflect the new process.

This is where agreeing acceptance criteria early, with the right stakeholders, pays off. The approvers are confirming a bar they set with evidence they asked for.

Phase 5: Sustain

Once the agent is signed off, the last phase is to roll it out and keep it working. Unlike Phases 1 to 4, this phase does not end until the agent is retired.

12 Plan the rollout

Teams need to decide whether to roll an agent out all at once, for certain case types first, or through a time-boxed pilot. In a phased rollout, the team starts with the case types where the agent did best in production shadow mode and then widens the scope.

Human review comes down the same way. Most agents in regulated work launch with a person checking some or all of their output, along with an agreement with the business and risk teams on the evidence that lets them move to reviewing smaller samples.

We also recommend planning the cutover before go-live, including cases already in flight, and defining a rollback trigger specific enough for whoever is on call to act on without a meeting.

The team also trains the people who will work with the agent. They need to know what it does, what it does not do, how to escalate, and how to override it. And they need to know that overriding it is expected rather than a sign that something has gone wrong.

Training is not enough on its own, so plan for change management too. Explaining how the agent works often does not change how people work. For each group of users, explain why they should use it: what gets easier for them, what changes in their day, and what stays with them.

13 Maintain the agent

We recommend naming an owner for the agent before it goes live, usually the tech lead for the use case along with the SME lead. The owner keeps the runbooks, eval suite, prompts, and rollback procedure current. This allows people other than the original build team to run and change the agent.

We also help the owner bring the agent into the company's existing release process, so that changes to prompts, tools, or the model are reviewed, tested against the eval suite, and rolled out in stages, as they would be for any other production system. In some cases, we review these release processes and governance frameworks ahead of the build and recommend changes to adapt them for agent building.

Once the agent is live, the owners are responsible for two key things:

  • Measuring the agent. They should run sampled QA on live output and regression evals on every change, including model upgrades, and set alerts on drift and on cost per case. When reviewers find a case the agent got wrong, add it to the golden dataset so the next change is tested against it. With the eval suite in place, the team can treat a model upgrade as a routine change rather than a project.
  • Keeping the agent and the SOP in step. When a procedure changes, update the agent's instructions at the same time, so the agent is not working from old and new guidance side by side. The same applies in reverse: each decision SMEs make during the build goes back into the SOP, so the enterprise ends up with sharper procedures for its people as well as for its agent.

A repeatable process is as valuable an output as the agent

The production agent is just one output. The others are:

  • Use case prioritization checkpoints
  • MCP servers
  • Agent runtime
  • Eval suite
  • Acceptance criteria framework
  • Runbooks
  • A team that has now been through the loop once and has a deeper understanding of the agent build methodology

We are often asked how long this takes. In our experience, the build itself is rarely the long pole. Environment setup, system access, expert availability, scope definition, and sign-off are.

Teams shorten this long pole by checking technical readiness before kickoff, naming SMEs with time actually allocated, and agreeing acceptance criteria with the approvers up front.

Additional resources

Acknowledgements

Written by Abby Sticha, with contributions from Giorgio Demarchi, Alex Paris, Garvan Doyle, Joe Sweeny, Alena Fedorenko, and the rest of Anthropic's FDE team.

Transform how your organization operates with Claude

Get the developer newsletter

Product updates, how-tos, community spotlights, and more. Delivered monthly to your inbox.

Please provide your email address if you'd like to receive our monthly developer newsletter. By submitting, you acknowledge the Anthropic Privacy Policy(opens in new tab) and can unsubscribe at any time.