How Anthropic's finance team uses Claude to shape the narrative behind the numbers

Alice Fong, on the corporate finance and strategy team at Anthropic, shares how she uses Claude to maintain a single coherent financial narrative for the CFO and board, and free up 10 to 20 hours a week for higher-impact work.

  • ProductClaude Cowork
  • DateMay 22, 2026
  • Reading time8 min
  • Share

In finance, your job is to shape the story behind the numbers: explaining why a key metric shifted, setting expectations based on market trends, and connecting financial results to product strategy. But it's easy to spend most of your time just making sure the numbers are right—re-reading a deck for the fourth time after the figures refresh again—instead of thinking about what those figures mean.

For example, I'm responsible for running the analysis and pulling the metrics that go into the quarterly board deck our team prepares for the CFO. Normally, by the time a deck ships, I’ve had to revise it several times. The numbers keep getting refreshed up to the morning the deck goes out, and with every refresh the commentary has to be checked against the latest numbers. On top of that, the deck is collaborative, with partners updating their own slides simultaneously. Every update means the entire narrative has to be re-baselined: does the commentary on slide 4 still reconcile with the figure on slide 17, did someone introduce a metric without defining it? I’d have to keep re-reading the entire deck to make sure the story is still consistent.

Claude does all of this for me now: it holds the integrity layer underneath the work, so my time goes to the narrative on top. It is also part of my monthly review process and my model audits, giving me time back that I can now spend collaborating with my team, or on creative thinking and the parts of finance that require judgment.

A bird’s-eye view of a fast-moving business

I joined Anthropic's corporate finance and strategy team in March 2025. Corporate finance sits at the center of the finance organization: the other finance teams partner directly with the business—go-to-market finance with sales, for example—and everything they learn flows back to us. Our job is to prepare the narrative that the CFO and the board need to see: how revenue performed, what's happening to margins, how cash is being deployed, and what it means for the rest of the year.

That narrative has to stay coherent while the business changes underneath it. At Anthropic, that means product launches, model launches, pricing changes, and shifts in how we segment our sales motion, among other factors, often all in the same week. Corporate finance has to absorb the full rate of change of the company and still hand the board a story that holds together.

How I use Claude across my workflows

I use Claude Cowork and Claude for Excel in parallel: Claude Cowork helps me with writing and synthesizing information in a document or deck, and I use Claude for Excel to edit with Claude directly in the financial model.

Working on the board deck I mentioned earlier, I hand the file to Claude Cowork and ask it to validate that every number and claim reconciles to a single source of truth. I also ask it to read the narrative the way a board member would, flagging where it contradicts itself or assumes context the reader doesn't have. Claude catches things I'd otherwise miss, and it does it every time the numbers move, not just once.

Another example is our monthly financial review, a Google Doc with a tab for each month, structured as a variance analysis against forecast. When I'm ready to write up a month, I drop the relevant financial table from our model into the doc, link the supporting context, and ask Claude Cowork to write the first pass in the voice we already use: revenue was A versus B, off by C%, driven by D. I edit from there. Consistency of voice month over month matters as much as the numbers and Claude accomplishes that when I reference the prior month’s document.

As Claude and our product surfaces improve, so too does my way of working with them. Claude for Excel, for example, has gone from being unable to follow references across tabs to being able to trace a balance sheet that won't balance through multiple tabs to find the root cause. When I open a model I haven't seen before, I ask Claude to summarize the key drivers and flag structural issues before I invest time in it.

Across all of these workflows—narrative integrity on board materials, model diagnostics in Sheets and Excel, and first-pass commentary in Claude Cowork—I've reclaimed hours that now go straight into the work that actually requires judgment: framing, scenario questions, and the forward-looking analyses.

WorkflowCadenceToolWhat Claude does
Board deckQuarterlyClaude CoworkReconciles numbers across slides and checks narrative consistency
Monthly financial reviewMonthlyClaude CoworkDrafts first-pass commentary in the established voice
Financial model workAs neededClaude for ExcelTraces references across tabs and diagnoses model issues
Cross-team contextContinuousGoogle Workspace and Slack connectorsPulls decisions and reasoning from docs, email, and Slack

Context makes it all work

Claude Cowork works because it sees the same context I do: documents and local files, email, and Slack, to name a few sources of team knowledge. When I come across a doc that matters, I commit it to project memory. When a decision gets made in a long cross-functional thread, I have Claude pull out the conclusion and the reasoning so it's on hand the next time the topic surfaces in a board cycle.

I also keep separate projects for separate audiences: one for the monthly review, one for the board deck. The tone and conventions differ, so the memory does too, and Claude generates the content accordingly.

Claude Cowork across the finance org

Across the financial organization, my colleagues use many of the skills that are now packaged into Claude Cowork plugins for financial services. Here are a few examples of how the CFO organization uses Claude Cowork today:

  • Finance & strategy: Interactive forecasting and cohort dashboards built from a prompt by analysts themselves: no SQL or engineering involvement needed. A daily revenue and metrics digest lands in leadership’s slack at 7 am.
  • Accounting: GL-to-subledger and bank reconciliations, with breaks classified and reviewer commentary drafted as a first pass. Flux runs on all three financial statements. Anyone on the team can ask Claude a question in Slack and get a sourced answer.
  • Corporate development and IR: Screening reports for three to four acquisition targets a day, built from notes and public data, then rolled up into memos in minutes. The team spends their time on judgment and making the call, not on the first draft.
  • Tax & treasury: Transfer pricing, R&D credit, and nexus questions answered with primary-source citations. Indirect-tax and cash reconciliations run on the same skill pattern as accounting.

Advice for finance teams on getting started with Claude

When I joined Anthropic a year ago, AI tools were mostly LLMs: great at text, not so great with numbers. What pulled me in was watching Claude for Excel improve. I can literally track the difference as models get better.

If you're on the fence, start simple: ask Claude to read a doc and summarize it, then keep pushing the boundaries. It's most valuable on workflows that recur, including board cycles and monthly reviews, where consistency compounds and project memory gets richer every pass. You don't need an elaborate stack; I run almost entirely on Claude Cowork projects, Claude for Excel, and Google Suite Connector.

And if you don't know which Claude surface to use, just ask Claude. With Claude in the loop, I can keep up with the pace of change underneath the work. I get to the insights faster, with fewer surprises or bottlenecks, and I can spend more time on the framing and forward-looking analysis.

Get started with Claude Cowork today.

Transform how your organization operates with Claude

Get the developer newsletter

Product updates, how-tos, community spotlights, and more. Delivered monthly to your inbox.

Please provide your email address if you'd like to receive our monthly developer newsletter. You can unsubscribe at any time.

How Anthropic's finance team uses Claude to shape the narrative behind the numbers | Claude by Anthropic