How Anthropic's sales team rebuilt inbound with Claude Managed Agents

Carl Johnson, a sales development leader at Anthropic, shares how a Claude-powered buying agent now answers most inbound customers, and how that changed the way our sales team works.

  • Product Claude Platform
  • Author Carl Johnson
  • Date September 30, 2026
  • Reading time 10 min
  • Share

As a sales leader, it pains me to admit that not long ago, people who wanted to buy Claude for their company weren’t getting the answers they needed quickly enough. They had filled out our Contact Sales form but would wait too long to hear back, sometimes for multiple days. Most of their questions were simple: what a plan costs, whether there's a seat minimum, or whether we can meet HIPAA’s contract requirements. The answers were in our documentation and support articles, but customers wanted someone to walk them through, quickly.

So we built a buying agent on Claude Managed Agents (beta) that takes a prospect from "I want Claude for my company" to a completed purchase. The buying agent now holds thousands of conversations a day, answers customers’ most pressing questions, and gets them through checkout. The customers it escalates to our team arrive educated and more ready to make purchase decisions: they turn into opportunities more than twice as often as leads from the old form, and close about five days faster. We intentionally left this experience as opt-in, meaning our customers choose at the start if they’d like to talk to an agent or sales rep based on their preference.

Why the old inbound process broke

Before building the buying agent, our inbound process was fairly straightforward. A buyer filled out a form. The lead was routed to a business development rep, who qualified it and passed it to an account executive. That still works well when a team can talk to everyone who’s interested in the product.

We had tens of thousands of inbound requests every month, and our inbound BDR team couldn’t keep up. Reps spent their days answering questions the docs already covered, and we didn’t have an effective way to reach all of the customers in the queue. This wasn't the experience we wanted for our customers.

We wanted every customer to get a knowledgeable answer at any hour and in any language, and to be able to buy however they preferred, which often means without talking to a sales rep. We wanted our reps to spend their time on the conversations where they can change the trajectory of the outcome.

A buying agent that closes the gap

We deployed the agent where customers were already asking questions: on our Contact Sales and Pricing pages, inside the product, and in our emails. Any customer can find the buying agent within our Claude.ai product, it’s a simple chat experience to help customers understand what plan is best for them. A customer describes what their team needs, the agent asks a few follow-up questions, and it then answers the ones about pricing, security and data before recommending a plan and seat count. Each conversation ends one of three ways:

  • Purchase. The buyer goes straight to checkout.
  • Hand-off. For larger or more complex deals, the agent passes the buyer to a rep along with the full conversation details.
  • A quick answer. Sometimes that's all a customer needs.

We built the agent to follow the same work of our sales reps, which means understanding what the customer is trying to solve, what their current Claude usage looks like, and how we can best help them.

Why did we use Claude Managed Agents?

Under the hood, the buying agent is simple: a prompt, a handful of tools, and Claude, running on Claude Managed Agents. Because the platform takes care of hosting, session management and tool orchestration, our engineers spent their time with sales designing the buying experience instead of building the infrastructure.

We ultimately landed on Managed Agents for the following reasons:

  • Fast to production. One engineer built the initial buying agent on Managed Agents in just a few weeks.
  • Tech & non-tech contributors. Engineering owned the code, but sales and content leads reviewed and edited the system prompt directly in the Console. Changes went to our staging agent first, so anyone could try a tweak before it reached customers.
  • Focus on the domain, not the harness. Managed Agents runs the agent loop, sessions and hosting. We spent our time on the prompt, the tools, and the knowledge base—the three things that are specific to selling.
  • Versioning makes iteration less expensive. Every change to the agent is saved as its own version. We were on v7 about a week into internal testing, and we kept shipping prompt changes weekly after launch. When needed, we could easily point new sessions back to a previous version.
  • Flexibility to support more use cases. Today, customers discover the agent on our website. Managed Agents supports scheduled runs, which gives us a path to explore other types of customer engagement.

What we learned building the buying agent

Give Claude a goal, not rules. Explaining the goal of the agent worked better than a detailed list of instructions. For example, something as simple as "Your goal is to understand customer requirements, qualify prospects, and recommend the best plan" was more effective than listing out every qualification requirement in a flowchart.

Less is more. We experimented with prompts of varying lengths, complexity, and structure, and found the maxim of 'less is more' works best. Models today can understand complex, nuanced goals and work backwards from them. In practice, that has meant getting out of Claude's way by giving it the knowledge and context it needs to be successful, such as what seat-based pricing covers or when billing cycles run.

Use SMEs in the development loop. This is something that is becoming increasingly valuable in a world where agent coding is speeding up development cycles. By virtue of saving time using Managed Agents and Claude Code, our engineers were able to spend more time with the sales team to shape a customer-centric experience. We were able to test the agent early and often, leading to quick iterations.

Focus on what’s right for the customer. The agent often points small teams to our Team plan instead of Enterprise, because that's the right answer for them in some cases. We decided that's a feature. A buyer who lands on the right plan instead of being upsold is more likely to stay and have a better experience.

Treat every agent to rep escalation as feedback. Each time the agent passes a buyer to a rep, it explains why. Early on, most of those reasons were things customers couldn't yet do on their own with our self-service products. Those reasons shaped how we improve the experience, and the share of conversations that needed a person to help close the deal has fallen by about half.

What changed for customers

The agent now holds thousands of conversations a day, around the clock. Customers get their questions answered instantly instead of waiting for a scheduled call or exchanging emails over multiple days. A lot of our customers actually prefer to talk to an agent rather than a human, because it can give them quick, informed answers as questions arise. Many of our new self-serve Enterprise customers talk to the buying agent before they buy, and we've found that those who talked to the agent beforehand had a better understanding of what they were buying.

How the agent changed our sales organization

The agent changed how our reps spend their days. We've now been able to focus the majority of the team's time and energy on educating customers earlier in their buying journey, having more live customer conversations and spending time in person at events.

The most impactful change has been that our reps now get more informed leads, convert leads to sales opportunities more often than our old contact form, and they close about five days faster. A rep starts the conversation already knowing what the customer needs, what they've been told, and how we can best help them.

For example, one of our inside sales reps, Ojas, used to exchange about 10 emails to close a deal; now it takes about six. He’s been able to 2.5x his output on closed won deals since launching the Buying Agent as it allowed him to focus on highly educated and ready customers who just needed help getting across the line.

Not long ago, inbound was a queue our team couldn't keep up with. Now it's a conversation any buyer can start at any hour, and our reps spend their time more efficiently. The buying agent is our first step toward agents across the whole customer relationship.

Ready to build your own? Learn more about Claude Managed Agents, or talk to our team about bringing agents to your sales motion.

This article was written by Carl Johnson, with contributions from Izzy Lee, Bobby P., Lina Ochman, Yana Gevorgyan, Jerico Johns, and Taylre Duarte.

Transform how your organization operates with Claude

Get the developer newsletter

Product updates, how-tos, community spotlights, and more. Delivered monthly to your inbox.

Please provide your email address if you'd like to receive our monthly developer newsletter. You can unsubscribe at any time.