How Block orchestrates Claude Fable across thousands of pull requests

Bradley Axen, Head of AI Capabilities at Block, on how his team evaluates new large language models, how Claude Fable 5 orchestrates company-wide code migrations, and why safeguards are a critical part of deploying frontier intelligence responsibly, at scale.

  • Category Perspectives
  • Product Claude Enterprise
  • Date October 8, 2026
  • Reading time 11 min
  • Share

Block builds tools that help businesses and individuals participate in the economy, including Square for sellers and Cash App for consumers. Bradley Axen leads AI capabilities at Block, where his team builds end-to-end AI products, including Buzz, an open-source workspace for human-agent teams (opens in new tab), and partners with the Square and Cash App teams to build customer-facing AI features. Brad spoke with Anthropic about how frontier models like Claude Opus 5 and Claude Fable 5 have transformed what it means to be an engineer, how Block applies agent orchestration patterns with Fable, and the role of safeguards when every employee has access to frontier models.

Frontier models have made meaningful progress in 2026. How has this technology impacted how you work?

The biggest impact AI has had on our work at Block is how we build things, and you couldn't overstate how impactful that is. We saw the beginning of it in 2025 with tools like Claude Code, which at the time, required a lot more manual intervention. As models become more intelligent, design and engineering work has shifted toward designing the migrations themselves, reviewing agent behavior, and building more customer-facing features, which was always the goal.

The next phase is to bring these transformative technologies to our customers, through Block’s products. There's just as much value AI can bring to helping a small business handle the back-of-house operations it doesn't want to spend its time on, or to helping a Cash App customer manage their finances. With Claude, we have a whole new lever in technology that can change what people expect software to do for them. Imagine if AI could respond to customer needs and build new interfaces on the fly? Increasingly, I think our products will be built on demand with AI to solve specific problems.

As frontier intelligence evolves, what can your team do now that it couldn't do a few months ago?

The biggest thing that has changed with Claude’s newer frontier models is the scale at which we can build software. Writing code is still the core component, but now we'll do company-wide migrations with AI. We've all had that dream for a long time, and in 2025 it rarely panned out. Before Claude Fable 5, you had to have a particularly well-shaped problem for frontier models to really shine.

In 2026, AI is a major part of how we run all large-scale code migrations. For us, a migration might mean hundreds or thousands of individual pull requests across multiple repos and millions of lines of code. In the past, humans had to coordinate that work, and models could take on one or a few PRs at a time. With Fable, we're seeing it orchestrate the work across many sessions. A human engineer steers, and Fable focuses on the higher-level design work: data models, API specs, algorithms. It then directs up to dozens of smaller, more cost-effective models like Opus or Sonnet to do the individual tasks, such as making the actual file edits and running tests.

The economics work out well. Early results show the orchestrator using frontier tokens for complex, upfront planning before driving a higher percentage of tokens to smaller worker models, without a drop in quality. We run the whole setup on Buzz, our open source collaboration workspace where humans and AI agents work side by side in shared channels and threads. It gives us great visibility into how the team is progressing.

In any given migration, we might merge a thousand pull requests orchestrated by Fable. That lets engineers focus on the hard design decisions instead of the mechanical work.

When do you use Claude Fable models over other options?

A lot of models have started to close the gap since, and Opus is very good too, but the moment Fable came out, it was a big step change in how large a problem you could take on at once. Teams at Block gravitated to that and started figuring out what it means to move up another level of abstraction, another level of scale.

Now, a lot of our conversation is about model efficiency. That's where model orchestration comes in: Fable’s frontier intelligence is most valuable when you're tackling a big problem with it, and then we look to smaller models to fill in a lot of the details on code changes. It's literally the first time I can remember since we started using LLMs for code where the answer wasn't just "use the most frontier model 100% of the time."

Model orchestration is a big part of how we build things today, and it means we need new tools. Some tools are very single-conversation focused, and the interface doesn't keep up with you having 45 agents working with you all the time. That's another place Buzz comes in. We have multi-agent workflows in Buzz, and we really think the future is multiple people talking to many agents, with the organization picking the efficient models for routine tasks and frontier models for bigger problems.

What's the hardest problem you've thrown at Fable?

The first is large-scale migrations: multiple-thousand-PR migrations where Fable orchestrated the whole system that did the work.

The second is taking a large codebase, something in the neighborhood of a million lines of code, and making sure it's not growing tech debt every day. We are shipping more PRs than ever before. People are shipping a lot more features and a lot more changes, so our systems accumulate tech debt faster than ever, and we've been missing the corresponding thing that speeds up our ability to maintain them. That's finally happening. We have agents that do daily or weekly passes across a whole codebase asking, "How's it going in here? What do we need to clean up and consolidate?"

With broad access, how do you drive efficient use of frontier models?

We give anyone in a technical role full access to the most frontier models, because a big part of our strategy is to always be working at the edge of what's possible.

Using Fable to fix a typo in a README is a very bad use of resources. So we needed better systems for suggesting which model to use for given tasks. To accomplish this, we’ve been building an auto-selector that helps employees choose which model to use, when. Our multi-agent systems powered by a mix of larger and smaller frontier models help too.

A big part of our goal as a company is to operate efficiently by default, and that's the skill we're building now. We've got a lot of great models to choose from. If everyone gets good at picking the right model for the right task, our cost effectiveness goes a lot further without slowing us down.

Do you advise specific optimization strategies, like effort levels?

Even as someone who works with LLMs all day, I almost feel like a model at xhigh effort is a different model than the same model at medium. I don't think of effort levels as a spectrum you walk along. Fable on low might just be better than another model on xhigh. So I think of it as a bigger grid we need to optimize against. Every single use case we benchmark, we check not just every model but every effort level of every model.

As someone working centrally on how we do AI, I want recommendations that are really clear, such as: "Use this model on high as the default for this kind of task." We have to make the tools do that automatically as much as possible, and then let experts explore when they want to.

How are you thinking about incorporating safeguards with today's frontier models?

Some things are so critical that you need guarantees, and we're not ready to let LLMs loose on our codebase. We always leave merges to main and deploys to production up to people, along with related changes like feature flags. Agents can make code changes, but those changes have to pass our security checks, and then two humans have to approve the deploy. That dual-approval layer makes it impossible for an LLM to push those kinds of changes on its own.

At a lower level, it's surprising how many things an employee can do on their laptop if they're not paying attention, things you assume humans won't do because they know not to. That pushes us in interesting directions. I think a lot of the future of work is remote workstations, because they're easier to secure (and they help with other problems LLMs have, like filling up disk space). A big part of our security story is building systems that are secure by default: a network allow list instead of a deny list, and things like that, which stop the worst kinds of problems.

We also try to get as much as possible out of the model loop. A lot of our security guardrails are really cheap, efficient checks that run without the model needing to be involved. We build those into the interfaces people use to do work. Sometimes it's even a regex. Increasingly, smaller classifiers are part of the picture too.

Then in the day to day, there's a whole class of things you want to enable to make people productive, where blocking isn't worth it. We intentionally let the model open PRs, review code, and query our logging systems and analytical databases, all to help people move faster.

That's where the model's built-in safeguards are really critical. By that, I mean the way Fable and other frontier models are tuned to not take part in dangerous activities, plus Anthropic's own safety classifiers (opens in new tab). In our testing, even if someone asks Claude to "hack around" our dual-approval system, it refuses to try to bypass it. It's something we benchmark, too.

Any advice for other engineering teams working with frontier models?

We have thousands of people working with AI who are pushing the frontier of what it can do. They're learning what works as individuals, and they're improving the systems around them. I've got a bunch of local skills on my laptop that make it possible for me to work in our Square web front end, for example, even though I’m not a front-end developer by trade. Organizational maturity comes when all of this context and organizational knowledge is remembered at a system level, not an individual level.

Our goal is to document everything we're learning from people doing the work and put it into a system where everyone benefits, so every time you run an agent, you know it has the best context available to contribute to your work.

Get started with Claude Fable 5.1 (opens in new tab) today.

Transform how your organization operates with Claude

Get the developer newsletter

Product updates, how-tos, community spotlights, and more. Delivered monthly to your inbox.

Please provide your email address if you'd like to receive our monthly developer newsletter. You can unsubscribe at any time.