How Brex improves code quality and productivity with Claude Code

Learn how Claude Code breaks down barriers between technical and non-technical teams by making programming easier and more accessible.

  • ProductClaude Code
  • DateOctober 30, 2025
  • Reading time9 min
  • Share
Customer story: Brex
94%

compliance rate vs 70% industry standard

Read more

When Andy Reed joined Brex as a content designer two years ago, he never imagined he'd be writing code and building Figma plugins.

"I don't know how I would have gotten even half my work done in the past month without Claude Code," Reed said.

But that's exactly what happened when Reed embraced Claude Code, Anthropic’s agentic coding solution—and his story is just one example of how the intelligent finance platform is transforming the way their company works.

To learn more, we spoke with three Brex team members about how they’re using Claude Code:

  • Hércules Gimenes, Software Engineering Lead on the Product AI team
  • Sumeet Marwaha, Head of Data & Analytics
  • Andy Reed, Senior Content Designer

What emerged from these conversations wasn't just a story about productivity gains, though teams report 3-4x improvements on specific tasks. It's about fundamentally reimagining how the company works together to streamline workflows, inspire creative problem solving, and drive collaboration at scale.

Adopting a mindset shift with agentic coding

For Hércules Gimenes and the Product AI team, Claude Code represented something more profound than a new tool.

"Claude Code offers a mindset shift," he explained. "Instead of being in the driver's seat, you're the reviewer of the changes that Claude introduces. You're guiding the vision and direction."

Anthropic's own approach to this shift is in The AI-native SDLC playbook

For how the Claude Code team handles review itself, see How the Claude Code team does code review

This shift has redefined what "writing code" means at Brex—a reflection of the company’s AI-first principles in action. Rather than spending time on implementation details, engineers now focus on architecture and problem-solving. The result? Better code, not just faster code.

"I don't think I save time using Claude Code," Gimenes said. "I refine the problem itself much more. You can try three approaches for the same problem during the same amount of time, and after the third approach, you have a much clearer understanding and a much cleaner interface."

Breaking down barriers between technical and non-technical roles

While the Product AI team was discovering new ways to iterate on code quality, Reed was experiencing his own revelation.

As a content designer, he found in Claude Code something unexpected: independence.

Previously, updating a simple string meant filing a ticket and waiting for an engineer. Now, Reed makes PRs directly, but the real transformation came when he tackled a project that had been on the backlog indefinitely: integrating comprehensive content guidelines into every component of Brex's design system.

"It would have taken me probably weeks if not months doing it manually," Reed explained. Using Claude Code, he completed the project in a few days, systematically adding content-specific guidelines pulled from internal style guides, accessibility standards and external best practices.

The impact rippled across teams. Engineers and designers now have content guidelines embedded directly in their tools, eliminating the need for constant cross-referencing and reducing errors before they happen. It’s a small but powerful example of intelligent finance at work: systems running in the background, allowing people to focus on higher-value, creative work.

Democratizing data access across the organization

Meanwhile, Sumeet Marwaha's Data & Analytics team was solving a different but equally important challenge: making data accessible to everyone at Brex, not just SQL experts.

The team built Brex Explorer, a text-to-SQL interface powered by Claude Code and MCP servers. Now, a sales manager can ask in plain text: "How many customers exist with over $10 million in their Brex account in Jacksonville, Florida and were onboarded in the last year?" The system translates the query, runs it and summarizes the results.

The real multiplier effect came from their AI data engineering agent. Tasks that previously required specialized knowledge, like adding data tables with all the necessary file edits and test configurations, can now be completed by any engineer.

"It's like a 4x speed increase across maybe 2x more people that are contributing," Marwaha noted. Claude Code has seen 50% adoption across the org, with Marwaha hoping to reach 100% adoption by month's end.

The unexpected benefits of having an “everything tool”

As teams across Brex adopted Claude Code, surprising use cases emerged. During a company hackathon, Gimenes used Claude Code's headless mode to build a sophisticated submission agent in just a few hours, something that would typically take days of development.

Reed discovered he could now build tools he never imagined creating, like a Figma plugin that automatically reviews designs against Brex's standards. "It feels like I have the world's best intern," he said.

But perhaps the most significant unexpected benefit has been Claude Code's role as an organizational knowledge repository. With Brex's complex monorepo structure using Kotlin and Bazel, understanding how different systems connect has always been challenging. Now, Claude Code serves as an "oracle" that can answer questions about codebase functionality instantly.

"Traditionally, a design meeting would involve talking about how something should work, but nobody really understands how the sausage was made," Reed explained. "Now I've got the oracle sitting on my other monitor."

Scaling Claude Code best practices across the company

As Claude Code adoption spread across Brex, teams developed best practices that have become standard:

  • Structured Context Management: Each major directory in the monorepo now has its own CLAUDE.md file containing domain-specific context. New engineers can understand Mastercard integration details or banking regulations without relying on tribal knowledge.
  • Automated Documentation: The Product AI team implemented CI/CD checks that verify when code changes might outdate documentation, prompting updates. "Having up-to-date documentation is something you can trust—it's so powerful," Gimenes emphasized.
  • Context-Aware Commands: Teams created custom commands that automatically load relevant context. The /submit-pr command, for instance, fetches git status, recent changes, and related PR information before executing.
  • Start with Discovery: "Being able to find what you need is not really stored in some staff engineer's brain anymore," Marwaha observed. "It's in the codebase, accessible to everyone."

The future of Claude Code at Brex

Teams at Brex are already planning next-generation applications:

  • The Data team is preparing to tackle previously untouchable projects, like analyzing trillions of credit card transaction itemization data points, work that was too tedious to justify before Claude Code made it feasible. They're also developing role-specific agents, including one to power RevOps tasks.
  • The Product AI team envisions more sophisticated context management, where documentation updates itself automatically and context remains decentralized yet accessible.

From content designers building technical tools to data analysts democratizing access, Claude Code has become what Gimenes calls an “everything tool” — useful for integrating Brex’s domain knowledge with external best practices.

It also highlights a powerful duality: the intelligent finance Brex delivers to customers, helping them spend smarter and move faster, is the same philosophy that shapes how Brex teams work internally, empowering every employee to build with speed and confidence, regardless of their technical background.

Learn how financial organizations like Brex drive productivity with Claude Code.

Get started

Transform how your organization operates with Claude

Get the developer newsletter

Product updates, how-tos, community spotlights, and more. Delivered monthly to your inbox.

Please provide your email address if you'd like to receive our monthly developer newsletter. You can unsubscribe at any time.