How Claude Code works in large codebases: Best practices and where to start

The most successful Claude Code deployments share a set of recognizable patterns across configurations, tooling, and org structure. This article is part of Claude Code at scale, a new series covering best practices for engineering organizations building with Claude Code at enterprise scale.

  • Product Claude Code
  • Date May 14, 2026
  • Reading time 18 min
  • Share

Claude Code is running in production across multi-million-line monorepos, decades-old legacy systems, distributed architectures spanning dozens of repositories, and at organizations with thousands of developers. These environments present challenges that smaller, simpler codebases don’t, whether that’s build commands that differ across every subdirectory or legacy code spread across folders with no shared root.

This article covers the patterns we've observed that have led to successful adoption of Claude Code at scale. We use “large codebase” to refer to a wide range of deployments: monorepos with millions of lines, legacy systems built over decades, dozens of microservices across separate repositories, or any combination of the above. That also includes codebases running on languages that teams don't always associate with AI coding tools, such as C, C++, C#, Java, PHP. (Claude Code performs better than most teams expect it to in those cases, particularly as of recent model releases.) While every large codebase deployment is shaped by its specific version control, team structure, and accumulated conventions, the patterns here generalize across them and are a good starting point for teams considering adopting Claude Code.

How Claude Code navigates large codebases

Claude Code navigates a codebase the way a software engineer would: it traverses the file system, reads files, uses grep to find exactly what it needs, and follows references across the codebase. It operates locally on the developer’s machine and doesn’t require a codebase index to be built, maintained, or uploaded to a server.

RAG-powered AI coding tools work by embedding the entire codebase and retrieving relevant chunks at query time. At large scale, those systems can fail because embedding pipelines can’t keep up with active engineering teams. By the time a developer queries the index, it reflects the codebase as it previously existed weeks, days, or even hours before. Retrieval then returns a function the team renamed two weeks ago, or references a module that was deleted in the last sprint, with no indication that either is out of date.

Agentic search avoids those failure modes. There's no embedding pipeline or centralized index to maintain as thousands of engineers commit new code. Each developer's instance works from the live codebase.

But the approach has a tradeoff: it works best when Claude has enough starting context to know where to look. This means the quality of Claude's navigation is shaped by how well the codebase is set up, layering context with CLAUDE.md files and skills. If you ask it to find all instances of a vague pattern across a billion-line codebase, you’ll hit context-window limits before the work begins. Teams that invest in codebase setup see better results.

The harness matters as much as the model

One of the most common misconceptions about Claude Code is that its capabilities are solely defined by the model used. Teams focus on a model’s benchmarks and how it performs on test tasks. In practice, the ecosystem built around the model—the harness—determines how Claude Code performs more than the model alone.

The harness is built from five extension points—CLAUDE.md files, hooks, skills, plugins, and MCP servers—each serving a different function. The order in which teams build them matters, as each layer builds on what came before. Two additional capabilities, LSP integrations and subagents, round out the setup. Below, we explain what each of these components and capabilities do:

CLAUDE.md files come first. These are context files that Claude reads automatically at the start of every session: root file for the big picture, subdirectory files for local conventions. They give Claude the codebase knowledge it needs to do anything well. Because they load in every session regardless of the task, keeping them focused on what applies broadly will prevent them from becoming a drag on performance.

Hooks make the setup self-improving. Most teams think of hooks as scripts that prevent Claude from doing something wrong, but their more valuable use is continuous improvement. A stop hook can reflect on what happened during a session and propose CLAUDE.md updates while the context is fresh. A start hook can load team-specific context dynamically so every developer gets the right setup for their module without manual configuration. For automated checks like linting and formatting, hooks enforce the rules deterministically and produce more consistent results than relying on Claude to remember an instruction.

Skills keep the right expertise available on-demand without bloating every session. In a large codebase with dozens of task types, not all expertise needs to be present in every session. Skills solve this through progressive disclosure, offloading specialized workflows and domain knowledge that would otherwise compete for context space and loading them only when the task calls for it. For example, a security review skill loads when Claude is assessing code for vulnerabilities, while a document processing skill loads when a code change is made and documentation needs to be updated.

Skills can also be scoped to specific paths so they only activate in the relevant part of the codebase. A team that owns a payments service can bind their deployment skill to that directory, so it never auto-loads when someone is working elsewhere in the monorepo.

Plugins distribute what works. One challenge with large codebases is that good setups can stay tribal. A plugin bundles skills, hooks, and MCP configurations into a single installable package, so when a new engineer installs that plugin on day one, they will immediately have the same context and capabilities as those who have been using Claude already. Plugin updates can be distributed across the organization through managed marketplaces.

For example, a large retail organization we work with built a skill connecting Claude to their internal analytics platform so that business analysts could pull performance data without leaving their workflow. They distributed it as a plugin before the broad rollout to the business.

Language server protocol (LSP) integrations give Claude the same navigation a developer has in their IDE. Most large-codebase IDEs already have an LSP running, powering "go to definition" and "find all references." Surfacing this to Claude gives it symbol-level precision: it can follow a function call to its definition, trace references across files, and distinguish between identically named functions in different languages. Without it, Claude pattern-matches on text and can land on the wrong symbol. One enterprise software company we worked with deployed LSP integrations org-wide before their Claude Code rollout, specifically to make C and C++ navigation reliable at scale. For multi-language codebases, this is one of the highest-value investments.

MCP servers extend everything. MCP servers are how Claude connects to internal tools, data sources, and APIs that it can't otherwise reach. The most sophisticated teams built MCP servers exposing structured search as a tool Claude can call directly. Others connect Claude to internal documentation, ticketing systems, or analytics platforms.

Subagents split exploration from editing. A subagent is an isolated Claude instance with its own context window that takes a task, does the work, and returns only the final result to the parent. Once the harness is in place, some teams spin up a read-only subagent to map a subsystem and write findings to a file, then have the main agent edit with the full picture.

Claude Code’s extension layer at a glance.

The table below summarizes what each component does, when it loads, and the most common mistakes we see with each:

ComponentWhat it isWhen it loadsBest forCommon confusion
CLAUDE.mdContext file Claude reads automaticallyEvery sessionProject-specific conventions, codebase knowledgeUsing it for reusable expertise that belongs in a skill
HooksScripts that run at key momentsTriggered by eventsAutomating consistent behavior, capturing session learningsUsing prompts for things that should run automatically
SkillsPackaged instructions for specific task typesOn demand, when relevantReusable expertise across sessions and projectsLoading everything into CLAUDE.md instead
PluginsBundled skills, hooks, MCP configsAlways available once configuredDistributing a working setup across the orgLetting good setups stay tribal
Language server protocol (LSP)*Real-time code intelligence via language specific serversAlways available once configuredSymbol-level navigation and automatic error detection in typed languagesAssuming that it's automatic
MCP serversConnections to external tools and dataAlways available once configuredGiving Claude access to internal tools it can't otherwise reachBuilding MCP connections before the basics are working
Subagents*Separate Claude instances for specific tasksWhen invokedSplitting exploration from editing, parallel workRunning exploration and editing in the same session
*LSP is accessed through the plugin layer. Subagents are a delegation capability rather than a configured extension point.

Three configuration patterns from successful deployments

How you configure Claude Code for a large codebase depends heavily on how that codebase is structured. Still, three patterns appeared consistently across the deployments we observed.

Making the codebase navigable at scale

Claude’s ability to help in a large codebase is bounded by its ability to find the right context. Too much context loaded into every session degrades performance, while too little context leaves Claude to navigate blind. The most effective deployments invest upfront in making the codebase legible to Claude. A few patterns appear consistently:

  • Keeping CLAUDE.md files lean and layered. Claude loads them additively as it moves through the codebase: root file for the big picture, subdirectory files for local conventions. The root file should be pointers and critical gotchas only; everything else drifts into noise.
  • Initializing in subdirectories, not at the repo root. Claude works best when it's scoped to the part of the codebase that's actually relevant to the task. In monorepos, this can feel counterintuitive because tooling often assumes root access, but Claude automatically walks up the directory tree and loads every CLAUDE.md file it finds along the way, so root-level context is never lost.
  • Scoping test and lint commands per subdirectory. Running the full suite when Claude changed one service causes timeouts and wastes context on irrelevant output. CLAUDE.md files at the subdirectory level should specify the commands that apply to that part of the codebase. This works well for service-oriented codebases where each directory has its own test and build commands. In compiled-language monorepos with deep cross-directory dependencies, per-subdirectory scoping is harder to achieve and may require project-specific build configurations.
  • Using .ignore files to exclude generated files, build artifacts, and third-party code. Committing permissions.deny rules in .claude/settings.json means the exclusions are version-controlled, so every developer on the team gets the same noise reduction without configuring it themselves. In some codebases, generated files are themselves the subject of development work. Developers who work on code generators can override project-level exclusions in their local settings without affecting the rest of the team.
  • Building codebase maps when the directory structure doesn’t do the work. For organizations where code isn’t consolidated in a conventional directory structure, a lightweight markdown file at the repo root listing each top-level folder with a one-line description of what lives there gives Claude a table of contents it can scan before opening files. For codebases with hundreds of top-level folders, this works best as a layered approach: the root file describes only the highest-level structure, and subdirectory CLAUDE.md files provide the next level of detail, loading on demand as Claude moves through the tree. For simpler cases, @-mentioning the specific files or directories Claude should reference can do the same job.
  • Running LSP servers so Claude searches by symbol, not by string. Grep for a common function name in a large codebase returns thousands of matches and Claude burns context opening files to figure out which matters. LSP returns only the references that point to the same symbol, so the filtering happens before Claude reads anything. Setting this up requires installing a code intelligence plugin for your language and the corresponding language server binary; the Claude Code documentation covers the available plugins and troubleshooting.

One caveat: there are edge cases where even the hierarchical CLAUDE.md approach breaks down, for example codebases with hundreds of thousands of folders and millions of files, or legacy systems on non-git version control. We will address their challenges in future installments of this series. For legacy estates see how AI is breaking the cost barrier to COBOL modernization.

Actively maintaining CLAUDE.md files as model intelligence evolves

As models evolve, instructions written for your current model can work against a future one. CLAUDE.md files that guided Claude through patterns it used to struggle with may either become unnecessary or actively constraining when the next model ships. For example, a CLAUDE.md rule that tells Claude to break every refactor into single-file changes may have helped an earlier model stay on track but would prevent a newer one from making coordinated cross-file edits it handles well.

Skills and hooks built to compensate for specific model limitations, whether in the model’s reasoning or in Claude Code’s own tooling, become overhead once those limitations no longer exist. A hook that intercepted file writes to enforce p4 edit in a Perforce codebase, for example, became redundant once Claude Code added native Perforce mode.

Teams should expect to do a meaningful configuration review every three to six months, but it's also worth doing one whenever performance feels like it's plateaued after major model releases.

Assigning ownership for Claude Code management and adoption

Technical configuration alone doesn't drive adoption. The organizations that got it right invested in the organizational layer, too.

The rollouts that spread fastest had a dedicated infrastructure investment before broad access. A small team, sometimes even just one person, wired up the tooling so Claude already fit developer workflows when they first touched it. At one company, a couple of engineers built a suite of plugins and MCPs that were available on day one. At another, an entire team focused on managing AI coding tools had the infrastructure in place before the rollout began. In both cases, developers' first experience was productive rather than frustrating, and adoption spread from there.

The teams doing this work today tend to sit under developer experience or developer productivity, which is typically the function responsible for onboarding new engineers and building developer tooling. An emerging role in several organizations is an agent manager: a hybrid PM/engineer function dedicated to managing the Claude Code ecosystem. For organizations without a dedicated team, the minimum viable version is a DRI: one person with ownership over the Claude Code configuration, the authority to make calls on settings, permissions policy, the plugin marketplace, and CLAUDE.md conventions, and the responsibility to keep them current.

Bottoms-up adoption generates enthusiasm but can fragment without someone to centralize what works. You need to have an individual or a team assemble and evangelize the right Claude Code conventions (such as a standardized CLAUDE.md hierarchy or a curated set of skills and plugins). Without that work, knowledge will stay tribal and adoption will plateau.

In large organizations, especially those in regulated industries, governance questions come up early, such as: who controls which skills and plugins are available, how do you prevent thousands of engineers from independently rebuilding the same thing, how do you make sure AI-generated code goes through the same review process as human-generated code? To address these early on, we suggest starting with a defined set of approved skills, required code review processes, and limited initial access, and expand as confidence builds.

We’ve observed the smoothest deployments at organizations that establish cross-functional working groups early by bringing together engineering, information security, and governance representatives to define requirements together and build a rollout roadmap.

Applying these patterns to your organization

Claude Code is designed around conventional software engineering environments where engineers are the primary codebase contributors, the repo uses Git, and code follows standard directory structures. Most large codebases fit this mold, but non-traditional setups such as game engines with large binary assets, environments with unconventional version control, or non-engineers contributing to the codebase require additional configuration work. Our guidance assumes a conventional setup and the patterns we’ve described have worked across many of our customers. Any remaining complexity requires judgment specific to your codebase, tooling, and organization. That's where Anthropic's Applied AI team works directly with engineering teams to translate these patterns into your organization’s specific requirements.

Get started with Claude Code for Enterprise.

‍

Acknowledgements: Special thanks to Alon Krifcher, Charmaine Lee, Chris Concannon, Harsh Patel, Henrique Savelli, Jason Schwartz, Jonah Dueck and Kirby Kohlmorgen from Anthropic’s Applied AI team for sharing their experience deploying Claude Code at scale, and to Amit Navindgi at Zoox for providing feedback on this article.

‍

Transform how your organization operates with Claude

Get the developer newsletter

Product updates, how-tos, community spotlights, and more. Delivered monthly to your inbox.

Please provide your email address if you'd like to receive our monthly developer newsletter. By submitting, you acknowledge the Anthropic Privacy Policy(opens in new tab) and can unsubscribe at any time.