How CodeRabbit, Power Digital, and ThoughtSpot scale with Snowflake and Vercel on Claude Marketplace

CodeRabbit expanded its Vercel plan through Claude Marketplace, and Power Digital and ThoughtSpot expanded their Snowflake capacity using their existing Anthropic commitment.

  • CategoryEnterprise
  • ProductClaude Platform
  • DateSeptember 23, 2026
  • Reading time5 min
  • Share

Companies building with Claude also rely on other software to get the work done, like Snowflake to store and analyze their data or Vercel to run their apps. Claude Marketplace lets companies with an Anthropic commitment put part of it toward tools their teams already rely on, so one investment covers more of what their teams use every day, without a new budget request.

Here's how CodeRabbit, Power Digital and ThoughtSpot used Claude Marketplace to expand their work with Vercel and Snowflake.

Power Digital runs its clients' data on Snowflake

Power Digital is a marketing agency that builds Nova, a platform for its teams and clients. Clients connect their data through Nova, which runs on Snowflake and powers reporting, in-house tools and models that improve marketing performance. Snowflake lets Power Digital set up secure data environments for each client quickly, and with Snowflake Cortex AI it runs models like Claude directly on that data within their existing governance framework.

Claude now runs across Power Digital, from client deliverables and finance operations to the models built into its own products. Usage has grown from about 12 engineers in January to more than 800 people today.
‍
A Snowflake customer for five years, Power Digital expanded its Snowflake commitment through Claude Marketplace this year. Because the spend comes from a budget that's already approved, its teams can quickly scale their Snowflake usage.

““We’ve centralized so much of how we run on Claude, and we manage hundreds of tools across the company. Claude Marketplace let us bring Snowflake, which holds our clients’ data, into the same Anthropic commitment. By the time we asked, the contract was already being drawn up,” said John Saunders, Senior Vice President, Innovation at Power Digital.”

ThoughtSpot builds AI analytics on Snowflake

ThoughtSpot's agentic analytics platform delivers decision-ready insights to business users, grounded in their company's semantic and context layer to deliver trusted answers through deterministic and verifiable queries.

To power their AI features, ThoughtSpot uses Snowflake's inference API to run models like Claude directly against customers' data inside Snowflake, keeping the data, business context, access controls and AI inside one ecosystem. ThoughtSpot applied its purchase of Snowflake's inference API to its existing Anthropic commitment, so its product team could start building with the API on budget already set aside.

““Our Agentic Analytics platform runs on Claude, so buying Snowflake’s inference API through Claude Marketplace was the natural path. We applied a commitment we’d already made, so the purchase came out of budget we’d already approved,” said Francois Lopitaux, SVP Product Management at ThoughtSpot.”

ThoughtSpot is also growing alongside Claude. Its AI analyst, Spotter, is available as a connector for Claude, so users can analyze their data, build and explore dashboards, and take actions without leaving Claude.

““Spotter, our AI analyst, is already in Claude’s connectors directory, and we’d like to sell our agentic products through the marketplace ourselves so our customers can do exactly what we just did," Lopitaux added.”

CodeRabbit runs its coding agents on Vercel

CodeRabbit builds on Claude to validate AI-generated code so engineering teams can control what ships. Its agents write and test code, so they need a safe place to run it. Vercel Sandbox runs each agent's code in an isolated Linux microVM with its own filesystem and network, away from other jobs and CodeRabbit's own systems. Vercel Workflows coordinates the work, so long-running jobs can pause, resume and finish without hitting a time limit.

When CodeRabbit's engineering and product leaders wanted to move from a pay-as-you-go Vercel plan to a committed one, the company funded the upgrade from its recently expanded Anthropic commitment. With the budget already approved, the deal closed within a week.

“‍“The value for us is flexibility: backing the tools our engineers trust with a budget we’ve already approved. The fact that we can deliver that same value to our customers directly on the Claude Marketplace is the ultimate win-win,” said Blair Pierson, Head of Global Partnerships, CodeRabbit.”

Snowflake and Vercel grow with customers building on Claude

For sellers like Snowflake and Vercel, Claude Marketplace is a way to reach customers who already build on Claude and offer those with an Anthropic commitment a faster way to buy.

““AI is trusted when it’s grounded in data and context. Claude runs directly in Snowflake, so our customers’ governance, context and permissions are already in place as the foundation for trusted insights on day one. Claude Marketplace makes it easy to extend that relationship, letting customers direct part of their Anthropic commitment straight to Snowflake for AI workloads. It’s a motion we’re growing with Anthropic across our shared accounts,” said Omar Bed-Mohamed, Director, Enterprise Technology Partnerships, Snowflake.”
““The Claude Marketplace enables customers like CodeRabbit to quickly procure Vercel's Agentic Infrastructure and scale their platform. We look forward to helping run agents for every company building on Claude,” said Zack Ciesinski, Head of Product Partnerships, Vercel.”

Buying through Claude Marketplace

Building with Claude often means pulling in the data platforms and infrastructure your teams already depend on. Claude Marketplace lets customers put part of their Anthropic commitment toward partners like Vercel, Snowflake, and more, so teams spend less time on procurement and more time on what they're building.

Using your Anthropic commitment this way is in limited preview. If you have one, talk to your account team or submit a request to see if you're eligible. Learn more about Claude Marketplace.

Transform how your organization operates with Claude

Get the developer newsletter

Product updates, how-tos, community spotlights, and more. Delivered monthly to your inbox.

Please provide your email address if you'd like to receive our monthly developer newsletter. You can unsubscribe at any time.