How CodeRabbit used Claude to build an agent orchestration system

CodeRabbit built a layer on Claude that sits between a coding request and a coding agent, producing a structured coding plan the team can review before any code gets generated.

  • ProductClaude Code
  • DateMay 27, 2026
  • Reading time7 min
  • Share

In our series, How startups build with Claude, we highlight how startups are transforming their industries with AI. In this article, we share how CodeRabbit built an agent orchestration layer that plans before AI generates code.

The quick pitch
NameCodeRabbit
Founded2023
FoundersHarjot Gill, CEO
StackClaude Platform, Claude Code
ScaleReviews 2 million PRs per week across 15,000+ customers

AI coding tools have collapsed the time between idea and working prototype. CodeRabbit, an AI code review platform, has noticed a different trend climbing alongside that throughput: code that compiles and passes tests but doesn't do what the team actually meant to build.

David Loker, VP of AI at CodeRabbit, locates the cause upstream of the model. Experienced developers often assume coding agents understand the same context they do, so they don’t write down requirements that feel obvious to them. The coding agent then fills the gaps with whatever it considers plausible.

To close that gap, CodeRabbit used Claude to design and build an agent orchestration system that runs a structured planning phase before any code is generated. The team's working thesis is that planning quality determines output quality, and the cheaper code generation gets, the more expensive it becomes to move in the wrong direction.

Addressing the internal knowledge gap in AI coding

When the CodeRabbit team studied AI-generated pull requests across their customer base, the most frequent failure mode was code that compiled and passed tests, yet still didn't solve the problem it was built to solve.

"As we gain experience as developers, we internalize knowledge," Loker says. "All those things are in our head, and we assume other developers know them too. But then we make that assumption of the AI system as well, that it also implicitly understands. We're not even aware that we're assuming those things."

Vague prompts force the underlying system to fill gaps with whatever it considers plausible. That guess often diverges from what the developer had in mind.

Loker offers a personal example. While building a memory system on a side project, he spent hours iterating with a coding agent until everything ran. When he asked the agent how to use it, the instructions told him to pass in a user token. There was no login page. He had specified that the system required users but never said users needed a way to sign in. The agent filled the gap, and hours of work landed in a product missing a front door.

"What ends up happening is you build a lot more stuff on top of it, then much later you find there's a problem," Loker says. "In AI workflows, late validation can be very expensive."

An orchestration layer that runs before AI coding solutions

CodeRabbit's response was to insert a planning system in front of code generation. It coordinates multiple Claude models to analyze requirements and surface assumptions before producing a structured execution plan that defines what should be built and what constraints it needs to satisfy.

"This planning system is not meant to replace Claude Code's Plan Mode," Loker says. "It's a higher level orchestration that happens before Claude Code, to point it in a really narrow and right direction where everything that needs to be explicit is made explicit, and we are aware of all assumptions that are being made."

The output is a collaborative product requirements document (PRD): a plan created with full context, validated by stakeholders across the team, and reviewed before implementation starts. Claude Code picks up that plan and uses it to generate a fine-grained implementation plan. The plan becomes a shared artifact that captures what was decided and why, which not only helps teams avoid rework and validate later that the output matched the original intent, but also onboard new engineers.

Routing across the Claude model family

CodeRabbit matches each model tier to task complexity to optimize for cost and latency. Opus drives the orchestration loop and the higher-level strategic work of understanding the problem and setting overall direction. Sonnet takes that output and sequences it into structured planning steps. Haiku handles narrowly scoped operations like context distillation and targeted tool use, where the question is specific enough that a smaller model can answer it well.

"If Haiku does as well as Sonnet on a given task, we use Haiku," Loker says. "If the evaluation harness tells us the plan quality improves when we give Opus more room, we give it more room. We don't guess."

Building an eval harness for plan quality

CodeRabbit had a mature evaluation system for code review, but nothing for evaluating planning output. Building that infrastructure became its own project.

The system started with hand-tuned examples and manual inspection. The team developed a library of LLM judges that scored specific dimensions of plan quality. Because plans eventually produce code, the team could also measure whether the generated code worked, whether it contained extra scope, and how many tokens it took to get there. Running the same task with and without the planning step gave them a way to isolate the value of planning itself.

"We didn't realize what the right level of detail was going to be for that plan," Loker says. Plans that were too granular went stale the moment the codebase shifted. Plans that were too high-level left room for the agent to fill in assumptions, which was the original problem the planning layer was meant to solve. Finding the working level of abstraction took iteration, which is what the eval harness made possible.

Catching errors before any code gets written

In an AI-native coding workflow, many of the decisions that used to surface during code review are now made earlier, in the planning layer. Building a plan that the team can review and align on before code generation starts catches mistakes early.

"What we've built, using the Claude ecosystem, is a team-wide planning system," Loker says. "The plan itself becomes a quality gate. If we can make sure the quality of that plan is really good upfront, the downstream effect is very pronounced. You end up with a lot better code at the end of it."

Best practices from the CodeRabbit team
What outcome are you actually trying to create, and how do you measure?Be explicit not just in specifications to the AI but also define what you want in the MPP (maximum possible product).
What assumptions are still implicit?Ask Claude: what is missing? Are there any parts of the plan that are coming out as implicit assumptions instead of explicit specifications?
What workflows or edge cases are easy to forget?Ask Claude to help identify places or cases that you may not have taken into account.
How will you know the output matches intent before rollout?Create a record of work: a chronicle of planning artifacts that is saved and reused.

Build your startup on the Claude Platform.

Transform how your organization operates with Claude

Get the developer newsletter

Product updates, how-tos, community spotlights, and more. Delivered monthly to your inbox.

Please provide your email address if you'd like to receive our monthly developer newsletter. You can unsubscribe at any time.