How Comcast and Booz Allen use Claude Mythos to find exploit chains and secure their codebases

Security teams at Comcast and Booz Allen used Claude Mythos-class models through Project Glasswing to find, validate, and fix vulnerabilities their existing scanners missed.

  • Category Perspectives
  • Date October 6, 2026
  • Reading time 9 min
  • Share

Earlier this year, Anthropic launched Project Glasswing, a limited access program to give defenders of the world’s critical infrastructure a head start on securing their codebases. This week, we launched a new, expanded version of our Cyber Verification Program (CVP) that makes advanced cyber capabilities and reduced blocking classifiers available to qualifying security professionals.

As part of Project Glasswing, organizations defending critical infrastructure have put Claude Mythos models to work on the systems they defend. Across these organizations, one theme emerged: while existing cybersecurity tools can identify single vulnerabilities in a silo, exploit chains, where an attacker links several individually minor weaknesses into a path to something serious, are much harder to trace. Models like Claude Mythos help piece together code, configuration, and live application behavior so that organizations can catch both ordinary single-file bugs and the sophisticated cross-system vulnerabilities that only appear when components interact.

We spoke with security leaders from Comcast and Booz Allen who participated in the program about what Claude Mythos-class models found in their environments and how it’s changing the way their teams defend against attacks.

Comcast: Separating findings from exploitable vulnerabilities

Comcast, a global media and technology company, used Claude Mythos Preview to identify a critical authentication vulnerability in a public-facing platform during an assessment covering 258 business-critical systems and approximately 170 million lines of code. The issue could have allowed an attacker to bypass authentication controls and was remediated before any evidence of exploitation was observed.

“Discovery is becoming faster,” said Noopur Davis, EVP, Chief Information Security and Product Privacy Officer, Comcast. “Discovery is becoming easier. The volume of findings is enormous. Validation of these volumes of findings is the new bottleneck."

The finding emerged from Claude Mythos Preview's ability to reason across a complex software ecosystem rather than evaluating individual files or components in isolation. The vulnerability was not caused by a single defective component. Instead, it arose from the interaction of multiple systems and assumptions that appeared correct when reviewed independently. By maintaining context across code, configuration, and application behavior, Claude Mythos Preview identified a security gap that emerged across multiple interacting components, making it difficult to detect through conventional approaches.

“Frontier AI models are making it much easier to generate findings at scale,” said Davis. “But a finding becomes a vulnerability only after validation confirms the underlying issue, and a vulnerability becomes exploitable only when it can actually be exploited in the target environment.”

Comcast engineers validated the finding against the running application and confirmed that the underlying security issue could be reached in practice. The team then traced the root cause, implemented remediation, and verified that the vulnerability had not been exploited prior to being fixed. The finding was representative of a broader pattern observed: some of the highest-impact issues identified by Claude Mythos-class models emerged not from individual coding errors, but from subtle interactions across complex software environments.

“Early access probably accelerated our understanding of the security capabilities of frontier AI models by about a year,” Davis said. “We really appreciate the community that Anthropic has built around this program - it allows participants to share lessons learned, thus helping the wider ecosystem.”

Booz Allen: Piecing together exploit chains

Booz Allen builds and deploys technology for defense, civil, national security, and commercial missions, and its cyber practice works to close the speed gap between AI-powered adversaries and traditional cyber defenses. This includes running red-team exercises and building defenses for customers facing AI-enabled adversaries.

Booz Allen’s security assessments run for a fixed period of time, and engineers can read only so much source code, configuration, and compiled software before they end. Wider coverage alone wouldn't close that gap, because real attacks usually work by chaining small weaknesses across code, configuration, identity, and deployment settings, and tracing those connections by hand across a large software portfolio is slow even for a skilled operator.

Booz Allen used Claude Mythos Preview to review far more software than a short engagement window would normally allow, and to identify weaknesses that could be strung together into exploit chains.

“Mythos was surprising in its ability to reason across boundaries rather than only identify isolated code issues,” said Sahil Sanghvi, Vice President of AI Engineering at Booz Allen. “It helped connect application behavior, configuration, identity, permissions, and deployment context into coherent security hypotheses.” The work also moved from discovery to remediation faster than his team expected, with the model helping to draft fixes and assemble evidence for the engineers who owned the affected systems.

In one case, a Claude Mythos-class model found a flaw in the code that runs when a device first powers on, before the operating system loads. That code decides whether the device should lock itself or erase its data, and it makes that call using a security key stored on the machine. The key had been left unprotected, so the operating system it was meant to restrain could swap in a key an attacker controlled and then feed the machine instructions it would trust. An attacker could hold off the lock-or-erase step indefinitely, keeping a lost, stolen, or compromised device fully accessible when it should have shut itself down.

There were several opportunities for the system to lock the key, and each was missed. When the key was first saved, the setting that would have protected it was switched off. The code that wrote it to the hardware passed that setting along without correcting it. A separate safeguard that could have locked the key afterward was never turned on. Claude found the vulnerability by following that one setting through two different programs written in two different languages, then confirming that nothing ever locked the key.

“Mythos can create a large candidate set quickly, but teams still need to validate findings, deduplicate systemic patterns, and route issues to the right owners,” said Brad Medairy, President of National Cybersecurity, Booz Allen. "One analyst reviewed eight production systems across 138 repositories in twelve days. Without Mythos, a portfolio review at that scale would have taken us several months with a larger team."

For Booz Allen, that points to a different way of running security review, one where operators keep the judgment calls while the model extends how much of the portfolio they can keep under watch.

“Our research shows that frontier models have the ability to autonomously execute the full cyber kill chain,” Medairy said. “Organizations must operate continuous cyber security reviews and defenses to keep pace.”

What’s next

As models with the capabilities of Claude Mythos become part of everyday security work, organizations can examine their own systems the way a skilled attacker would, tracing how code, configuration, and legacy components interact and closing the gaps between them before anyone else finds a way through. We built Project Glasswing to give defenders that capability first, and we’ll keep expanding access via our new Cyber Verification Program (CVP) so that more of the organizations running critical software can put it to work.

Learn more about the Cyber Verification Program (CVP).

Transform how your organization operates with Claude

Get the developer newsletter

Product updates, how-tos, community spotlights, and more. Delivered monthly to your inbox.

Please provide your email address if you'd like to receive our monthly developer newsletter. By submitting, you acknowledge the Anthropic Privacy Policy(opens in new tab) and can unsubscribe at any time.