How Cresta turned CX expertise into an agent builder on the Claude Agent SDK

See how Cresta built Conductor, an agent that builds other agents, on the Claude Agent SDK, and how the team evaluates it with every new Claude model.

  • ProductClaude Platform
  • DateOctober 5, 2026
  • Reading time9 min
  • Share

In our series, How startups build with Claude, we look at the decisions behind AI products. Here, we explore how Cresta brought its expertise building AI-native customer experience into Conductor, an agent that helps developers build and improve other agents.

The quick pitch
NameCresta
Founded2017
CEOPing Wu
Growth$270M+ raised. $100M+ ARR. Helping organizations like United Airlines, CVS Health, and Marriott deliver exceptional customer experiences

Building enterprise AI agents for customer experience use cases requires understanding the context embedded across a wide range of customer interactions. For example, customers may:

  • Ask for a refund without saying which purchase they mean,
  • Report a billing problem and a login issue in the same message, or
  • Request a refund after the return window has closed.

To respond correctly, the agent may need to check what the customer bought, the refund policy, their account history, or the payment status.

Cresta sees these interactions at volume. Its platform powers customer experience, AI agents that handle conversations on their own, provide real-time guidance for the human agents working alongside them, and surface conversation intelligence that shows the business where to improve.

Building and maintaining customer experience agents requires organizations to make key decisions on operating requirements: what the agent needs to know, which systems it must access, and where its behavior should be flexible or deterministic. Cresta wanted to make that judgment available to more teams without each one starting from scratch.

Conductor is the result: a natural language agent builder that helps teams turn complex business context into production-ready agents. Users describe what they want to build, and Conductor guides the work from a grounded blueprint through implementation, evaluation, and optimization.

Cresta originally built an early version of Conductor using Claude Sonnet and Claude Opus to help internal teams support customer deployments. The open question was whether Cresta could turn that system into a product customers could use to build agents directly within the platform.

To carry out open-ended development work, Conductor uses the Claude Agent SDK as a general-purpose harness to gather context, use tools, write and run code, and adapt based on the results.

“We used Claude Code internally as a dev tool because it was very effective at the software development aspects of building an agent,” said Renjie Li, Engineering Lead for Cresta Conductor. “The Claude Agent SDK gave us a way to use that same agentic development harness programmatically. With Conductor, we’ve connected it with Cresta’s deep conversation intelligence, CX expertise, evaluations, and runtime to give users the agent-building experience we wish we’d had from day one.”

Cresta reports that in early use cases across Cresta and its partners, Conductor cut initial deployment time roughly in half.

A meta-agent that helps build the next agent

Conductor is a self-improving meta-agent built on established best practices for CX agent development. As teams build and refine more agents with it, they capture their own proven patterns, workflows, and expert judgment. This creates a knowledge flywheel that makes future development faster and more consistent.

After launch, production interactions, workflow outcomes, and feedback become new signals for the next improvement.

Conductor helps builders turn what they learned from an agent build into a reusable memory artifact, capturing patterns, business rules, and evaluation approaches. They can then share it as a skill with the rest of the team, so others can build from the same proven practices.

Making the important decisions easier

Writing the first prompt is only one part of building a useful agent. One of the harder calls is where a conversation should stay flexible and where it needs explicit business rules and controlled tool behavior.

"You don't want to go too deterministic, otherwise you create a giant decision tree trying to map out every possible branch… but there are enterprise-critical workflows that you need to make sure work all the time, especially for highly regulated industries with low risk tolerance," said Renjie. "Conductor helps discover and harden those deterministic requirements and the implementation with the flexibility to improve the overall experience."

Conductor draws on historical conversations to help teams identify where a human should stay in the loop and where the model can be given room to adapt. Once those boundaries are set, developers still need to test the deterministic pieces against the requirements they're meant to enforce, and revise those tests as the underlying business rules change.

How Cresta evaluates Conductor

Conductor is measured on how well it builds agents. To that end, Cresta runs Conductor through a set of build tasks:

  • Build a new agent
  • Write a test case for one
  • Change an agent that already exists
  • Perform root cause analysis

Finishing the task is not the only bar. The team also looks at the outcomes, how Conductor got there, and what it used along the way.

EvaluationQuestion it answers
OutcomeDid Conductor produce the requested, usable artifact?
Execution pathDid it use the appropriate tools and required context?
QualityHow does the result compare with a curated reference?
Resource useHow much time and model usage did the task require?

Those same tasks function as a safety net. When a new Claude model is launched or the Conductor framework is updated, Cresta reruns its evaluations. It uses the same tasks and same scoring to identify what improved and what still needs work before anyone commits to the change.

That same evaluation discipline is built into Conductor, which allows its users to check and see if their agents are performing as intended. Conductor turns requirements and edge cases captured during the build phases into tests within its evaluation module.

Teams can then monitor the workflows that need to work every time as policies, connected systems, and conversation patterns change. That gives them a practical way to update an agent as the business changes without losing the reliability of the workflows they have already hardened.

Building Conductor on the Claude Agent SDK

Cresta designed Conductor as the CX-specific control plane for agent development. It brings together conversation data, domain expertise, and development practices, then governs each agent run through policy, observability, verification, and feedback-driven improvement.

The Claude Agent SDK sits beneath Conductor as a general-purpose execution harness. It manages the work of gathering context, calling tools, and writing and running code; Conductor layers Cresta's CX workflows, tools, and domain context on top.

The team evaluated the SDK against the work Conductor needed to perform: tasks with multiple steps, substantial context, and repeated tool use. Its review covered data privacy, tenant architecture, organization-level key distribution, controls, and observability across the implementation.

"Anthropic gives us a strong, general-purpose foundation for agentic software development. That lets us put our engineering investment where Cresta creates the most durable customer value," said Xiangru Chen, VP of Engineering at Cresta.

Putting Cresta's engineering expertise directly in customers' hands

Conductor started inside Cresta, helping its own forward-deployed team learn which development tasks could become repeatable, where context mattered most, and what builders needed to inspect along the way. Its success in that internal work gave the team confidence to bring the same capabilities to customers and partners.

For any team whose product deploys custom agents faster than its engineers can hand-build them, Cresta's approach is a useful reference point: with agents or meta-agents, the work after the initial build is often the hardest part.

See how Conductor turns business context into better agent design, implementation, and ongoing improvement.

Best practices from the Cresta team
Dogfood your productsConductor ran as an internal tool first, and only became a product once its output matched what an engineer with deep AI expertise would build.
Focus on your unique advantagesCresta drew a hard line between the expertise only they could bring (their conversation data and understanding of customer experience) and what they could take off the shelf from the Agent SDK, and refused to build anything on the wrong side of it.
What parts of your agent need to be deterministicHarden the enterprise-critical workflows that can never go wrong and leave the rest flexible, or you won't end up with the interactive agentic experience you want.
Getting to production is the easy partThe initial build is only about 20% of the effort, the other 80% is the testing, optimization, and continuous improvement that follows, so design your tooling around the iteration loop, not the launch.

Transform how your organization operates with Claude

Get the developer newsletter

Product updates, how-tos, community spotlights, and more. Delivered monthly to your inbox.

Please provide your email address if you'd like to receive our monthly developer newsletter. You can unsubscribe at any time.