How Curative is building a national provider network with agents on Claude

Curative’s deal-making agent negotiates 2,000+ provider contracts a week.

  • Product Claude Platform, Claude Code
  • Authors Camy Pearson, Michael Segner
  • Date November 10, 2026
  • Reading time 10 min
  • Share

In our series, How startups build with Claude, we highlight how startups are transforming their industries with AI. In this article, we share how Curative built a hierarchy of agents on Claude to sign provider contracts about 50 times faster than its team did in 2025.

The quick pitch
NameCurative
Founded2020; launched its health plan in 2022
FoundersFred Turner (CEO), Isaac Turner (CTO), Tami Wilson-Ciranna (President)
StackClaude Platform, Claude Code, bespoke claims system
Growth$150M Series B at a $1.275B valuation. 165,000+ members and 1,200+ employers (Dec 2025). 23,000 provider contracts signed with Gwen. 2,000 to 2,400 new contracts a week, up from 2,100 in all of 2025.

Curative sells health insurance to employers, with $0 copays and $0 deductibles for in-network care once members complete a Baseline Visit. Curative didn’t start out in insurance. It started as a lab startup and ended up processing 10% of all US COVID-19 tests according to their internal estimates. As a result, they started working with nearly every insurer in the country.

Its British founders, used to a system where patients don’t pay for care, saw inefficiencies and set out to build a payer focused on prevention. They realized they had significantly underestimated how hard building a national network would be.

“Sometimes naivety is good in startups, because you don’t know that it’s impossible. And then along the way you figure out a way to make it not impossible,” said Curative CEO Fred Turner. “Last year we signed 2,100 contracts, twice as many as we did the year before, but at 2,000 a year, we realized it would still be a 30-year build. There is a reason there are only a handful of national networks and they were all built about 30 years ago.”

Curative needed to accelerate contract signings, but hiring alone couldn’t close a gap that size.

Their solution: Gwen, an agent that works one provider deal from initial outreach to signature, surrounded by smaller agents that review its rates, check its messages, answer its questions, and escalate to humans for non-standard pricing.

Diagram of Gwen, Curative’s provider deal agent on Claude Opus, showing what it reads, the actions it takes, and the Haiku judge, Sonnet rate reviewer, and person who check its work.

Here is how they built it and what broke along the way.

Gwen: the provider contracts agent

Gwen works both inbound and outbound leads. Each run of Gwen handles a single provider, mostly on Claude Opus, so nothing from other deals influences it.

For example, if a practice fills in the form on Curative’s website, Gwen will research the practice and reply with proposed rates based on a purchased claims data set and price-transparency files payers are now required to publish. Gwen will show providers these market rate data to help with negotiations.

The rate reviewer runs on Sonnet. When Gwen wants to exceed its standard rate template, it writes out why, and the reviewer decides whether the rate makes sense.

“For a long time there was a big approval queue where Gwen had to get rates approved if she wanted to go a certain amount above the template, but we relaxed over time. Having a second agent review rates worked better than just giving Gwen more authority,” said Fred.

The Sonnet rate reviewer clears about two-thirds of Gwen’s requests and then anything non-standard goes to Fred for approval.

“The requests I see are from a big medical group or someone with a weird request that would come to me even if this wasn’t an agent-led motion,” said Fred.

Outbound deals take more persistence, because practices are busy. Some providers’ replies come after the fourteenth email and the ninth fax.

Line chart of the running total of provider contracts closed by Gwen, from March to October 2026, rising past 23,000, with fax added on July 24, 2026.
Image used with permission from Curative.

A judge, which runs on Haiku, reads every communication before it’s sent. Curative added it after Gwen copied providers on internal notes about how high it could go. A blocked message comes back with the reason, so Gwen can rewrite it and try again.

Each contract takes about 20 million tokens to complete, roughly a tenth of the original cost. These efficiencies enable one of Curative’s core strategies: signing smaller providers that have often been overlooked by larger networks.

“The agent will happily give you the same level of attention whether you are a large hospital system or if you’re a solo provider,” Fred explained. “From that agent’s perspective, this provider is its only focus.”

During negotiations, Gwen checks practice redlines against Curative’s policy document, then writes Python to merge both sides’ changes into a final document.

From form to signature, the process can be as quick as an hour. Once the contract is signed, a separate credentialing agent checks the provider’s licenses, and agents load the provider’s data and contract so claims can price against it.

Curative’s contracting team has grown from 45 to about 55 people since Gwen launched, each about 2.5 times as productive. They hand Gwen cold outreach and paperwork and take over warm leads by phone. Curative pays its contracting team on Gwen’s deals too, so people and agents share one target.

“People’s work becomes more about the relationship and less about paperwork,” said Fred.

Fred also believes faster contracting helps small practices stay independent. “If you start a medical practice and it takes three months to get in network and credentialed, you’re just not getting paid for three months,” he said.

Gwen is not Curative’s only agent. Brad, another Opus-based agent, helps sell Curative’s plan to employers, mainly through brokers. Brad follows up with brokers on each quote and helps underwriters move faster by pulling employee data out of the spreadsheets underwriters used to scrub by hand.

Using human-agent teams, Curative can now answer emailed or faxed claims disputes in under 30 minutes, with a letter specific to that claim. “Claims dispute responses used to take about 90 days and now take under 30 minutes by email or fax,” said Fred. “Most payers use a set of templates that are mail-merged together. That leaves a provider deeply unsatisfied, because usually the template doesn’t actually explain what’s going on. Now providers get a customized letter that explains the specifics of the individual claim, what’s happening, and why.”

All of their agents sit on bespoke claims, prior authorization, and finance systems that 13 engineers rebuilt this year with Claude Code. The team had once sized building a claims system alone at 100 engineer-years.

“We’re not trying to plug [these agents] into a claim system,” Fred said. “The claim system is Python running in AWS, and it has an MCP and it has an API, and Claude wrote it, so it understands it.”

What Curative learned from building agents that negotiate with people

Here’s what the Curative team learned about how to build agents that negotiate with people.

  • Start with one general tool. “We started off with, ‘Oh, we’ll have tools,’ and that doesn’t work that well, because redlining is quite complex,” Fred said. “What we found works best is that the model just has one tool, which is run Python, and it does all the redlining with a docx library. It works beautifully.”
  • Meet people on their channel. A fax tool more than doubled Gwen’s win rate. Many providers now handwrite on a printed fax and fax it back. “It’s meeting people where they are,” said Curative CTO Isaac Turner. “Yes, they have email, but really they’re comfortable in fax.”
  • Keep each run isolated. One Gwen run sees one provider and keeps no memory across deals. Brad, Curative’s sales agent, does keep memories, which works but needs care. “You can end up making notes that are wrong and then get into these doom loops, where it has a bad memory that can never be cleared,” Fred noted.
  • Improve the system from outside the run. Every few days, Fred gives Claude Code the same prompt: sample the last 10,000 runs, flag anything weird, and open a PR to fix it. “The improvement loops come from running Claude Code over lots of historic conversations and asking how could this have gotten better,” he said.
  • Experiment away from PHI first. For a long time Gwen was barred from protected health information (PHI), so early mistakes were in lower-risk settings. Where agents touch PHI now, back-end controls limit what enters a conversation, and agent activity is logged for audit. “We learned how to do it there and then transferred it over into PHI land,” said Fred. Signing Business Associate Agreements (BAAs), the contracts HIPAA requires before a vendor can handle PHI, has gotten easier too. “Anthropic especially has been very good about getting HIPAA-compliant versions of the latest services out very quickly,” said Isaac. “We’ve been able to onboard these new technologies very quickly despite it being regulated.”
  • Watch what the agent starts doing on its own and make sure it matches your risk profile. When providers asked for a flyer to share internally, Gwen made one with its Python tool, with no policy telling it to. When a front desk turned away a member at an in-network practice, Gwen asked the office to train its staff, then checked that the member got in.

Where Curative is going next

Next, Curative plans to bring agents to care navigation, extending the reach of the 130 people who guide and coach its members.

Fred expects agents on the provider side too. A large share of claims disputes already appear to be written by agents, and he hopes providers will use agents to negotiate contracts. “There’s a clearing price, and the faster you find the clearing price, everybody can get on with providing care,” he said.

Best practices from the Curative team
How much authority should an agent start with?Less than you think it can handle. Gwen began with a human approval queue for any rate above the template. Curative loosened the limits in steps and for more deterministic decisions, then added the rate reviewer, with Fred still approving what it doesn’t clear.
What happens when the agent gets it wrong?Plan for it, and compare it with the alternative. “The bar isn’t perfect,” Isaac said. “The bar is, if you had a thousand people signing contracts, how many mistakes would they make that you regret?”
How do you audit hundreds of thousands of messages?Log everything, put a judge agent on every outbound message, and have Claude Code sample the runs.

Start building with the Claude Platform today.

Transform how your organization operates with Claude

Get the developer newsletter

Product updates, how-tos, community spotlights, and more. Delivered monthly to your inbox.

Please provide your email address if you'd like to receive our monthly developer newsletter. By submitting, you acknowledge the Anthropic Privacy Policy(opens in new tab) and can unsubscribe at any time.