How Datadog built a “universal machine tool” for Claude Code

Datadog has an agent write specifications for a deterministic kernel to write application code.

‍

  • ProductClaude Code
  • AuthorMichael Segner
  • DateJuly 21, 2026
  • Reading time4 min
  • Share

Agents, mechanization, and industrialization

All of Datadog's engineers use AI coding tools for production code, and Claude Code drives at least two-thirds of that. With Claude Code, they generate personalized flows in their software development lifecycle in four distinct categories:

  • Targeted changes: dozens of gnarly bug fixes, performance optimizations, and bridges to existing services.
  • Large refactors: refactoring a custom protobuf parser in three days as well as rewriting a metrics control from FoundationDB to Postgres in under three months.
  • Replacing large parts: new sharding algorithms and autoscaling redesigns.
  • Building entire systems: replacing MongoDB with Postgres, BYOC control planes, and ingestion pipelines from scratch.

As work flowed across this map, however, they saw it became more complex to generate on one axis and more ambiguous to verify on the other.

The flow problem

For engineers, flow used to mean a direct relationship between intent and code. You understood the problem, wrote the code, tested it, reviewed it, shipped it, operated it, repeated. With agents, the abstraction is changing rapidly.

“You're no longer writing the code; you're shaping the work. You're deciding what the agent should see. What tools it should have, what success means, how failure should be detected…It's like everyone's promoted three levels up into the management chain, which they didn’t sign up for because they're engineers,” says Sesh Nalla, VP of engineering, Datadog.

With approaches like Claude Managed Agents, Datadog’s sessions run longer, sometimes for days. Each agent invents its own tools, its own glue code, and its own conventions. The agents become significantly more useful, but need humans to bridge the gap between agent execution and tools designed for humans.

Machine tools are the jigs, fixtures, gauges, and mills you see in manufacturing. They produce precise, repeatable parts that you assemble into larger, more complex machines like engines, aircraft, nuclear reactors, and lunar landing modules. They were the breakthrough of industrialization as parts became composable, inspectable, and replaceable.

Temper is what Sesh describes as Datadog’s attempt at a universal machine tool for agentic systems. In other words, the smallest kernel required for agents to build what they need in a safe and precise manner.

“This is the point where I felt we needed something more structural,” says Sesh. “If agents are going to build and operate large parts of our systems, of our databases, which are mission critical, they need the equivalent of this machine tool concept. Temper is that machine tool for Datadog.”

The road to Temper

Mechanization means agents are doing more of the work now. And industrialization means work becomes repeatable, verifiable, controllable, and scalable. At Datadog, this didn’t happen all at once: the path to Temper led through three other projects, Courier, BitsEvolve, and Helix. Each one exposed the bottleneck for the next, and enabled them to grow their ambition.

In 2024, they introduced Courier, a distributed queuing system. It took them one year to build completely by hand and from scratch.

“The difficulty was not building the parts; it was making the interactions between them observable, testable, and verifiable,” says Sesh. “So we were rigorous with formal modeling and simulation… identified the parts where mistakes would be expensive or hard to reverse, and raised the rigor [there].”

In September 2025, they built BitsEvolve, a closed-loop evolutionary optimization harness. A council of models generates code variants. A cascade of benchmarks, tests, and production observability decides what survives.

“This was the first glimpse for me that parts of software could be cultivated like living organisms — grown through variation with feedback, and adaptation,” says Sesh.

The catch: evolution is only as good as the environment it adapts within, and BitsEvolve’s bottleneck was this feedback loop. Then they built Helix, a Kafka-comparable streaming service. Claude Code did most of the construction with one human steering it.

“To our disbelief, in a few days we had a fully functional Kafka comparable system,” says Sesh. “[It was quick to build] and we started shadowing it and we saw opportunities where it could be 2x to 5x cheaper.”

Getting it to production, though, took a lot more mileage: the operational hardening only earned over time and by more than one person and this is still in the process of rolling out.

“The bottleneck moved again where agents could build large parts of the system…but then humans still have to coordinate to ship the work to production through tools and mechanisms built for humans,” says Sesh.

Datadog needed a way for agents to build their own tools in a verified, policy-driven runtime environment. That runtime was Temper.

Temper

Agents can produce code faster than any team can review by hand, but they can make mistakes.

For Sesh, that gap between what an agent generates and what passes verification is where the failure modes accumulate. However, simply wrapping an agent around a traditional codebase treats this as a throughput problem without closing the verification gap itself.

Temper reverses this equation: instead of producing application code, agents produce specifications. The kernel reads each specification, verifies it through four layers of analysis, and deploys the running system the specification describes. Because the specification is both the artifact that gets proved and the artifact that gets executed, there is no drift between what was verified and what is running.

“Temper changes the center of the system. The agent no longer needs to keep inventing disconnected tools for every local need. Instead, it produces precise descriptions as specifications of the intent and problem domain. It is a machine tool in the same sense that a jig or a CNC machine, where you give them specifications of what your screw threading needs to be. It's extremely repeatable. You can run them and you can build aircraft and complex things like that with them,” says Sesh.

So in this case, the agent does not improvise the final mechanism each time. It can produce a precise description and iterate with Temper (or a Temper-like mechanism) to make something work first and then later turn that into something repeatable, checkable and reusable so you could actually build a software factory around your code base.

Each capability is described by three contracts:

  • Behavior: the states, the transitions, the preconditions, and the safety properties that must hold.
  • Data contract: the entity types, their properties, and the actions each type supports, published in machine-parseable form so an agent can discover the full API without documentation.
  • Authorization: default-deny, scope-based approval, with denials recorded as pending decisions a human can approve and hot-load into the policy engine.

Every spec passes four independent layers before the kernel will load it. Symbolic reasoning proves each guard is satisfiable and each invariant is inductive. Exhaustive state exploration visits every reachable state.

Deterministic simulation runs the actual production code path with seeded fault injection — drops, delays, reordering, crashes — so failures reproduce exactly under the same seed.

Randomized property testing runs about a thousand pseudorandom action sequences and shrinks any violation to a minimal counterexample. On a small spec, the whole cascade runs in well under a second.

The dark factory for Helix

Simon Willison popularized the term dark factory, a software process where agents keep working without humans on the virtual factory floor. In the Helix dark factory, Temper plays three roles.

It is the agent control plane for managed agents — sessions, roles, work queues, lifecycle. It is the tool-builder layer, letting agents bridge SDLC tooling (Git, CI, deployment) with small Temper apps. And it is the Helix control API, the lifecycle surface around the data plane that exercises the workload.

“The surprise was it started to feel more general than agent infrastructure. A lot of software, if you squint, is just control logic around database APIs: state, policies around mutation, lifecycle transitions, integrations with external systems. Temper could be universal in a sense that it can be applied to any software that has the shape I described,” says Sesh.

Why not just build a CRUD app?

“Claude Code can [build a CRUD app in TypeScript or Python] very well. However, in normal CRUD apps, the control logic is spread across routes, database constraints, service code, background jobs, and documentation. It may have good tests and coverage, but the operational mode, which generally takes the form of a state machine, is implicit in the codebase,” says Sesh.

“Temper makes that state machine explicit. The agent produces a precise description, not arbitrary code. The compilation step is outside the LLM, the same way you hand Rust code to the Rust compiler. The transition table is data, not spaghetti control flow buried in service methods. Agents can change it dynamically, with safety, and hot-reload it without going through CI,” he explains.

Where this is going

The idea behind Temper is that each artifact should be small enough to fit in your head. High-assurance software like aviation and financial systems has been built this way for decades, but the cost of achieving that rigor with humans was too high for general software until agents entered the picture.

The industrial revolution became possible because machine tools made parts composable, inspectable, and replaceable, so we could build ever-larger and more complex machines.

“If agents can build software autonomously inside factories with this kind of discipline, maybe we don't need to stop at dark factories. Software built this way starts to feel like an organism we can grow, cultivate, and evolve through feedback, selection, and adaptation,” says Sesh.

Best practices from the Datadog team
Is your real bottleneck generation or verification?Assume verification. Agents already produce code faster than any team can review; the gap between what's generated and what's proven is where the failure modes pile up. Invest there, not in more throughput.
What should the agent actually emit?Specs for control logic (not code), and proof carrying for arbitrary code. Put compilation and proof outside the LLM — hand the spec to a deterministic kernel so the artifact that gets verified is the artifact that runs.
Is your control logic explicit, or scattered across the codebase?Pull the state machine out of routes, service methods, and background jobs and make it data: a transition table an agent can read, modify, and hot-reload under policy.
Can a human hold each artifact in their head to comprehend?If not, you're back where you started. Keep every generated piece small enough to reason about.

Watch the full session for a live demo and deeper discussion of how Datadog built Temper, a constrained framework that turns one-off agent tools into secure, reusable components that compound across sessions and teams.

‍

Transform how your organization operates with Claude

Get the developer newsletter

Product updates, how-tos, community spotlights, and more. Delivered monthly to your inbox.

Please provide your email address if you'd like to receive our monthly developer newsletter. You can unsubscribe at any time.