How enterprises are building AI agents in 2026

How are organizations deploying AI agents today—and what's in store for tomorrow? We surveyed over 500 technical leaders across industries to find out.

  • Category Insights
  • Date December 9, 2025
  • Reading time 5 min
  • Share

AI agents have moved from experimental to an essential part of an organization’s tech stack. But how are enterprises actually using them?

In partnership with research firm Material, we surveyed over 500 technical leaders across industries and company sizes to understand how organizations are deploying agents today and where they see opportunity ahead.

The findings show a clear pattern: organizations are shifting from simple task automation to complex, multi-step workflows that span teams and business functions.

What the data shows

More than half of organizations (57%) now deploy agents for multi-stage workflows, with 16% running cross-functional processes across multiple teams. In 2026, 81% plan to tackle more complex use cases, including 39% developing agents for multi-step processes and 29% deploying them for cross-functional projects.

Coding leads adoption. Nearly 90% of organizations use AI to assist with development, and 86% deploy agents for production code. Organizations report time savings across the entire development lifecycle: planning and ideation (58%), code generation (59%), documentation (59%), and code review and testing (59%).

But the impact extends beyond engineering. Data analysis and report generation (60%) and internal process automation (48%) rank among the highest-impact use cases. Looking ahead, 56% plan to implement agents for research and reporting over the next year.

Perhaps most notably, 80% of organizations report their AI agent investments are already delivering measurable economic returns.

What this looks like in practice

The organizations seeing results are treating agents as a core part of their infrastructure, not experiments.

Thomson Reuters uses Claude to power CoCounsel, their AI legal platform. Lawyers who once spent hours manually searching through documents can now access 150 years of case law and 3,000 domain experts in minutes.

Cybersecurity company eSentire compressed expert threat analysis from 5 hours to 7 minutes, with AI-driven analysis aligning with their senior security experts 95% of the time. In healthcare, Doctolib rolled out Claude Code across their entire engineering team, replacing legacy testing infrastructure in hours instead of weeks and shipping features 40% faster.

The retail sector is seeing similar gains. L'Oréal achieved 99.9% accuracy on conversational analytics, enabling 44,000 monthly users to query data directly instead of waiting for custom dashboards.

The path forward

The question for leaders in 2026 isn't whether to adopt AI agents but how to scale them strategically. The data points to three primary challenges: integration with existing systems (46%), data access and quality (42%), and change management needs (39%).

Nine in 10 leaders report that agents are shifting how their teams work, with employees spending more time on strategic activities, relationship building, and skill development rather than routine execution.

This transition requires purpose-built infrastructure: models optimized for coding and enterprise workflows, frameworks like the Agent SDK, and tools like Claude Code that help teams move from prototype to production faster.

We're also finding that while coding has been the proving ground for AI agents, it's just the beginning. As agents expand into research, customer service, financial planning, and supply chain operations, the organizations that build expertise now will capture disproportionate value as the technology matures.

Read the full 2026 State of AI Agents Report, here.

Transform how your organization operates with Claude

Get the developer newsletter

Product updates, how-tos, community spotlights, and more. Delivered monthly to your inbox.

Please provide your email address if you'd like to receive our monthly developer newsletter. You can unsubscribe at any time.