How healthcare organizations use Claude Tag

How Insight Health, Tennr, and Medallion are building human-agent teams with Claude Tag.

  • ProductClaude Tag
  • AuthorsCamy Pearson, Maria Howe, Araba Koomson
  • DateSeptember 14, 2026
  • Reading time11 min
  • Share

Healthcare organizations are using Claude Tag (beta), which brings Claude into Slack as a teammate, to help them triage production alerts, maintain internal tools, and answer questions about payer rules. While Claude Tag isn't yet covered by Anthropic's Business Associate Agreement, several healthcare organizations are using it today in channels and with connectors that never touch protected health information (PHI).

Mention @Claude in a channel and it reads the thread, uses the tools you've connected, does the work, and reports back. It remembers what happens in each channel, so long-running work never needs re-explaining, and it can watch a channel and step in on its own when you let it.

Admins decide where Claude Tag works and what it can reach, so healthcare teams can keep Claude Tag out of channels and systems that hold PHI:

  • Claude Tag can be off by default and enabled only in approved channels, with DMs disabled and connectors scoped per channel.
  • Claude Tag doesn't read all of Slack – instead, it only sees what a workspace member sees. While it can read the public channels of the workspace and search them by keyword, it doesn’t have access to private channels it hasn’t been invited to.
  • Access bundles let a team connect data sources like its codebase and issue tracker in one channel while the EHR, clinical systems, and patient communications are inaccessible. Learn more about Claude Tag’s agent identity access model and its full architecture in the security and data handling docs, and you can read more about best practices for healthcare organizations, here.

Enterprise organizations that activate Claude Tag and link it to GitHub receive $25,000 in Claude Tag credit ($2,500 for Team organizations with 10+ seats); note that these credits expire October 1, 2026. See the credit details, here.

Here’s how Insight Health, Tennr, and Medallion are using Claude Tag to build human-agent teams today.

Running incident response at Insight Health

Insight Health builds MagicDocs, an AI referral coordinator for specialty medical practices. MagicDocs reads inbound patient documents (faxes, referrals, prior-authorization requests, labs, and medical records), extracts the clinical details, matches each document to the right patient, and writes structured data into the EHR. The company serves 1,100+ practices across 56 specialties.

As Insight Health's customer base has grown, production alert triage has eaten into time its lean engineering team would rather spend on higher-value work. So for the past three months, the company has run Claude Tag in its PHI-free engineering and support channels, where it investigates production alerts, files and de-duplicates tickets, reviews PRs, and carries context from one thread to the next.

In their high-volume production alerts channel, they’ve paired Claude Tag with a second agent, Zeus (built by Insight Health on the Claude Agent SDK), to take an incident from first notification to a tested fix. The two agents have deliberately different access: Claude Tag sees the codebase and Linear, so it knows the code patterns and ticket history; Zeus runs on the company's BAA-covered Claude API organization, so it can query production data, masking PHI before the data reaches Slack. When an alert arrives, the agents investigate it–querying production data, checking it against the code and recent deploys, and comparing it to past tickets–all while reporting on their progress in the Slack thread. Once they identify the root cause, they open a draft PR and monitor the tests, and finally an engineer reviews and merges. Claude Tag's channel memory is valuable here: it recognizes a new complaint as a known issue with a fix pending, recalls investigations from weeks earlier, and follows standing instructions unprompted.

"Everyone in the Slack channel sees both agents' reasoning and how they divide the work," said Saran Siva, Insight Health's co-founder and CTO. "That transparency builds trust and teaches the team how to get the most value out of the agents." Since Claude Tag went live, 97% of alerts in Insight Health's critical alert channel have closed without an engineer having to step in, freeing the team to focus on core product work.

Beyond incidents, the Insight Health team uses Claude Tag for hiring, vendor negotiation prep, contract reviews (checking terms against call transcripts), and general business operations.

Maintaining internal tooling at Tennr

Tennr is a patient orchestration platform that helps providers get patients into the right care setting faster by automating the intake, documentation, authorization, and scheduling work that otherwise stalls care. Claude Tag lives in its internal tooling, and helps non-technical teams set up and maintain custom internal applications.

At fast-growing companies like Tennr, internal tools die as fast as they are built because nobody has the bandwidth to maintain them. In July 2026, Tennr took a different approach as it built internal tools. It launched recruiting.tennr.com, an internal offer presentation portal built in Claude Code, and made Claude Tag its primary maintainer through a dedicated Slack channel. Now the people who actually use the tool (recruiters, People team members, hiring managers, and RevOps) @-mention Claude with requests in plain language English, and Claude ships the code change, deploys it, and reports back. They can iterate on the tool directly, without pulling engineers off product work.

In roughly a month, the team shipped 15+ tickets this way: a benefits deep-dive section built from an uploaded PDF one-pager, a "Sign your offer here" banner linking to Dropbox Sign, target bonus fields, and self-service admin controls. When a publicly exposed copy API was flagged, Claude locked it down the same day. When an Ashby import bug kept resetting equity on live offers, Claude fixed the bug and propagated the corrected values. When a separate bug briefly showed candidates variable comp incorrectly, Claude posted a channel-wide notice with the affected window and remediation without being asked. It also wrote the onboarding documentation and handles permission management for the tool.

The team taught Claude its own ops conventions in-channel, including an emoji status legend, and a ticket format with numbered tickets, requester, commit link, screenshots, and a live test link. Claude adopted them going forward. Recruiters were filing what amounted to engineering tickets in natural language, sometimes just a screenshot, and getting production changes back within the hour. "Claude Tag is what makes internal tooling viable at all," said Abe Griffiths, Tennr's VP of Business Operations and Strategy. "With Claude as the steward of the tool via a Slack channel, the people who actually use the tool can iterate on it directly, without pulling engineers off product work."

Rollout was quick because the groundwork existed. Tennr only allows PHI in a limited set of private channels, so adding Claude Tag broadly didn't introduce a new data problem. What made Claude Tag easy to say yes to was per-channel scoping.

"In the offer tool channel, we want Claude to be proactive: fix problems, modify code, skip PR reviews, and ship," Griffiths said. "That posture would obviously be wrong for, say, a Product or Eng channel where Claude's role is closer to info gathering or keeping us organized. Being able to draw those lines channel by channel meant we could give Claude real autonomy where it's low risk without granting it everywhere."

Accumulating payer expertise at Medallion

Medallion automates provider credentialing, licensing, and payer enrollment for healthcare organizations. Much of that work depends on arcane, undocumented rules: which payers require a minimum number of credentialed providers before a group can enroll, state-specific regulations, and dozens of similar questions engineers need answered before they can codify a process into the product. Historically, those answers lived with a small group of in-house healthcare domain experts, creating an ongoing human bottleneck for core product development decisions.

Claude Tag now sits in that loop and breaks the knowledge silo. When an engineer asks a payer-rules question in Slack, Claude Tag answers from past expert responses, historical data, and unstructured internal resources. The expertise accumulates in the channel instead of in one person's head.

"When it isn't confident, it tags in the right expert, and their response becomes the basis for future answers on related topics," said CTO Armaan Sarkar.

What made them comfortable rolling out Claude Tag? Sarkar points to picking the right PHI-free workstreams, expert review, and automated validation. Claude Tag operates at the policy level: the questions are about payer rules and process, not individual patients or providers. It doesn't answer alone: experts provide oversight and corrections, and every exchange happens in a Slack channel anyone at the company can audit. And the outputs get checked downstream, since Medallion's systems use these policies to take actions that are audited and validated on their own.

Getting started

The teams above all started in the same place: engineering, product, ops, or recruiting channels, with one or two connectors, working in open threads rather than DMs so the whole team could review and pick up context.

Review the Claude Tag best practices for healthcare organizations, here, then start with one channel. Turn Claude Tag on for an alert or support-engineering channel, connect GitHub, and let the team work with it for two weeks before widening the allowlist.

Get started with Claude Tag.

Transform how your organization operates with Claude

Get the developer newsletter

Product updates, how-tos, community spotlights, and more. Delivered monthly to your inbox.

Please provide your email address if you'd like to receive our monthly developer newsletter. You can unsubscribe at any time.