Securing the frontier: How JetBrains evaluates and deploys Claude Fable 5

JetBrains Agent Systems CTO Vladislav Tankov on how the company evaluates frontier models against its private repositories, when his team reaches for Claude Fable 5, and why he treats safeguards and data retention as central to working with them.

‍

  • DateAugust 13, 2026
  • Reading time7 min
  • Share

JetBrains builds the tools developers use worldwide, from IntelliJ IDEA and PyCharm to the Kotlin programming language, serving more than 12.5 million active users and 88 of the Fortune Global 100. Vladislav Tankov, CTO at JetBrains, spoke with Anthropic about how his team evaluates new models, decides when to use Claude Fable 5, and thinks about data retention and safeguards when working with frontier models.

How has frontier AI changed for JetBrains in 2026?

I've been with JetBrains for 10 years, and we were among the very first customers of LLM providers. Over the last year, we moved from having AI skeptics among our customers and inside the company to seeing that AI is here to stay. It's a big and foundational change in the technology industry. Literally every skeptic in the company has changed.

How do you evaluate new models and decide when to use them?

We're a coding company, so we have a big evaluation pipeline: large eval sets on private repositories, including our monorepo. We take a close look at whether a model lives up to its benchmark scores on real work—some models are tuned to score well on public benchmarks but fall down on actual tasks. With a private repository, that's a lot easier to check. We also keep leaderboards for best quality, best cost per task, and fastest model. While Claude Fable 5 is more expensive per token, its cost per task is lower in some cases, particularly for more complicated, long-running work.

How did Claude Fable 5 score on your evals relative to previous models?

Claude Fable 5 is both more accurate and more efficient than prior models. It posted the best Python pass rate in our suite at 44.3%, against 28.2% for Opus 4.8, a 16-point jump. In a head-to-head comparison, Claude Fable 5 solved 18 Python tasks that Opus 4.8 missed and lost only 2. Its answers are also more trustworthy: when its code ran, it passed our tests far more often than either Opus model. That matters because code that runs but produces wrong answers is the most expensive kind of failure to catch.

The efficiency story is just as interesting. Claude Fable 5 needed about 22% fewer steps than Opus 4.8 to reach a solution, so it gets to working code with less trial and error. It also spends its effort in the right places. On Java tasks, Opus 4.8 repeatedly tried to pull in outside resources that almost never help in our environment, while Claude Fable 5 skipped that entirely and worked with the code in front of it. It shows better engineering habits more generally.

When do you use Claude Fable 5 over other models?

Opus is seen as a workhorse: you can be very sure it will do the work. You go to Claude Fable 5 when you really need good reasoning, when you almost need a partner, and you're not sure yourself how to do the thing. For example, one of our tech leads decided to implement a rich text editor component we had attempted a few times over the years, and Claude Fable 5 almost one-shotted it.

Another popular Claude Fable 5 use case is long-running agentic-coding experimentation. We provide an agent running Claude Fable 5 with specifications (in the form of text and images) and make it implement sophisticated IDE-like apps. The interesting thing here is that specifications can also be generated by the agent, based on the existing app. Joining these two components allows us to rewrite the app from one runtime, framework, or language to another in a nearly black-box setup.

How are you thinking about safety and data retention with today's frontier models?

We're not a company trying to create the safest model ourselves. We expect that the red teaming and everything else done on Anthropic's side is enough to believe the model is safe. Then we take a systematic approach to deployment, where we can guarantee safety: creating the infrastructure and the safety net around the model and the harness, rather than tweaking the model itself.

Security is also one of our biggest Claude Fable 5 uses. We run white-box testing against our own products to find vulnerabilities, and our security team is preparing for the fact that not only are we running the model—people outside the company will be running Claude Fable 5, or similar-class models, to probe for vulnerabilities across all of our products. Since we serve large enterprises in regulated industries, it's important for us to be prepared. Claude Fable 5 supports our work rather than blocking.

So it's a tight balance: the less aggressive the classifier is on your side, the more vulnerabilities someone will find in our products—including ones nobody knew about.

And it's no secret: we'd prefer zero data retention. But I don't see any other way for you to understand what was asked and where a classifier may have worked incorrectly. As long as reviews are only to investigate the most serious cases flagged , I'm okay with it. I think it's a fair tradeoff for access to frontier intelligence that allows my team to do their best work.

What's next on JetBrains's AI roadmap?

We expect the underlying models built by the LLM providers to keep getting more capable. What matters now is a kind of cockpit for software development: a space in which agents and people collaborate, and where people can manage the development process.

For JetBrains, it’s a big transformation. We see an opportunity to build the next generation of products across the agentic software development lifecycle that powers that cockpit. Developers will get more and better code shipped with agents, non-technical roles will have a larger role in software creation, and organisations will get the governance and clarity on the return on investment they need.

Get started with Claude Fable.

Transform how your organization operates with Claude

Get the developer newsletter

Product updates, how-tos, community spotlights, and more. Delivered monthly to your inbox.

Please provide your email address if you'd like to receive our monthly developer newsletter. You can unsubscribe at any time.