How Kepler built verifiable AI for financial services with Claude

Inside a platform that indexes 26M+ SEC filings, earnings call transcripts, IR presentations, consensus estimates, and private data across 14,000+ companies and 27 global markets, and how the team behind it built AI that validates every number to the exact filing, page, and line item.

  • Product Claude Platform
  • Date April 30, 2026
  • Reading time 9 min
  • Share

In our series, How startups build with Claude, we highlight how startups are transforming their industries with AI. In this article, we share how Kepler built a trust and verification layer for AI in financial services.

The quick pitch
NameKepler
Founded2025
FoundersVinoo Ganesh (CEO) and John McRaven (CTO)
StackAWS, Rust, Python, containers for orchestration
GrowthIndexed 26M+ SEC filings, 50M+ public documents, 1M+ private documents, and 14,000+ companies across 27 global markets in less than three months.

Financial firms operate in a heavily regulated environment where reporting has to be auditable and accountable. Every figure in a regulatory filing, deal pitch, or research report needs to be verifiable against source documents.

The tools the financial industry has traditionally relied on can pull data, but they still require analysts for that verification process. An analytics system can’t interpret a freeform question, decompose it into steps, or work out that a single metric requires pulling three different line items across specific fiscal periods. AI systems can do that interpretation, but they handle it in the same step as the computation, so the numbers they produce are generated by the model, which can make mistakes.

Vinoo Ganesh and John McRaven spent years at Palantir building data systems for defense, energy, and financial firms. That work shaped how they think about trust in environments where answers must be verifiable. Before founding Kepler, they spoke with 147 financial firms, including private equity, hedge funds, and investment banks, and heard the same thing at nearly all of them: everyone wanted to use AI for research, but nobody trusted the output. As one managing director told them, "How am I supposed to trust something I can't audit?"

The duo’s answer was to build deterministic infrastructure that serves as a trust and verification layer for AI. That infrastructure, together with Claude as the reasoning and interpretation layer, powers Kepler Finance: a research platform for financial services used by analysts to ask questions in plain English and receive instantly verifiable answers.

Handling long, multi-step tasks and flagging ambiguity

Financial analysis involves complex, multi-step calculations, dense data, and overloaded terminology, and has no tolerance for error. With that in mind, Kepler needed a model that could hold a long plan together without drift and flag ambiguity.

For example, if an analyst asks for a company’s inventory days outstanding over the last eight quarters, the model needs to figure out what the answer needs: the right formula, correct fiscal periods, and any restatements that might affect the numbers.

The team benchmarked across all frontier models. They found that on straightforward queries, models performed comparably. But when it came to long, multi-step plans with interdependencies, all but Claude started taking shortcuts or losing track of constraints by the fourth or fifth step. "On our workloads, Claude was the model that consistently held the plan together," Ganesh says. “Other models would start strong and then quietly drop a constraint by step five.”

The clearest difference was how each model handled uncertainty and kept humans in the loop. For example, in situations where one term can have two different meanings, most models picked one meaning and kept going. Claude stopped and asked the analyst to decide. "That behavior matters more than any benchmark score," Ganesh says. "One wrong assumption early in a financial analysis breaks everything downstream."

Engineering the context around Claude

The Kepler team found that Claude produced better results when given precisely defined tasks enhanced with structured domain knowledge, definitions, and hard boundaries on what to resolve versus what to escalate. "In finance, the model can’t be the whole system. We treat it as one stage in a pipeline whose job is to hand the model exactly what it needs to succeed at exactly that stage," says McRaven. “Prompt engineering optimizes a call while content engineering optimizes the system around it.”

The team built deterministic execution environments that Claude can invoke for every operation that needs to be provably correct, such as computing a ratio or resolving a fiscal period. They developed a proprietary ontology that maps financial concepts to precise definitions and formulas, customizable on a per-use basis. Security and access control restrictions are enforced at every step, governing which data sources each user can pull from. On top of this, they built recurring, customizable skills for the most common workflows in their pipeline, such as enterprise value calculations across complex capital structures (e.g. handling preferred shares, convertibles, and minority interests) and segment revenue waterfall reconciliation across reporting period changes. These skills coordinate between deterministic and nondeterministic stages and are idempotent by design: the same input will always generate the same output.

Next, they decomposed their workflows into a multi-stage pipeline, matching different Claude models to different stages: Opus 4.7 for complex reasoning like decomposing intent, resolving ambiguity, and producing structured execution plans, and Sonnet 4.6 for higher-throughput stages where tasks are more constrained. They also trained their own specialized models for recall (some use Claude as the foundation, some are proprietary to Kepler), scoring 94% accuracy on tasks like mapping financial statement labels to standardized taxonomy codes, compared with the 38-46% accuracy achieved by other models.

The team tests every prompt change, model upgrade, and context modification against thousands of cases before going to production. They’ve built automated evaluation pipelines that compare Claude's output against known-correct answers at every stage, checking both the structured plan and the final computed result. When a test fails, they can trace whether the issue was in Claude's reasoning, the context provided, or the downstream execution. When Anthropic ships a new model version, Kepler benchmarks it within hours and knows exactly which stages improve, which regress, and which need prompt adjustments.

Scaling with Claude

Kepler Finance has indexed more than 26 million SEC filings across 14,000+ companies, 50M+ public documents, and 1M+ private documents spanning 27 global markets. Claude makes that volume of unstructured data usable, interpreting questions against the entire corpus and reconciling differences in terminology across companies and time periods. Kepler's retrieval layer then pulls figures from verified SEC filings, computes the result, and assembles the results into the desk's Excel template, where with a single click analysts can trace each number back to its exact line item highlighted in the source document.

The separation between Claude's reasoning and Kepler's deterministic infrastructure lets a small team build at this scale. Claude handles the interpretation layer that would otherwise require many domain-specific NLP engineers and Kepler's infrastructure handles the rest. New capabilities that would take a large team months to ship can be built in weeks because the architecture is modular: the team improves the reasoning at one stage without touching the rest of the pipeline.

As financial institutions require compliance infrastructure before they engage, Kepler has built full audit logging, siloed customer environments, and end-to-end provenance from the start, and has SOC 2 Type II certification, with ISO 27001 certification underway.

Kepler’s platform is domain-agnostic by design. The team started in finance deliberately as it’s one of the most demanding environments for AI, with dense data, overloaded terminology, complex calculations, and zero tolerance for error. The architecture built to survive that scrutiny applies wherever professionals need verifiable answers from large document collections. From healthcare providers reconciling clinical trial data against treatment protocols to legal teams tracing precedent across decades of case law, the pattern is the same: Claude reasons about the question and infrastructure guarantees the answer.

"Kepler Finance is our first product," says Ganesh. "It won’t be the last."

Best practices from the Kepler team
Give Claude the right jobRetrieval is a job for a query engine. Computation is a job for a formula engine. Ask Claude to interpret, decompose, or reason.
Match models to stagesUse Opus for complex reasoning and Sonnet for constrained, high-throughput tasks. Running everything on one model leaves either quality or cost on the table.
Invest in evaluation before promptsBuild automated pipelines that test Claude's output against known-correct answers at every stage. Test each stage independently and the full pipeline end-to-end. In finance, a silent regression is how you lose a client permanently.
Build for provenance from day oneProfessionals are trained to verify everything. Provenance has to shape the entire system, not get added at the end.

Build your startup on the Claude Platform.

Transform how your organization operates with Claude

Get the developer newsletter

Product updates, how-tos, community spotlights, and more. Delivered monthly to your inbox.

Please provide your email address if you'd like to receive our monthly developer newsletter. You can unsubscribe at any time.