How monday.com transformed its platform into an agent-first product where humans and agents collaborate

After it hit a ceiling with add-on AI features, monday rebuilt its platform around Claude. Two months and five million agent interactions later, its team shares five lessons from the transition to an agent-first product.

  • ProductClaude Enterprise
  • AuthorAleksandra Todorova
  • DateAugust 20, 2026
  • Reading time10 min
  • Share

More than 250,000 companies, from small and midsize businesses to Fortune 500 organizations, use monday.com to manage their work. When the company launched more than a decade ago, its core product was a visual interface that helped teams automate workflows and manage projects. Today, it has rearchitected its product from the ground up around a human-agent collaboration model where AI is woven into work at every level. With Claude at the core, monday’s new platform handles the technical complexity so customers can work at the AI frontier inside workflows they already know.

"The shift to an agent-first product was one of the most significant decisions we've made as a company," said Daniel Lereya, chief product and technology officer at monday.com. "It meant fundamentally reimagining what the platform should do, not just adding AI to existing workflows. Our vision is for monday to be the place where people and AI agents work together seamlessly and Anthropic and Claude have been trusted partners in helping us bring that vision to life."

Hitting the “AI dust” ceiling

monday’s rebuild unfolded in three phases. In the first phase, as frontier LLM technology matured and customer excitement grew, monday teams worked on embedding AI capabilities into its original platform. The effort culminated in May 2025 with an internal “AI month,” with four weeks dedicated to shipping AI features or products across the company.

Adoption was strong and generated excitement, but soon the team hit a ceiling. “We were building ‘AI dust’, sprinkling automations onto existing workflows without embedding them within or changing the product’s fundamental value proposition,” says Orly Stern Izhaki, VP of Product, AI Works Platform at monday.com. “Our features helped users summarize text and categorize information, but they weren’t creating sustained usage patterns.”

The company needed to shift focus from adding AI to product features to building it natively into the platform. "Adopting AI features is not the same as becoming an AI company," Izhaki says. "Once we understood that, everything changed."

That’s how Izhaki’s team set out to reimagine monday completely: from a work management tool to a place where people and agents get work done together. While the mandate to transform the product came from the top, it was up to each team and each employee to translate that north star into concrete product choices and build their own agents.

After months of intense work, the company announced the most significant change in its history, rebuilding its entire product experience around humans and agents working together, using already built-in context, workflows, boards, permissions, and governance. Since launching in May 2026, monday’s customers have had more than 5 million interactions with agents on its platform.

Agents as teammates

Along with access permissions and restrictions, each monday agent is given a name and an avatar, and colleagues can assign agents work through triggers and mentions in the monday platform.

This design was intentional, addressing a pattern monday noticed across its customer base: many enterprises want to put AI to work, but often stall at an AI chat that runs parallel to where they actually do the work. Embedding agents directly into workflows and enabling people to interact with them like they would with their colleagues turned agentic AI from an abstract concept to a concrete, actionable one.

The jobs monday has mapped for agents range from IT ticket triage and knowledge-base upkeep to candidate sourcing and interview scheduling, competitive-intelligence briefings for sales and marketing, and chief-of-staff work like meeting prep and converting decisions into tracked tasks.

Use caseJobs
IT — From ticket to resolution
  • Intake & Triage Agent — classify tickets, auto-resolve common requests, escalate with full context
  • Knowledge Agent — detect knowledge gaps, draft new KB articles
  • Incident Agent — detect incidents, open war rooms, trigger post-mortems
HR — From job post to hire
  • Resume Screener — score applications, surface top candidates, send rejections
  • Interview Scheduler — handle all scheduling and confirmations
  • Hiring Coordinator — keep all stakeholders updated throughout the process, so there is always a human in the loop
  • Feedback Manager — collect structured interviewer feedback automatically
Marketing — Competitive intelligence
  • Competitive Intelligence Agent — monitor competitors, detect and categorize signals, send alerts and weekly briefings
  • Battlecard Agent — update battlecards on approved signals, notify sales immediately
Executive Office — Chief of Staff as a Service
  • Operator Agent — book meetings, prep briefings, convert decisions into tracked tasks, monitor priorities
  • Org Health Agent — scan for revenue risks, cost leaks, and failing initiatives
  • Strategy Consultant Agent — identify growth opportunities, generate action plans

Agent teams and their jobs for four common workflows.

Four ways to run Claude in monday

Customers use Claude inside the monday platform through four capabilities:

With monday Agents, teams can build custom agents using prompts, and choose Claude as its model. The platform gives the agent a name, a face, and a place on the board where anyone can assign it work.

Bring Your Own Agent (BYOA) makes it possible for Claude Managed Agents to join the platform. Once on the monday platform, an agent one person has built can become a teammate the whole team can mention and assign work to.

Pre-built Agents, available in the monday Agents Store, turn Claude plugins into specialized teammates: a legal team can run a legal plugin as an agent inside its own workflows, and finance teams can do the same with theirs.

The Claude Coding integration enables teams to connect Claude in the monday dashboard, then plan and assign agents tasks. Claude Managed Agents executes in the customer's own environment, and results and updates land back on the ticket before the task hands off to the next agent or to a human for review. The work runs from business need to working code and back to the business user.

From brief to landing page without leaving the board

One end-to-end example: a marketing team runs a campaign production line inside a single board item. The marketer and content lead shape the brief on the item, aligning on goal, audience, key message, and channels. A Strategist Agent built with monday Agents turns that raw input into a structured brief covering the campaign objective, messaging pillars, channel breakdown, and success metrics.

From there, a Landing Page Builder takes over. Running on Claude Managed Agents in the company's own environment, it pulls the approved brief and generates a new variant of an existing landing page, with copy, structure, and messaging adapted to the campaign. The output lands back on the monday item automatically. Before the page reaches approval, a Brand Reviewer, a Claude Managed Agent, checks it against brand guidelines and legal standards and flags anything that needs human attention. The marketing manager then makes one decision: publish or refine.

A family business at the AI frontier

Cooke, a family seafood business founded in 1985 in Blacks Harbour, New Brunswick, has grown from a single farm site with 5,000 salmon into the world's largest family-owned seafood company, operating in 16 countries. Today, Cooke runs project delivery, resource management, and contract management on Claude and monday together. Product managers use Claude to turn approved charters and requirements into initial project plans, generate status reports, and surface risks and issues that feed straight into their monday RAID logs, across roughly 200 active and proposed projects. Claude automates the reporting and data prep that keep lifecycle workflows accurate across 130 contracts—upkeep work that used to be tedious and manual.

“Together, monday and Claude help us read team capacity and make smarter allocation calls,” says Patti Stevens, director of strategy at Cooke. “Monday used to be a platform we had to update. Now we operate from it.”

What monday.com learned

For companies planning a similar rebuild, monday’s team shares five lessons they learned as they transformed their platform into an AI-first product:

  • The mental model is harder to change than the technology. People naturally want to protect quality and keep improving what already works. Moving teams from "how do we responsibly improve the current product?" to "how do we responsibly rebuild it for a different future?" took longer than the technical work.
  • Small teams move faster when everything is changing at the same time. Direction, UX, technology, pricing, the trust model, and the company's own definition of good were all in motion at the same time. Layers of stakeholders would lose that much detail, but small teams with clear ownership and fast decision rights stayed close to it.
  • Adoption depends on trust as much as it does on capability. Product-market fit depends on user confidence and preparedness to let agents into how work actually gets done. Governance, permissions, transparency, and reliability determine whether agents move beyond pilot programs and into production.
  • Capability needs infrastructure to match. Agents perform at a different level when they're grounded in live project data, team history, and structured workflows, and at enterprise scale the backend has to hold. Alongside the agent layer, monday invested in monday DB so the data infrastructure could support the volume, speed, and complexity of agents operating across an organization.
  • Build on what already works. monday has always described itself as the place where people team up to drive business outcomes, and the agent-first rebuild extends that promise to a new kind of team member. People still come to monday to achieve their goals, the difference is that some of the team members working alongside them are now agents.

Transform how your organization operates with Claude

Get the developer newsletter

Product updates, how-tos, community spotlights, and more. Delivered monthly to your inbox.

Please provide your email address if you'd like to receive our monthly developer newsletter. You can unsubscribe at any time.

How monday.com transformed its platform into an agent-first product where humans and agents collaborate | Claude by Anthropic