How our partners are putting Opus to work for cybersecurity

Learn how companies like Wiz, Palo Alto Networks, and Accenture are using Claude Opus to find and fix vulnerabilities faster and deploy AI defense at scale.

  • ProductClaude Security, Claude Platform
  • DateMay 21, 2026
  • Reading time8 min
  • Share

AI is changing how quickly security vulnerabilities are found and exploited, and the clearest response is for security teams to put highly capable models to work on their own defenses.

When we launched Claude Security in public beta, we also shared a set of technology and services partners building on Claude Opus, because the fastest path to adoption looks different for every team: some may use Claude directly, others through a platform they already run, others through a services partner who knows their environment.

Several of those offerings are now live, and the early results show what frontier-model defense looks like in practice.

Early results

Partners are reporting significant improvements in defense capabilities powered by Opus, both internally and in customer environments:

  • Continuous pentesting across more than 150,000 production assets a week, surfacing thousands of validated high- and critical-severity findings weekly with zero false positives (Wiz, in customer production).
  • The equivalent of a year's worth of penetration testing effort completed in under three weeks (Palo Alto Networks, internal testing).
  • Security testing coverage taken from roughly 10% to over 80%, across 1,600 applications and 500,000+ APIs, with scan turnaround cut from 3–5 days to under an hour (Accenture, on its own infrastructure).

The work falls into three areas: testing offensively at scale, closing the gap between finding and fixing vulnerabilities, and deploying governed AI into production.

Continuous offensive testing at production scale

Offensive testing means attacking your own systems the way an adversary would, so you find the exploitable paths first.

Wiz Red Agent is an AI-powered attacker that uses Opus to reason like a human pentester across production web applications and APIs. It analyzes application logic, chains steps, and adapts to real-time server responses to surface the logic-driven flaws traditional scanners miss. Running continuously across more than 150,000 production assets a week, it's surfacing thousands of high- and critical-severity findings, each validated with proof of exploitability and business context from the Wiz Security Graph. "Security teams are no longer limited by a lack of data, but by the ability to act on it," said Alon Schindel, VP AI & Threat Research, Wiz. "By embedding frontier models into Wiz Agents, we're enabling organizations to defend at the speed of AI."

Unit 42 Frontier AI Defense is Palo Alto Networks' expert-led service that uses Opus to find hidden vulnerabilities, map how they chain into critical attack paths, and build a roadmap for hardening against AI-enabled attacks. The service pairs that exposure analysis with a benchmarked blueprint for machine-speed defense and hands-on transformation work. "As attackers weaponize frontier models to automate cyberattacks, the defense must move faster," said Sam Rubin, SVP of Unit 42, Palo Alto Networks.

CrowdStrike’s Frontier AI Readiness and Resilience Service brings the same class of capability to a platform trusted by more than 60% of the Fortune 500, pairing Opus with CrowdStrike's AI Red Team Services and proprietary agent frameworks to continuously hunt for latent zero-days in customer applications, validate findings, and accelerate remediation before new code reaches production.

“"Frontier models like Anthropic's Claude Opus are giving defenders a capability advantage that didn't exist a year ago, pushing vulnerability management all the way to the left." - Mark Manglicmot, Global VP of Consulting Services, CrowdStrike”

Closing the gap between finding and fixing

The gap between finding a vulnerability and fixing it is where much of vulnerability exposure lives, because triage, prioritization, patch testing, and cross-team handoffs all take time.

Accenture's Cyber.AI is an agentic platform that connects assets, identities, threats, and controls into a single operational model that Opus reasons across, running detection, prioritization, and remediation as a continuous loop. Accenture validated at scale internally first: taking security testing coverage from roughly 10% to over 80% across 1,600 applications and 500,000+ APIs, and cutting scan turnaround from 3–5 days to under an hour in their own global IT infrastructure – results that underpin what Cyber.AI now delivers to clients.

“"Business leaders are navigating the fastest moving and most complex cyber threat landscape in history. We’re partnering with Anthropic to deliver the tools clients need to stay ahead." - Harpreet Sidhu, Global Lead, Accenture Cybersecurity”

TrendAI™ Vision One uses Opus-assisted vulnerability research to help enterprises across 185 countries identify exposure and mitigate risk through virtual patching. Validated findings also flow into the TrendAI Zero Day Initiative for coordinated disclosure, helping protect at-risk systems up to 96 days before a vendor patch is available. “As AI accelerates vulnerability discovery, the real challenge for defenders becomes remediation at scale,” said Rachel Jin, Chief Platform and Business Officer, Head of TrendAI. “Together with Anthropic, we’re helping customers reduce risk through mitigation and virtual patching before attackers can exploit the gap.”

Deloitte's Continuous Threat Exposure Management (CTEM) built on Deloitte Ascend™ runs discovery, validation, prioritization, and remediation as one workflow, including countermeasure design when no patch exists. Opus's code reasoning and automated stability testing gives teams the confidence to remediate in hours rather than days or weeks. "CTEM built on Ascend exists to help reduce decision latency in vulnerability remediation," said Adnan Amjad, partner and US Cyber leader, Deloitte, "the gap helps determine whether attackers or defenders win the window."

Getting AI into production, governed

The new world of agentic AI use cases has presented a new challenge for many teams. Without clear frameworks, setting up the controls, audit evidence, and autonomy boundaries for deployment can often leave AI adoption for security in pilot purgatory.

PwC's Claude Native Cybersecurity offering addresses the two problems CISOs raise together: getting AI safely into production, and modernizing the cyber function itself. Secure AI Adoption moves enterprises from sandbox to production in weeks rather than quarters, with the deployment, governance, and audit evidence that helps the CISO and CRO bring innovation to their teams with confidence. Scaled Frontier Defense integrates Opus-powered agentic reasoning into existing vulnerability management, detection, security engineering, and GRC workflows, enabling autonomous execution within defined guardrails and auditability.

““This is a defining moment for cybersecurity, where AI-driven transformation becomes essential to staying resilient and competitive,” - Morgan Adamski, U.S. Cyber, Data & Tech Leader, PwC”

The growing ecosystem

BCG, Infosys, and SentinelOne are also building defensive cyber offerings on Opus, and we'll share more on each as they become available.

Every offering above runs on the same underlying Opus capability: reasoning about code, understanding which exposures translate into real-world risk, and sustaining long agentic workflows. We're excited to be working with these partners to bring frontier defense to more security teams through the access points that fits them best.

Learn more about Claude for security use cases.

‍

Transform how your organization operates with Claude

Get the developer newsletter

Product updates, how-tos, community spotlights, and more. Delivered monthly to your inbox.

Please provide your email address if you'd like to receive our monthly developer newsletter. You can unsubscribe at any time.