How Outtake built a cyber investigator on Claude

How Outtake ensures multi-hour agent sessions stay on track to uncover attack network operations

  • ProductClaude Code, Claude Platform
  • AuthorMichael Segner
  • DateJuly 22, 2026
  • Reading time4 min
  • Share

In our series, How startups build with Claude, we highlight how startups are transforming their industries with AI. In this article, we share how Outtake built an autonomous cyber investigator that detects, investigates, and dismantles digital threats, from cloned login pages to entire adversarial networks.

The quick pitch
NameOuttake
Founded2023
FoundersAlex Dhillon (CEO), formerly of Palantir's moonshot team
GrowthGrew annual recurring revenue 6x and its customer base more than 10x year-over-year, scanning 20M+ potential cyberattacks in 2025 alone.

Even with strong safeguards and controls, bad actors can mask their use of AI in seemingly benign purposes that hide their malicious intent. Code generation platforms can create convincing login portals, agentic go-to-market tooling can power the distribution of phishing attacks, and image generation capabilities can spoof identity. Traditional cybersecurity defenses struggle to keep up.

“If you put on the bad actor's hat, it's actually a great time to be running attacks,” says Alex Dhillon, founder and CEO of AI cybersecurity platform Outtake. “The average attack is not only executed faster because of AI, but it also captures deeper access due to AI”

Outtake unifies the full digital trust attack chain into a single defense, using fleets of AI agents to autonomously detect, investigate, and dismantle threats aimed at their customers, which include leading AI labs, major hedge funds, and US federal agencies.

Here’s how the Outtake team recently built the Recon Agent, a long-running autonomous cyber investigator, on Claude using Claude Code and the Agent SDK.

Agentic offense needs agentic defense

When targeting a company, attackers typically move through the same process: weaponize public data → build impersonations as lures → exploit internal systems. This process has been accelerated by AI.

Before breaking into anything, they harvest publicly available information about an organization, and its executives and employees.

They then turn that intelligence into bait, like a fake website with a fraudulent login page, to trick victims into handing over credentials. The access gained from these lures helps the attacker get inside the perimeter to reach an organization’s most valuable and sensitive assets.


This three-part sequence is predictable, but legacy security tooling guards only one slice at a time:

  • Threat intelligence tools monitor the public-data stage,
  • Brand protection tools watch for impersonations, and
  • Endpoint tools guard the internal systems.

Outtake’s Recon Agent investigates the full network behind an impersonation. Instead of just taking down a cloned login page, for example, the agent gathers and classifies evidence from the impersonation event.

It follows those leads to connected infrastructure, like a fake Telegram account that presents itself as “Customer Support,” and maps this adversarial network in a graph. The agent’s final step produces a report explaining the investigation process, a profile of the threat actor, and a reconstructed timeline of what the attacker did.

To carry out this sophisticated workflow, the Recon Agent can read, write, and run code. It can even interact with malicious login pages directly to see where stolen credentials actually go.

These investigations can require agents to run autonomously for long periods of time. Agent sessions run a median of 16 minutes, but routinely stretch to an hour and beyond; the longest run thus far lasted two hours of agentic work before returning results.

How Outtake built a complex long-running agent with Claude

Outtake built the Recon Agent in roughly four stages. Each stage was about understanding what a good investigation looked like, then progressively handing that judgment to the agent.

Step 1: Become the expert first.

Before building any part of the agent, Outtake's engineers ran real cyber investigations themselves and pulled domain expertise from customers and design partners.

The goal was to define what "good" looks like. For these types of investigations, that meant identifying what evidence matters, how to organize it, and what separated an actionable conclusion from a guess. That standard became the fixed reference point they returned to at every later stage.

“The most important thing about building long running agents is that you really have to understand what does good look like? What is the agent supposed to be doing?” said Jack Hayford, engineering lead for Outtake's agent platform. “Because ultimately you're ensuring that the agent can do that every single time.”

Step 2: Prototype in Claude Code

Initially, the Outtake team used traditional agent frameworks to progressively automate the investigations they were standardizing.

They quickly realized, however, that the Recon Agent couldn't just be a simple investigator. It needed to write, run code, build tools on the fly, and actually interact with malicious domains.

“Every investigation is different, and deeply technical,” Hayford said. “The agent needed coding muscle and capability, and Claude Code was a strong initial harness for us to actually validate those assumptions and start experimenting more and more.”

It was by prototyping in Claude Code that they forged their core design principle: constrain the agent tightly at the orchestration level (‘always do X, Y, Z when investigating a domain’), but leave it free to improvise whenever judgement was required.

Step 3: Graduate to a production-grade harness

“We really liked the patterns that Claude Code had introduced, but we needed additional access to the lower level primitives, which we weren't trying to build ourselves,” Hayford said.

Using the Claude Agent SDK was a natural next step for taking the Recon Agent into production. Carrying over skills and patterns from Claude Code ensured that the team didn't drop any velocity while they gained tighter control over the Recon Agent’s memory, context, and file system without reinventing the wheel in terms of the agent loop and handling sessions.

Step 4: Build a tight iteration loop driven by evals.

The ability to iterate inexpensively and responsively is particularly crucial in cybersecurity, where attackers adapt the moment they learn a defensive tool exists. The team integrated agent evals from the very beginning, and arrived at a strong eval suite that runs many scenarios at once. This let them make sweeping changes, like model upgrades and full memory-system refactors, safely and with confidence.

It also let the team pull themselves out of the agentic loop. When, for example, the Recon Agent finishes an investigation and reports back that it could have done better with some tool it didn't have, a separate coding agent then reads those suggestions, writes the new tool, and builds a test scenario to try it out.

Only at the very end does a human step in to look at the result: did the agent do the investigation better with that tool, or not? “We are the bottleneck, and when you build these long, complex agents, it's very important that the feedback loop be automated. It's a lot faster and it's also a lot more satisfying as a developer,” said Hayford.

Learnings from building a long-running agent

In the early days of agents, builders scripted agent behavior in advance with hardcoded, deterministic, step-by-step paths to keep it from going off the rails. Now, elaborate workflows are being replaced by a harness: a supportive environment of memory, tools, skills, and guardrails.

Here are some takeaways from the Outtake team’s experience in implementing the Recon Agents build.

Tools: a filesystem and bash is all you need

Filesystem enables memory that survives compaction. Agents are typically given very specific and nuanced tools, but giving an agent a filesystem along with the ability to write, read, and run code helps the agent respond to obstacles.

“Handing those extremely powerful open-ended tools and capabilities to an agent is a huge step change. We’ve observed plenty of cases where an agent had a tool that was failing due to a network hiccup or whatever, and it would just find the right workaround and continue,” said Hayford. “Because the rest of the harness that we had built was strong enough, and because it left the agent with opportunity for improvisation with these powerful, open-ended tools, it was still able to get to a successful outcome.”

Prompts are suggestions

Prompts provide flexibility when needed, but hardcoding where possible ensures stability. “When you're building these long-running agents that get complicated over time, prompts are suggestions,” Hayford said. “When an agent didn't do what you wanted, the natural response is to add to the most plastic part of the agent. Slipping ‘when X happens, make sure you do Y’ into the system prompt may work initially, but as this agent runs longer, every single word in that prompt will probably be ignored eventually.”

The correct approach is to build around that likelihood by identifying what the agent should always do every time and making it part of the agent guardrails. “Pull these things out of the prompt and put them into the harness,” he said. “Now the agent doesn't have to think about it anymore and it has more context space and attention to put towards areas where it can really thrive.”

Read more on best practices for directing Claude, and the context cost and authority of each method.

Evals are for speed, not just reliability

Use manual “reflections” as a roadmap to automated evals that tighten dev cycles. The conventional view is that evals are a quality gate for reliability. For long-running agents, though, the bigger payoff is speed.

Early on, every time the Recon Agent ran, the team did a manual review of its performance. But reading an agent’s 30-minute transcript of everything it did is brutal and doesn't scale.

“In modern agent development, evaluating the output is the most expensive step in the loop,” Jack said.

An eval is just a structured, graded, automatable version of that reflection. Once you've codified what good looks like into a repeatable check, you can put an agent in the judge's seat to read the 30-minute transcript and score the run.

“I think that some engineers feel apprehensive about building evals because it's like this idea of building a perfect case,” Jack said. “Building some version of evals from the very beginning will make you build that agent faster regardless of how official or ‘perfect' they are.”

Protecting your agents

Prompt injection is a real threat, so putting your agent in a sandbox or giving it armor is essential. The Outtake team chose Claude in part because of its strength against prompt injection.

“Security is a big note for us for building the Recon Agent,” Hayford said. “We gave it a file system and bash and we're sending it to adversarial environments, so the most important problem we had to solve was building a sort of blastbox where you could try to hide your agent from sensitive internals without actually hindering it.”

Their approach assumes the agent might get hijacked, so the surrounding system is engineered to contain the damage. Security looks different from agent to agent, however, depending on their purpose, and not all agents are blastbox candidates.

Outtake is now scoring the level of trust at the exact point where the agent reaches out to the internet, implementing a checkpoint that evaluates whatever the agent is about to touch: ‘Is this page an impersonation? Is it malware? Is it trying to prompt-inject the agent right now?’ This may be exactly the armor that agents need as they traverse an increasingly adversarial internet.

Best practices from the Outtake team
Do you know what "good" looks like?Be the agent first. Run the real task yourself and pull domain expertise from customers and design partners so you have a fixed standard to hold every later iteration against.
Is each piece of complexity earned?Find the simplest working version and automate piece by piece. Add complexity only when results justify it — same discipline as traditional software.
Is your harness matched to the workload?Validate assumptions fast in Claude Code, then graduate to the Agent SDK when you need lower-level control over memory, context, and sessions. Don't rebuild the agent loop yourself.
Where should the agent be constrained?Hardcode guardrails at the orchestration layer, but don't let those constraints reach into low-level judgment calls. The improvisation space is where the best results come from.

What's next

Recon Agent is live and running investigations today. If you want to go deeper on how Outtake uses Claude to map adversarial infrastructure at scale:

Transform how your organization operates with Claude

Get the developer newsletter

Product updates, how-tos, community spotlights, and more. Delivered monthly to your inbox.

Please provide your email address if you'd like to receive our monthly developer newsletter. You can unsubscribe at any time.