How people are using Claude Cowork

In a sample of Claude Cowork sessions, we found that roughly half of all usage comprises “the work around the work”—tasks that are part of a broad swath of jobs, but are rarely a person’s core responsibility.

When we released Claude Code in 2025, we were surprised at how many non-technical users started playing around with it. People who had never opened the terminal before were using it to create agents that organized folders, deduplicated files, and wrote spreadsheet formulas.

But for others, the terminal remained a slightly intimidating place—a literal “black box.” We built Claude Cowork to extend the agentic capabilities of Claude Code to the same chat interface people were already using to talk to Claude.

Since we launched Claude Cowork in January, it’s become an especially potent tool for those whose work is focused on the creation and exchange of information, what many call “knowledge work.” People are using it for a variety of tasks that aren’t necessarily the hallmark of a specific role, but instead represent the connective work around a role that moves projects forward and keeps businesses running. That means tasks like drafting a status update, building a slide deck, or condensing reams of research into a single report.

In this post, we share data from a sample of Claude Cowork sessions in May 2026, and explore what it tells us about how people are using AI in their day-to-day work, beyond the terminal.

What the data shows

We sampled 1.2 million anonymized and aggregated Claude Cowork sessions from May 11–31, 2026 and classified them according to a taxonomy of 20 different categories of work. Among our findings, the largest category of use is for “business process and operations”—things like pulling scattered updates into a single report, building onboarding checklists, and reconciling spreadsheets—at 33.4%. This makes sense, because business operations tasks span many different roles: people in finance, HR, and administrative jobs, for example, are all likely to make use of Claude Cowork for these types of tasks.

Next was content creation and copywriting—synthesis-intensive business communications work like producing drafts, slide decks, posts, and proposals—at 16.4%. Staring down a blank page is often the first barrier to getting started, and Claude Cowork is a useful tool for threading thoughts and information into a rough draft. These types of tasks also cross roles: people in marketing, communications, business development, and project management, among others, are likely to collaborate with Claude Cowork on them.

The next top categories are software development, at 8.7%; DevOps and infrastructure, at 7%; research and intelligence, at 6.4%, data analysis and business intelligence, at 5.8%, document processing and extraction, at 4.1%, and sales and revenue operations, at 4%.

All other categories comprised less than 4% of the data set, including personal assistance at 3.8%, education at 2.4%, and meeting intelligence at 1.8%.

In a recent study, business process and operations accounted for a third of sampled Claude Cowork sessions (33.4%), more than double the next-largest category, content creation and copywriting (16.4%).

How knowledge workers are using AI

It’s telling that the two top usage categories—business process and operations, and content creation and copywriting—make up roughly half of all Claude Cowork usage. These categories are overwhelmingly connective in nature: spreadsheets pull disparate data points into a context where they can be read, compared, and tracked; decks convey an idea or decision to a broader audience with varying levels of context; and onboarding checklists help a new hire tap into institutional knowledge.

Our data suggests that people are using Claude Cowork to assemble and structure the information they can use to act on their expertise. A lawyer, for example, might use Claude Cowork to handle document formatting and filing, giving them more time to apply their legal judgment to challenging cases. A hiring manager might use Cowork to schedule meetings and synthesize interview feedback, allowing them to spend more time on candidate conversations and evaluating work samples. And a team lead might use Claude Cowork to produce the slide deck that explains a difficult decision, freeing them up to actually make those tough calls.

This usage pattern presents an interesting contrast to Claude Code, which is most often used by software developers for the key parts of their role: building, debugging, and shipping code. So it’s perhaps unsurprising that software development makes up such a small share of Claude Cowork use. Developers are much more likely to use Claude Code than Claude Cowork to write code, but the work they do in Claude Cowork is the connective, communications-focused work that surrounds every role, software engineering included.

The rise of AI in knowledge work

While coding is still—understandably—one of the uses of AI that gets the most attention, the use of AI for everyday business work is on the rise, and the kinds of tasks they’re finding it most helpful for are coming into focus. People are turning to Claude Cowork to help with the tasks that help track and communicate information and ideas across teams: status reports, decks, trackers, and more.

This is just a single snapshot, and Claude Cowork is still new; its uses are evolving quickly. Our goal is to make this a reference point for people who are figuring out how to integrate AI products into their daily work, and to show where use is most concentrated. We plan to continue publishing data as usage grows and shifts, and we’ll report on what changes over time.

Getting started with Cowork

Claude Cowork is available to all Claude users. Learn more or take our Introduction to Claude Cowork course to get started.

Additional details about our research

See below for more information about how we conducted this Claude Cowork user survey.

How we measured

This analysis draws on a sample of Claude Cowork sessions classified by an automated system into a 20-category taxonomy of work. The data was gathered using a privacy-preserving analysis tool that keeps all user information anonymous; no individual session was read by a human analyst, and we worked only with aggregate category-level statistics.

The sample is collected at a capped rate—a fixed maximum number of sessions per hour—rather than as a fixed percentage of traffic. As a result, every number in this report is a share of sampled sessions and not an absolute volume. Data was gathered between May 11 and 31, 2026, covering 1.2 million sampled sessions from more than 600,000 organizations.

Limitations

  • Taxonomy granularity: The taxonomy we used classifies sessions by the work being done, not by the job title of the person doing it. Several categories map cleanly onto recognizable knowledge-work functions, such as research and intelligence work (6.4% of sessions), data analysis and business intelligence (5.8%), sales and revenue operations (4%), and legal and compliance work (1.3%). Meeting and conversation intelligence (1.8%) and customer support (0.8%) appear as well. But there are limitations to what the taxonomy can split out. There are no standalone categories for marketing, finance, or HR—those functions are best represented by the “business process and operations” category, which is likely part of why it occupies a third of all usage.
  • Shares versus volumes: Because the sample is rate-capped, the sampled session and organization counts do not reflect total Cowork usage or growth, and usage during busier hours of the day is somewhat underrepresented relative to usage during quieter hours.
  • Window choice: We used three recent complete weeks rather than a longer time span because the category shares shifted around May 11, in a way that was consistent with a change in our labeling pipeline rather than in user behavior. The shares reported here were computed entirely after the change and are correct under either explanation.
  • Mix of work and personal use: The sample covers use among external organizations, not individuals. But the Claude Cowork sessions sampled include some personal, non-work use (personal assistance, hobbies, and companionship-style conversations together account for roughly 5% of sessions), so the sample doesn’t purely represent workplace activity.
  • Automated classification: Category labels were applied by an automated system, not by a human reviewer, and any classifier could have errors. Where sessions could plausibly fit multiple categories, the results depended on the definitions included in our taxonomy; we've noted in the “taxonomy granularity” bullet above where those definitions most affect interpretation.

‍

Transform how your organization operates with Claude

Get the developer newsletter

Product updates, how-tos, community spotlights, and more. Delivered monthly to your inbox.

Please provide your email address if you'd like to receive our monthly developer newsletter. You can unsubscribe at any time.