How T-Mobile uses Claude to reimagine the customer experience

From launching new wireless experiences to tackling complex engineering challenges in minutes, T-Mobile is using Claude to improve how it builds technology and delivers better customer experiences.

  • Category Enterprise
  • Product Claude Code
  • Date December 17, 2026
  • Reading time 8 min
  • Share

T-Mobile (opens in new tab) has expanded the use of Claude across its software engineering teams to fundamentally change how it builds technology, bringing new experiences to customers faster, and improving the ones they already rely on. With Claude playing a growing role across the software development lifecycle, the company is finding new ways to tackle complex engineering challenges, accelerate innovation, and put more choice in customers' hands.

One of the clearest examples is T-Mix. Launched nationwide on November 5, T-Mix gives customers more freedom to personalize their wireless plans and choose the benefits that matter most to them. It represents a significant evolution in how T-Mobile delivers wireless plans and benefits to its customers. But delivering that kind of flexibility requires much more than changing what's included in a plan. Behind every customer interaction are thousands of interconnected systems, from commerce and orders to partner integrations and provisioning. Making those systems work together is complex, especially when introducing new experiences that change how customers shop for and manage wireless service.

T-Mobile, which serves more than 140 million customers, is modernizing its technology, bringing more engineering in-house, and asking Claude to help its teams design, build, test, and improve. With Claude helping engineers work across complex systems and accelerate development, T-Mobile brought T-Mix to life in just a few months.

"One of the most exciting ways that we're using Claude is to deliver new value propositions to our customers faster and easier than ever before," said Jeff Simon, Executive Vice President and Chief Information Officer at T-Mobile.

Building better customer experiences starts behind the scenes

For customers, the technology behind a wireless transaction should be invisible. Whether they're adding a line, upgrading a device or choosing benefits, they should be able to get what they need without thinking about all the systems making it possible. For T-Mobile's engineers, that means understanding how thousands of systems interact, many built at different times and for different purposes. Even a seemingly simple change can have implications across multiple applications.

Claude is helping manage that complexity. Instead of relying solely on engineers' knowledge of individual systems, teams start by asking Claude to build a knowledge graph, a map of how a system works and what it connects to. Before changing any code, they use that map to understand how neighboring applications behave and identify dependencies. Most of this work happens in Claude Code, directly in the terminal where engineers already work. In one case, T-Mobile used Claude to map one of its most complex systems over a single weekend and propose fixes for problems customers had recently experienced. That capability is increasingly important as T-Mobile introduces more personalized experiences. With T-Mix, teams had to rethink how plans and benefits are configured, how orders are processed, and how different systems work together across digital channels and stores.

For T-Mix, Claude helped product and design teams review requirements and shape the experience, and helped engineers write, change, test, and refine the code. Combined with T-Mobile's modernized technology and engineering expertise, these capabilities helped make an ambitious launch possible in months. And the same approach is changing how T-Mobile develops and improves experiences throughout T-Life, the app customers use to manage their wireless service and access benefits.

Building app experiences three times faster with NexCode

With NexCode, T-Mobile's in-house AI development platform, engineers use Claude to move from product requirements and designs to working software more quickly. Claude helps turn those requirements into code that follows T-Mobile's standards, along with unit tests that check each piece works as intended. It also reviews new code as it's written to catch problems before customers see them. That allows teams to spend less time on repetitive tasks and more time solving complex problems and improving customer experiences.

Since rolling out NexCode, T-Mobile has doubled the speed at which it delivers new features in T-Life, and 70% of critical issues are now caught at the first level of review, before customers see them. With NexCode, engineers have accelerated screen and analytics development by 3x, so work that previously took about three days now takes about one. NexCode has also helped T-Mobile double its app software release cadence, creating more opportunities to bring new features and improvements to customers.

"At T-Mobile, we keep the customer at the center of absolutely everything we do. We start with their experience and then we work backwards from there," Simon said.

Cutting the time to identify software issues by more than half with MIRA

Delivering a great customer experience doesn't end when new software launches. It's just as important to make sure the technology customers rely on every day works the way it should. With MIRA, T-Mobile's AI-powered system for investigating customer issues, engineers can trace problems across complex applications, identify potential root causes and propose fixes for review.

Previously, investigating an issue could mean manually searching through logs and tracing a customer's transaction across multiple systems. That process could take hours or even days for especially complex problems, particularly when multiple applications were involved. Powered by Claude, MIRA agents search T-Mobile's systems and code for the root cause, find the error, and write a proposed fix. They send the fix to the developer who owns that code, and an engineer reviews and approves it before it ships. For straightforward API failures, MIRA has cut the time it takes to find the root cause by more than half.

"Before we started working with Claude, tracing issues through a transaction flow would commonly take hours, if not days," Simon said. "They would have to manually go through logs, trace systems, transactions, but now using Claude and AI, we're able to do that in minutes."

Some issues affect only a small number of people and can be particularly difficult to track down. By reducing the time and effort required to investigate them, MIRA helps engineers address more issues, including problems that might otherwise be difficult to prioritize or diagnose.

Transforming how T-Mobile builds technology

As AI becomes more deeply integrated into T-Mobile's engineering processes, human expertise remains central. Engineers review and validate AI-generated code, assess proposed fixes and make decisions about what moves into production. T-Mobile also completed security and governance reviews before expanding Claude's use across its software engineering teams.

With Claude, engineers can take on work that used to be too slow or too complicated to attempt, which leaves them more time to build better products and experiences for customers.

By investing in its technology, engineering talent and AI-powered capabilities, T-Mobile is building the foundation to deliver more choice, greater flexibility and better customer experiences.

Learn more by reading T-Mobile's customer story (opens in new tab).

Transform how your organization operates with Claude

Get the developer newsletter

Product updates, how-tos, community spotlights, and more. Delivered monthly to your inbox.

Please provide your email address if you'd like to receive our monthly developer newsletter. By submitting, you acknowledge the Anthropic Privacy Policy(opens in new tab) and can unsubscribe at any time.