How to evaluate new models: four best practices from six teams
Optiver, Rogo, Deloitte, Walleye Capital, Factory, and Box on building evals from real work and finding the right balance between quality and cost.
Public benchmarks are a useful starting place for understanding model capabilities. But as we noted when introducing Claude Opus 5.5 (opens in new tab), at today’s capability levels, benchmark margins alone can’t tell the whole story. Advanced models are starting to saturate many benchmarks. On a subset of SWE-bench Pro, for example, Claude Opus 5.5 solved 89.9% of tasks and Claude Fable 5.2 solved 93%. (opens in new tab) And sometimes these small gaps are due to infrastructure noise (opens in new tab), not performance.
Our guide to evals for AI agents (opens in new tab) covers the mechanics of graders, trials, and pass rates. But to learn what evals look like in practice, we looked at how six teams (a trading firm, a hedge fund, a consultancy, and three software companies) test new models against the work they actually do.
These teams build evals from real work, run every effort setting, score speed, cost, and consistency next to accuracy, and keep checking the eval itself. Here's how they do it, and what you can borrow.
1. Build your eval from real work
To understand how a model will perform on your work, build your eval with real-world tasks and grade against the standard your own people are expected to meet. Rogo and Walleye Capital design their evals this way by creating tasks, reference answers, and rubrics with domain experts who actually do the work.
Rogo: hold the model to the same bar as analysts
Rogo operates an AI platform for investment banks, private equity firms, and other financial firms.
Public finance benchmarks usually test a sub-skill or a final number with the source text handed to the model. “Finance holds its people to a higher bar,” said Alex Wang, Applied AI at Rogo. “Judgment in finance is exercised even before the core analysis begins, from determining the appropriate sources, whether filings, transcripts or market data, to reconciling the nuances specific to each company or transaction.”
To replicate financial work, Rogo built BigFinance Bench, with 928 open-ended research tasks written by finance professionals. The tasks cover valuation, comparables, M&A, earnings quality, and screening. In Rogo’s evals, models work open-book with tools, just like someone in finance would.
Across the benchmark, Rogo developed 15,656 individual grading criteria, authored by 52 finance professionals and independently audited by 12 senior reviewers. Each task has an average of 17 weighted criteria that assess the quality of the underlying research, the application of financial concepts, and the rigor of the analysis, rather than simply the accuracy of the final answer. By scoring each step, Rogo gets a clearer picture of a model’s actual performance.
"A wrong answer with a clean derivation gets fixed in a minute, while a right answer with no derivation cannot be trusted and so cannot be used," Wang said.
Walleye Capital: test where the work happens
Hedge fund Walleye Capital builds its evals on the same kind of tasks its researchers work on, in the same environment they use. "Public benchmarks can't tell us much here, because they don't run against our data, our code, or our conventions," said Frank Corrao, Head of Central Equity Quant Research Engineering at Walleye Capital.
Tasks range from routine data analysis to alpha modeling and portfolio optimization. The agent works in a real checkout of Walleye's code, with access to real market data.
The evals help Walleye’s team understand where in the workflow they can rely on a model, and where a person still needs to be more closely involved. They also help Walleye determine how the instructions, tools, and harness around the model should improve.
2. Re-test every effort level when a new model lands
When a new model lands, you’ll want to revisit your effort settings, which determine how much a model reasons, checks, and explores before it answers. More effort often equals more tokens, so finding the right default setting for your work is how you balance quality and cost.
Optiver, Deloitte, and Factory each found that a new model at a lower effort setting matched or beat an earlier model at a higher effort. (We’ve written extensively on how to choose model and effort settings (opens in new tab)).
Optiver: same accuracy, half the reasoning budget
Among other evals, global trading firm Optiver tests new models on the exam it gives trading interns: 88 questions covering market mechanics, derivatives pricing, and risk and hedging. Optiver gave each model the full exam five times at each effort level, from low to extra-high, without tools.
When comparing Opus models, Optiver found that Opus 5.5 at medium effort scored 75.7%, against 75.0% for Opus 5 at extra-high effort, and Opus 5.5 used 53% fewer output tokens. The new model matched the old model’s extra-high score at a lower effort setting, for about half the reasoning budget.
On Optiver’s agentic coding suite, where results vary more from run to run, Opus 5.5 also did more with less at the same setting. Both models ran at high effort, and Opus 5.5 matched Opus 5’s judged quality with 31% fewer agent turns and 21% fewer output tokens.
Deloitte: find the lowest setting that holds up
Deloitte tests Opus 5.5 on two kinds of work its consultants do regularly. One is reviewing code for bugs. The other is analyzing a business problem and recommending what to do. For each task, Deloitte sets a quality standard and finds the lowest effort setting that consistently meets it. “We look at the average, but we also look at what the model got wrong. One missed bug or one bad calculation can matter,” said Carl Bennett, CIO of Deloitte Consulting LLP.
In code review, Opus 5.5 caught 72% of known bugs at its lowest effort setting, compared with 56% for Opus 5 at high effort. For business analysis, Deloitte asks three questions:
- Are the calculations right?
- Is it clear what the evidence shows and what the model assumed?
- Does the analysis support the recommendation?
Opus 5.5 met that standard at low effort on many of the tasks Deloitte tested. Deloitte runs the evaluation again for each new type of work.
Deloitte also counts the time people spend reviewing and correcting the work. “If we pay less for an answer but have to run it again or spend more time fixing it, the job can still cost us more,” Bennett said.
Factory: the payoff is a new default
For Factory, which builds AI coding agents for the enterprise, the effort setting affects what customers pay and how long they wait. "We default to the reasoning level that best balances cost and results," said Zimu Li, Member of Technical Staff at Factory.
While that’s historically been a high effort setting, Factory found that Opus 5.5 on medium matched Opus 5 at high on internal evals, while using 20 to 25% fewer output tokens, making it the first Anthropic model Factory would default to at medium effort.
3. Score more than pass or fail
Choosing the right effort level means finding the right balance between quality and cost, so scoring has to go beyond simple pass or fail rates. Box and Deloitte measure factors like how long models take, what their work cost, the repeatability of their results, and what went wrong along the way.
Box: repeated runs reveal consistency
In its model evaluations, Box, an Intelligent Content Management platform, grades the deliverables produced by AI agents using expert-built test cases, not actual customer content.
An expert writes a rubric of weighted criteria for each task, including traps that penalize a model for confidently stating something the documents don’t support. On the same run, Box tracks tokens, cost, time to finish, and tools called. Box also measures consistency across repeated runs, because customers tend to run the same task across every contract or invoice.
"One run tells you what a model can do, repeated runs tell you what it will do," said Yashodha Bhavnani, VP of AI Products at Box. "Inconsistency doesn't just cost you the bad deliverable; it costs you the ability to trust the good ones."
In Box's evaluations, Opus 5.5 used a third of the tokens Opus 5 did to achieve the same level of quality.
Deloitte: count misses and false alarms together
When evaluating code review, Deloitte builds cases with known defects so it can see which bugs a model catches, which it misses, and how often it flags an issue that doesn’t really exist.
"If you measure only bugs caught, you can reward a model for raising every possible concern. If you measure only false alarms, a model that says very little can look good while missing important defects," Bennett said.
Deloitte found that Opus 5.5 caught more of the known bugs while giving reviewers less noise to work through.
4. Check the eval, not just the model
An eval needs upkeep like any other tool. Reading how models handle your hardest tasks shows whether the eval still measures what you built it to measure, and when it’s time to raise the bar.
Optiver: a pitfall no earlier model caught
Optiver’s market-data evaluation gives models trade messages from several data feeds and asks which are worth combining. The messages carry nanosecond timestamps that must be analyzed without losing precision. Humans and models alike often convert those timestamps to standard floating-point data types, which rounds them and distorts the downstream analysis with a timing pattern that isn’t real.
Opus 5.5 noticed that its first calculation produced an unusually regular pattern. It checked the original timestamps, found the rounding, and reran the comparison at full precision. It earned 96.3% of available marks against 93.2% for Opus 5, using 39% fewer output tokens, and ranked first of the eight models Optiver tested.
“We knew that it was a specific item that no prior model had picked up on during any eval, so it was interesting and exciting to see a model find it and handle it correctly,” said Rohan Mirchandani, Senior AI Engineer at Optiver.
That pitfall was one of the last things models consistently failed in its analysis eval, so that benchmark is now near saturation. Optiver plans to build a harder eval in the same domain.
Rogo: retire what every model passes
Rogo works the same way, adding tasks that prove each new capability its product gains and retiring the ones every model now passes. "Treat the eval as a product, not a one-time report," Wang said.
A checklist for your next model eval
Looking across these teams, the same best practices keep showing up:
- Start from the inputs and standards of the real work.
- Sweep every effort level, set a default, and revisit with each new model.
- Score more than the task pass rate, including latency, cost, and variance.
- Retire tasks and build harder ones as your eval nears saturation.
"Evals should be an obsession for any company that builds AI," said Rogo’s Alex Wang.
To build your first eval suite, watch our on-demand session, Evals for AI agents (opens in new tab).