How the Claude Code team uses Artifacts

Some artifacts serve a purpose for a short period of time, others become lasting tools a team comes back to. This is how the Claude Code team tells them apart and keeps the lasting ones up to date.

  • Author Kevin Martin
  • Date December 16, 2026
  • Reading time 9 min
  • Share

In October, the Claude Code team created and shared a "Project Tracker" artifact that held the team's overarching goals, milestones, owners, and rules. That same day, we asked Claude for another artifact, a meeting brief to help us prepare for the first phase of the project. We haven't opened the meeting brief since the meeting, but we continue to update and reference the tracker. It's a living source of truth.

screenshot of a project tracker artifact
A Project Tracker artifact showing the team's goals, milestones, owners, and rules.

Before Claude builds an artifact for us, we ask how long it will stay relevant. A living artifact, one a team depends on, needs an owner and upkeep, which we often delegate to Claude through a routine (a task Claude runs on a schedule). An ephemeral artifact, which nobody will open next week, doesn't need that level of attention.

A screenshot of a meeting brief artifact
A meeting brief artifact for preparing a project's first phase.

This post covers the two kinds of artifacts our teams make, examples of each, how routines and live data keep living artifacts current, and what to save from ephemeral ones before you discard them.

Ask how long an artifact will stay relevant

An artifact (opens in new tab) is anything Claude makes for you. It can be a document, a dashboard, a prototype, or a small interactive tool. While there are many different types of artifacts you can create, we find that they typically fall into two buckets:

  1. Ephemeral artifacts are useful for a short period of time, not maintained, disregarded as time marches forward.
  2. Living artifacts provide lasting value over long periods of time, are frequently maintained or connected to live data, and are referenced or viewed often.

To quickly identify which bucket an artifact falls into, simply ask "How long will this artifact remain relevant?"

We make plenty of both kinds of artifacts, and sometimes they start as one kind and drift into the other. The table below shows where they differ:

Comparing ephemeral vs living artifacts
EphemeralLiving
JobSupports one moment, like a meeting or reviewSupports ongoing work, like a project or a product launch
Who opens itYou and a few others, for that point in timeSomeone comes back on an ongoing basis, even if only you
DataA snapshotLive through Claude Data or refreshed by a routine, with the last refresh time shown
UpkeepNoneA named owner, or a routine
Ends whenSomeone has acted on itThe initiative the artifact was supporting ends
ExamplesMeeting brief or page, rollout timeline, review brief, mockupProgram or project tracker, standing dashboard, reference page

Ephemeral artifacts serve a short-term purpose

We create ephemeral artifacts for a single, typically short-lived purpose, like testing a hypothesis or briefing a reviewer. Here are a few examples:

Testing a hypothesis

One engineer on our team wanted to see where time goes when products are rolling out. Claude built a timeline artifact to help them visualize that. Some bars ran much longer than others, which led the engineer to hypothesize, but when they asked Claude to check their hypothesis, it turned out to be false.

The artifact got one refresh when Claude checked the hypothesis and that was it.

A screenshot of a timeline artifact
A timeline artifact showing how time is allocated during product rollouts.

A temporary catch-all

In October, we hosted some members of the Claude Code community at our office. We wanted to hear from our users directly on how they were leveraging Claude Code and in what ways that the product could improve. When the guests provided feedback, we had Claude add it to one artifact. By the end of the night, it was all in one place, organized by category, so we could identify the common themes and start acting on them.

A screenshot of an event feedback artifact
An artifact collecting community event feedback.

We do the same with whiteboards in Claude Meetings (beta). When we join a call with Claude, we ask it to start a whiteboard so that we can visualize the discussion we're having and track our collective thoughts. Often the whiteboard becomes raw input for another working session, and we discard it once it's been processed.

A screenshot of an artifact visualizing a meeting discussion
A Claude Meetings (beta) whiteboard visualizing the discussion during a call.

Review briefs

Sometimes we have Claude build an artifact that explains a batch of changes posted for review. It introduces those changes from first principles, for a reviewer who often has little or no context. Once that batch merges, the artifact is discarded.

A screenshot of a review brief artifact
A review brief visualizing a batch of changes.

Midputs, between an input and output

Our user research (UXR) team calls the half-finished work Claude makes between the inputs and the outputs "midputs."

In software development, the input is often an idea or hypothesis, the midput is a prototype artifact, and the output is a formal CR, assuming the prototype holds up.

A screenshot of a prototype artifact
A prototype midput that helps teams test ideas.

Before building something with a lot of open design choices, an engineer on our team asked Claude to put every design decision on one artifact. Each had a description, a diagram, an example, and Claude's recommendation with supporting evidence.

The next morning that engineer submitted their picks, overruled Claude on a couple, and Claude started building it in the repo. The midput had done its job and the engineer liked the format enough to have Claude save it as a skill they could rerun later.

A screenshot of a design-decisions artifact
A design-decisions artifact with Claude's recommendation for each choice, later saved as a skill.

Living artifacts give people a reason to come back

Some artifacts remain useful for as long as the work they support. Each example below stays current through a routine or live data from connectors.

An up-to-date document

When the team discusses where a project or program stands, they point to its tracker. They refer to action items by number and link back to it in every weekly recap. Routines in Claude Tag keep it up to date and we log each change, so we have a history of how things shift over time.

A standing dashboard

When we launch a product, our Data Science team creates a dashboard artifact with Claude Data. The dashboard pulls live data through connectors, so we can track KPI's and trend lines. This dashboard artifact becomes the team's reference for what it knows about the product, and keep coming back to it. When we want to track another metric, we ask Claude to add it.

A screenshot of a standing dashboard artifact
A standing dashboard artifact pulls live data through connectors.

A personal review queue

One of our engineers who reviews a lot of critical changes keeps an artifact that lists every change waiting for their review. The artifact shows each change's before-and-after states, including small videos of the UX flows. Claude keeps it current with scheduled tasks (formerly routines, in research preview).

A screenshot of a personal review artifact
A personal review queue with each change's before-and-after states.

Keeping a living artifact current

Most of these work in both Claude Code and the Claude app on web and desktop, on paid plans.

Before you discard an ephemeral artifact, save the prompt or layout

In several of the examples we listed above, the artifacts had a limited shelf life, but we kept parts of them to reuse in the future.

The engineer who had Claude put every design decision on one artifact (see "Midputs") kept the format as a skill they can rerun. A user researcher built an artifact to explore free-text survey answers. It started as a snapshot, but the topic list and filters were worth keeping, so the next day they moved into the team's permanent research tool.

A screenshot of a survey explorer artifact
An artifact for exploring free-text survey answers by topic.

Before you let an ephemeral artifact go, check whether the prompt or the layout are worth keeping.

Getting started

To make an artifact, ask Claude for one and describe what you want to see. Once you get the first version, you can ask for changes in plain language.

If you've never made one, start here:

Make an artifact that shows [what you want to see].

Living artifacts also need upkeep. You can set that up in two ways:

Asking for a living artifact looks like this:

Make an artifact my team can use daily. Pull live data from [connector], and show when the data was last refreshed.

If your team makes artifacts, tell us which ones you kept or threw away, and what we can do to make artifacts better for you and your team.

With thanks to Erik Olesund, Jane Leibrock, Celeste Ridlen, JB Lau, Euan Lau, and Lily Zhao for letting me describe their work, and to Aleksandra Todorova, Addy Osmani, and Lydia Hallie for their reviews.

All images in this blog are illustrative only and do not contain real data or information.

Transform how your organization operates with Claude

Get the developer newsletter

Product updates, how-tos, community spotlights, and more. Delivered monthly to your inbox.

Please provide your email address if you'd like to receive our monthly developer newsletter. You can unsubscribe at any time.