How the product designer who built Claude Design uses it to explore ideas before building them

Nate Parrott, a product designer at Anthropic, shares how he uses Claude Design (in beta) to explore, iterate on, and share visual ideas early, from product prototypes to slide decks and animations.

  • ProductClaude Design
  • DateJuly 24, 2026
  • Reading time11 min
  • Share

In the fall of 2025, I was the only product designer on Claude Code for VS Code, working with two engineers to reimagine everything Claude Code does for a friendly interface outside the terminal. We shipped the beta at the end of September, Opus 4.5 arrived in November, and the Claude Code team started shipping fast and aggressively. The engineers were shipping far more than before, while I was still delivering at the pace I always had. I needed to find a way to catch up.

Claude Code runs in the terminal, where everything is text-based, and my first attempt treated it that way: I copied output into Claude, added screenshots, and asked, "Here's a feature we want to add. Why don't you design it?" The results weren't good. For a month or so, as a side project, I kept looking for ways to improve Claude’s design output.

Giving Claude an HTML playground

Eventually I stumbled onto the answer: Claude is really good with HTML. We think of HTML as the format for websites, but it's also a rich, interactive visual medium: anything you can make in a slide deck, a video file, or a PDF, you can make in a web page. So I prompted Claude to make HTML, and gave it a split-view interface where you could chat on the left and see the output on the right.

That was useful, but product design is driven by applying knowledge of the product and brand you work on, so as a next step I spent a while distilling the essence of Anthropic's brand (the fonts, colors, assets, and principles our products use) into prompts. This way, when I type my prompt into the tool, the output is compliant with the Anthropic brand guide.

I put all that into a small internal prototype and shared it with the team. Product designers picked it up immediately for interactive prototypes. Making a click-through prototype in traditional design tools means mocking up every state of every screen and wiring them together by hand. Here, you hand Claude your assets and say: make it work. Every artifact it delivers has a link you can share the way you'd share a doc.

How Claude Design became a medium for visual work

I first realized how compelling Claude Design was at an idea pitch session during an Anthropic Labs team offsite: every person there threw together slides using it, often in the middle of the meeting before their turn to present. That session convinced the Labs team to staff it, and Claude Design went from a side project to a real project.

We stopped describing it as a tool for product mockups. Claude Design became a tool for producing any kind of visual communication: slide decks, landing pages, one-pagers you print as a PDF, emails, animations, visuals to share on social media. Decks became one of the most common things people made with Claude Design, so they now have their own starting point, Claude Slides, which you can ask for in any conversation with Claude or start from the Artifacts tab. I think of it as one click above product design: you collaborate with Claude on visuals whose main job is communication and ideation.

As models get better at vision, so does the range and quality of work Claude Design can do. Our latest Opus-class model, Claude Opus 5, is better than previous Opus models at reading charts, diagrams, and screenshots, making it powerful when paired with Claude Design for creating presentation-worthy decks and memos.

What Claude Design is not meant to do

Claude Design doesn't have an image model and isn’t built for image generation, so it's a poor fit for logo design—though that hasn’t stopped people from trying. The better approach here is to bring in the logo and assets you already have. The rest of the product works the same way: Claude creates options and starting points so you don’t have to stare at a blank canvas, and you choose what's good on its own, or as a combination of multiple versions.

And if you're shipping production software, stick with Claude Code. Claude Code is for coding; Claude Design is for the other parts of the design work: early ideation, collaboration, or getting buy-in on a direction before anyone commits to building it. Claude Design now works inside Claude Code, so you can ask for a design from the session you already have open, on desktop or in the terminal, or use /design to create, edit, and sync design projects. When a design is ready to become software, hand it to Claude Code, which continues from your existing work instead of starting over from a screenshot. As models get better at building production software, the work that matters most moves earlier in the process: having good ideas, getting everyone aligned, and collecting feedback while an idea is still early.

How I use Claude Design in my daily work

I use Claude Design every day for what you’d call bread-and-butter design work: wireframing early ideas, or generating 15 versions of a flow to collect feedback from colleagues. Some recent examples from my own work:

  • The Claude Design intro animation. The animation that plays when you sign up for Claude Design was made in the tool itself, but not directly: I'm not an animator, so I first had Claude Design build me a bespoke video editor, then used that editor to make the animation.
  • A subway-times app with adjustable animation controls for dialing in the physics of the motion.
  • Instagram-style color controls. I asked Claude to let me tweak an app's color scheme with sliders and presets rather than describing colors in words.
  • A redesign of Claude Design itself. Two teammates, Helen and Andrew, and I have been riffing on a new design for the editor, inside the tool. We won't ship it as-is, but it's how we explore what the product could become.

Best practices for using Claude Design

  1. Do the thinking before you prompt. The best and most efficient way to get output that matches your vision is to tell Claude what you need up front. I spend a lot of time writing prompts before I design. Sometimes I dictate them in Claude Design with the voice button. Other times I type them in the Notes app on my phone from the couch, or record a voice note on a walk and paste the transcript later. Whichever method of communicating you prefer, figure out what you want while you're away from the computer, so Claude can execute your exact vision when you sit down.
  2. Tell Claude what it should look like. Left undirected, Claude picks one of its favorite aesthetics. You'd probably recognize them. Head that off by specifying fonts and colors, or providing a moodboard of images for inspiration, or asking Claude to brainstorm font-and-color pairings and going back and forth until a pairing feels right.
  3. Turn recurring work into a design system. Bring in your brand files and assets (logos, slide decks, screenshots, typography specs, anything else you reuse) as raw uploads, design files, or a GitHub repo, and Claude will analyze them and generate a design system. You can keep more than one. From then on, Claude builds with your components and checks its output against the system and corrects it before you see it, so each artifact starts from your choices rather than a blank slate. For larger teams, an admin can approve one standard system and lock down edits.
  4. Ask for ten options, then remix. Most of them won't be good, and that's fine; one or two will be. Then say, "I like option B and a little of option D. Give me five riffs that smoosh those together."
  5. Sketch what you can't describe. If you have a layout in your head and no words for it, draw it on paper and upload a photo.
  6. Point and talk. Instead of writing a paragraph identifying which element you mean, click on it and speak. You need to have dictation enabled on your device, then select “comment” and click into the comment box. Your words will appear in the comment box as if you are typing.
  7. Wireframe first when fidelity doesn't matter. Asking for wireframes is much faster, and it keeps Claude focused on the higher-level structure of a design instead of the visuals. This is a great way to try many different ideas quickly.
  8. Make the last mile manual. Use the direct editing tools (rearrange, delete, edit text, resize, change colors) for final touches instead of prompting for them. Direct edits use no tokens, and small calls like sizing and alignment are better eyeballed anyway.
  9. Give Claude your real context. If you're designing a feature for an existing app or website, connect GitHub, or work from your local codebase in Claude Code: Claude will fetch your components and existing screens and use them as a starting point, and with a few tries it can recreate your existing designs with pretty high fidelity. If you ask for a design in the middle of a conversation, Claude builds from the files and analysis already in it and references your memory, projects, and skills. Connectors and web search work too, whenever the design depends on outside information.
  10. Keep working alongside Claude. You don’t have to wait for Claude to deliver a finished result before prompting new changes or tasks. You can queue up multiple messages at once, or keep talking while Claude is still working on the previous turn.

Make it alive

There's a Bret Victor talk every designer should watch at some point, called Stop Drawing Dead Fish. From the blurb: "Everything we draw should be alive by default."

I'd encourage designers, in Claude Design or any other tool, to think about how to make their creations alive. My favorite Claude Design creations are the ones that don't fit into existing boxes: docs with interactive simulations, slide decks that talk to you, diagrams that are also videos, designs that are also their own editors. Code, specifically HTML, is an amazing medium for creativity, and it's finally somewhat easy for designers to create with.

Claude Design took its current shape because people at Anthropic kept finding uses I hadn't planned for. It now works inside any conversation with Claude, including Claude Code and the Artifacts tab, in beta on paid plans. If you already work at claude.ai/design, nothing changes for you. It is now available in beta on Claude Pro, Max, Ultra, Team, and Enterprise plans. Try it and take it somewhere we haven't thought of yet.

This article was written by Nate Parrott, a product designer at Anthropic, and expresses his opinions, usage patterns, and advice on Claude Design.

‍

Transform how your organization operates with Claude

Get the developer newsletter

Product updates, how-tos, community spotlights, and more. Delivered monthly to your inbox.

Please provide your email address if you'd like to receive our monthly developer newsletter. You can unsubscribe at any time.