Claude Code power user customization: How to configure hooks

Learn how to configure Claude Code hooks to automate repetitive tasks, enforce project rules, and inject dynamic context into your coding sessions.

  • ProductClaude Code
  • DateDecember 11, 2025
  • Reading time14 min
  • Share

Even a smooth Claude Code workflow accumulates friction points over time. Every time Claude writes a file, Prettier needs to run manually. Every time it runs npm test, the same permission prompt appears. Every session starts with pasting the same boilerplate project context into the first message.

The good news? Hooks eliminate these friction points. They act as triggers you can configure to fire before or after certain actions, allowing you to inject custom logic, scripts, and commands directly into Claude's operations.

This article covers advanced configuration for developers already familiar with Claude Code basics. By the end of this article, you'll understand the eight hook types, when to use each one, how to configure them, and how to debug them when things go wrong.

Let’s dive in.

What is a hook?

A hook is a custom shell command that you create to execute automatically when a targeted event occurs in your Claude Code session, such as when Claude is about to write a file or when you submit a prompt. You can designate hooks for a huge range of things: intercepting actions before they execute, injecting agent context, automating approvals, or blocking operations before they happen.

Hooks are configured in your settings files using a JSON structure with event names, matchers (to filter which tools trigger the hook), and the commands to run. They execute in your local environment with your user permissions, receiving information about the triggering event via stdin and communicating back through exit codes and stdout. This gives you precise control over Claude Code behavior without modifying the tool itself.

Why use hooks in Claude Code?

Hooks solve three categories of problems.

First, they eliminate repetitive manual steps. Instead of running your formatter after every file change, a PostToolUse hook handles it automatically. Instead of approving npm test for the hundredth time, a PermissionRequest hook auto-approves it.

Second, hooks enforce project-specific rules automatically. You can block dangerous commands before they execute, validate file paths before writes, or ensure naming conventions are followed. These guardrails run every time, not only when you remember to check.

Third, hooks inject dynamic context without manual effort. A SessionStart hook can feed Claude your current git status and TODO list. A UserPromptSubmit hook can append your sprint priorities to every request. Claude stays informed without you repeating yourself.

Claude Code hook types and when to use them

Claude Code provides eight hook events that cover the full lifecycle of a session, from startup through tool execution to completion. Each fires at a specific moment, giving you precise control over when your automation runs. Choosing the right hook depends on what you want to accomplish.

Hooks at a glance

You can remove this line if a caption isn't needed
HookWhen it firesCommon uses
PreToolUseBefore a tool executesBlock dangerous commands, validate file paths, auto-approve safe operations
PermissionRequestBefore a permission dialog appearsAuto-approve test commands, block access to sensitive files
PostToolUseAfter a tool completesRun formatters, trigger linters, log file changes
PreCompactBefore context compactionBack up transcripts, preserve important decisions
SessionStartWhen a session begins or resumesInject git status, load TODO lists, set environment context
StopWhen Claude finishes respondingVerify task completion, run tests, generate summaries
SubagentStopWhen a subagent completesValidate subagent output, trigger follow-up actions
UserPromptSubmitWhen you submit a promptInject sprint context, validate requests, add dynamic context

PreToolUse

This is the most commonly used hook, firing after Claude chooses a tool to use but before the tool actually executes. Your script can inspect the planned action and approve it, block it, request user confirmation, or modify the parameters, using a matcher to filter which tools trigger this hook.

This PreToolUse hook example evaluates file writes before they execute. Claude reviews the planned action against the specified criteria and can approve, block, or flag concerns based on the prompt logic.

{
  "hooks": {
    "PreToolUse": [
      {
        "matcher": "Write",
        "hooks": [
          {
            "type": "command",
            "command": "/path/to/validate-file-path.sh"
          }
        ]
      }
    ]
  }
}

When to use PreToolUse:

  • Blocking dangerous Bash commands like rm -rf or force pushes
  • Auto-approving safe, repetitive operations to reduce prompt fatigue
  • Validating file paths before writes to prevent accidental overwrites
  • Modifying tool inputs to inject project-specific defaults

PermissionRequest

This hook fires when Claude would normally show a permission dialog. This hook intercepts the moment before you would see a confirmation prompt, letting your script decide whether to allow, deny, or still ask the user.

{
  "hooks": {
    "PermissionRequest": [
      {
        "matcher": "Bash(npm test*)",
        "hooks": [
          {
            "type": "command",
            "command": "/path/to/validate-test-command.sh"
          }
        ]
      }
    ]
  }
}

This example auto-approves any Bash command starting with npm test. The matcher pattern can include arguments for finer control.

When to use PermissionRequest:

  • Auto-approving test commands you run dozens of times per session
  • Blocking write access to production configuration files
  • Allowing read operations on specific directories without prompts
  • Denying any command that matches a dangerous pattern

PostToolUse

Fires immediately after a tool completes successfully. Your script receives information about what happened, including the tool output, using matchers to filter which tools trigger it.

This example of PostToolUse runs Prettier on any file Claude writes or edits. The pipe syntax in the matcher means it triggers for both Write and Edit tools.

{
  "hooks": {
    "PostToolUse": [
      {
        "matcher": "Write|Edit",
        "hooks": [
          {
            "type": "command",
            "command": "prettier --write \"$CLAUDE_TOOL_INPUT_FILE_PATH\""
          }
        ]
      }
    ]
  }
}

When to use PostToolUse:

  • Running Prettier, Black, or gofmt after every file write to enforce formatting
  • Logging all file modifications to an audit trail
  • Triggering linters and showing warnings after code changes
  • Sending notifications when certain operations complete

PreCompact

Fires before Claude compacts the conversation context to free up space. Compaction summarizes older parts of the conversation, which means some details get lost. This hook gives you a chance to preserve information before that happens.

This PreCompact example backs up the transcript before automatic compaction. The matcher can be "auto" or "manual" so you can distinguish between automatic compaction and user-triggered compaction events.

{
  "hooks": {
    "PreCompact": [
      {
        "matcher": "auto",
        "hooks": [
          {
            "type": "command",
            "command": "/path/to/backup-transcript.sh"
          }
        ]
      }
    ]
  }
}

When to use PreCompact:

  • Backing up the full transcript to a file before summarization
  • Extracting and saving important decisions or code snippets
  • Logging session milestones for later review

SessionStart

Fires when Claude Code starts a new session or resumes an existing one. Whatever your script outputs gets added to the conversation context, so Claude starts with that information already loaded.

{
  "hooks": {
    "SessionStart": [
      {
        "hooks": [
          {
            "type": "command",
            "command": "git status --short && echo '---' && cat TODO.md"
          }
        ]
      }
    ]
  }
}

Every session starts with Claude knowing your current git status and TODO list. Stdout automatically becomes context.

When to use SessionStart:

  • Feeding Claude your current git branch and recent commits
  • Loading the contents of your TODO list or sprint backlog
  • Injecting environment-specific configuration details

Stop

Fires when Claude finishes responding and would normally wait for your next input. Your script can inspect what Claude produced and decide whether the task is truly complete.

The script can return JSON with "continue": true to make Claude continue working, which is useful for multi-step workflows:

{
  "hooks": {
    "Stop": [
      {
        "hooks": [
          {
            "type": "prompt",
            "prompt": "Review whether the task is complete. If all requirements are met, respond with 'complete'. If work remains, respond with 'continue' and specify what still needs to be done."
          }
        ]
      }
    ]
  }
}

When to use Stop:

  • Forcing Claude to continue until all items in a checklist are done
  • Verifying that tests pass before considering a task complete
  • Triggering summary generation at the end of a session
  • Checking that generated code compiles before stopping

SubagentStop

This hook fires whenever a subagent created via the Task tool finishes. Works the same way as Stop, but triggers specifically when a subagent completes its action (rather than the main agent). The configuration of SubagentStop mirrors the Stop hook structure:

{
  "hooks": {
    "SubagentStop": [
      {
        "hooks": [
          {
            "type": "prompt",
            "prompt": "Evaluate the subagent's output. Verify the task was completed correctly and the results meet quality standards. If the output is satisfactory, respond with 'accept'. If issues exist, respond with 'reject' and explain what needs to be fixed."
          }
        ]
      }
          ]
  }
}

When to use SubagentStop:

  • Validating that subagent output meets quality criteria
  • Triggering follow-up actions based on subagent results
  • Logging subagent activity for debugging or auditing

UserPromptSubmit

Fires when you submit a prompt, before Claude processes it. Whatever your script outputs via stdout gets added to Claude's context along with your prompt, which makes UserPromptSubmit useful for dynamically injecting information that Claude should consider.

In this example, every time you submit a prompt, Claude receives the contents of your sprint context file. This keeps Claude informed about current priorities without you needing to restate them.

{
  "hooks": {
    "UserPromptSubmit": [
      {
        "hooks": [
          {
            "type": "command",
            "command": "cat ./current-sprint-context.md"
          }
        ]
      }
    ]
  }
}

When to use UserPromptSubmit:

  • Injecting current sprint context or project priorities with every prompt
  • Validating prompts before they reach Claude
  • Blocking certain types of requests based on content
  • Adding dynamic context like recent error logs or test results

Configuration and file locations

Hooks live in JSON settings files at three levels. Project-level hooks go in .claude/settings.json within your repository, making them shareable with your team. User-level hooks go in ~/.claude/settings.json and apply across all your projects. Local project hooks go in .claude/settings.local.json for personal configuration you don't want to commit.

Project-level settings take precedence over user-level settings. There are also enterprise-managed policy settings available for organizational control. For complete details, see the Claude Code settings information.

Pro tip: This is the same file where you can set granular permissions for Claude actions, at the project, user, or local levels. For example, you can explicitly allow Claude to read all files in a directory so that you don't have to approve it every time, or block any modification of sensitive files.

Matcher syntax

Matchers are how you filter which tools can trigger your hook. They only apply to PreToolUse, PostToolUse, and PermissionRequest hooks.

Simple string matching works exactly as you'd expect: "Write" matches only the Write tool.

For example:

{
  "hooks": {
    "PreToolUse": [
      {
        "matcher": "Write",
        "hooks": [
          {
            "type": "command",
            "command": "your-command-here"
          }
        ]
      }
    ]
  }
}

The pipe syntax lets you match multiple tools: "Write|Edit" triggers for either, whereas wildcards match everything: "*" or an empty string matches all tools.

Note: Matchers are case sensitive, so "bash" won't be matched to the Bash tool.

For finer control, argument patterns like "Bash(npm test*)" can match specific command arguments. MCP tool patterns follow the format "mcp__memory__.*" for Model Context Protocol tools.

Input, output, and structured responses

What hooks receive

All hooks receive JSON via stdin containing session information and event-specific data. Common fields include: session_id, transcript_path, cwd, permission_mode, and hook_event_name.

Additionally, tool-related hooks also receive tool_name and tool_input. This data lets your scripts make informed decisions about how to respond.

How hooks respond

Exit codes determine the basic outcome. Exit code 0 means success, and stdout either gets processed for JSON or added to context. Exit code 2 means a blocking error: stderr becomes the error message and the action gets prevented.

Other exit codes indicate non-blocking errors, with stderr shown in verbose mode.

Beyond exit codes, hooks can return structured JSON for more control. Fields include: decision (approve, block, allow, or deny), reason (explanation shown to Claude), continue (for Stop hooks to force continuation), and updatedInput (to modify tool parameters before execution).

Environment and execution

Hooks have access to environment variables, including: CLAUDE_PROJECT_DIR for the project root path, CLAUDE_CODE_REMOTE which is true for web environments, and CLAUDE_ENV_FILE for SessionStart hooks to persist variables. Standard environment variables from your shell are also accessible.

Also of note: Hooks have a 60-second default timeout, configurable per hook. When multiple hooks match an event, they run in parallel. Identical commands are automatically deduplicated.

Security considerations

Hooks execute arbitrary shell commands with your user permissions. Claude Code includes a safeguard: direct edits to hook configuration files require review in the /hooks menu before taking effect. This prevents malicious code from silently adding hooks to your configuration.

However, if you configure and approve hooks, they will execute at your permission levels.

Pro tip: Before you run any commands in an environment, consider the risks. If you're going to run commands with hooks, consider good practices like: validating and sanitizing inputs from stdin, quoting shell variables to prevent injection, using absolute paths for scripts, and avoiding processing sensitive files like .env or credentials.

Debugging and testing

Claude Code logs everything to transcript files, which provides visibility into tool calls and responses without any setup. Every hook receives a transcript_path field pointing to a JSONL file containing the full session history. You can use a SessionStart hook to log where each transcript lives:

{
  "hooks": {
    "SessionStart": [
      {
        "hooks": [
          {
            "type": "command",
            "command": "jq -r '\"Session: \" + .transcript_path' >> ~/.claude/sessions.log"
          }
        ]
      }
    ]
  }
}

Then tail that transcript to watch Claude work in real time: tail -f /path/to/transcript.jsonl | jq .

Hook-specific debugging

For hook-specific debugging, add logging to your hook scripts. The transcript files will show what Claude did, but not why your hook took the action to approve or block something.

With a little extra effort you can add a small bash script that will wrap your tools and log the additional information. For example, log-wrapper.sh:

#!/bin/bash
LOG=~/.claude/hooks.log
INPUT=$(cat)

TOOL=$(echo "$INPUT" |
 jq -r '.tool_name // "n/a"')
EVENT=$(echo "$INPUT" | jq -r '.hook_event_name // "n/a"')

echo "=== $(date) | $EVENT | $TOOL ===" >> "$LOG"

echo "$INPUT" | "$1"
CODE=$?

echo "Exit: $CODE" >> "$LOG"
exit $CODE

This small wrapper script captures stdin into a variable, logs the timestamp and tool name, then pipes the input to your actual tool.

Once you have log-wrapper.sh written, you would then prepend it to the tool call in the hook:

{
  "hooks": {
    "PreToolUse": [
      {
        "matcher": "Bash",
        "hooks": [
          {
            "type": "command",
            "command": "log-wrapper.sh your-tool-command.py"
          }
        ]
      }
    ]
  }
}

Pro tip: For more debugging tips, check out the Claude Code debugging documentation.

Building your own hooks

Start with one simple hook that solves an actual friction point in your workflow. The PostToolUse formatter hook is a good first choice since the feedback is immediate and visible. Once that works, expand based on what you learn.

For complete reference documentation including all available fields and advanced patterns, see the official hooks documentation.

Hooks let you shape Claude Code to match your workflow rather than adapting your workflow to the tool. When you invest in configuring hooks, it pays off every session.

Start using hooks to customize your Claude Code workflows today.

Transform how your organization operates with Claude

Get the developer newsletter

Product updates, how-tos, community spotlights, and more. Delivered monthly to your inbox.

Please provide your email address if you'd like to receive our monthly developer newsletter. You can unsubscribe at any time.

Claude Code power user customization: How to configure hooks | Claude by Anthropic