How to create Skills: Key steps, limitations, and examples

Learn how to write tailored skills that deliver stronger, more effective outputs from Claude.

  • ProductClaude apps
  • DateNovember 19, 2025
  • Reading time14 min
  • Share

Skills are custom instructions that extend Claude's capabilities for specific tasks or domains.

When you create a skill via a SKILL.md file, you're teaching Claude how to handle specific scenarios more effectively. The power of skills lies in their ability to encode institutional knowledge, standardize outputs, and handle complex multi-step workflows that would otherwise require repeated explanation or investment in building a custom agent.

Learn how to create skills that transform Claude from general-purpose assistant into specialized expert for your specific workflows either with our skill creator template or manually. (Pro-tip: to make it easy, we recommend building your SKILL.md file with this template and tailoring from there).

Creating a skill in 5 steps

Follow this structured approach to build skills that trigger more reliably.

1. Understand the core requirements

Before writing anything, clarify what problem your skill solves. Strong skills address concrete needs with measurable outcomes. "Extract financial data from PDFs and format as CSV" beats "Help with my finance stuff" because it specifies the input format, the operation, and the expected output.

Start by asking yourself: What specific task does this skill accomplish? What triggers should activate it? What does success look like? What are the edge cases or limitations?

2. Write the name

Your skill needs three core components: name (clear identifier), description (when to activate), and instructions (how to execute). In fact, the name and description are the only parts of the SKILL.md file that influence triggering, in other words, the ability for Claude to call a skill for specialized knowledge or workflows.

The name should be straightforward and descriptive. Use lowercase with hyphens (e.g., pdf-editor, brand-guidelines). Keep it short and clear.

3. Write the description field

The description determines when your skill activates, making it the most critical component. Write it from Claude's perspective, focusing on triggers, capabilities, and use cases.

A strong description balances several elements: specific capabilities, clear triggers, relevant context, and boundaries.

Weak description:

This skill helps with PDFs and documents.

Strong description:

Comprehensive PDF manipulation toolkit for extracting text and tables, creating new PDFs, merging/splitting documents, and handling forms. When Claude needs to fill in a PDF form or programmatically process, generate, or analyze PDF documents at scale. Use for document workflows and batch operations. Not for simple PDF viewing or basic conversions.

The stronger version gives Claude multiple data points: specific verbs (extract, create, merge), concrete use cases (form filling, batch operations), and clear boundaries (not for simple viewing).

4. Write the main instructions

Your instructions should be structured, scannable, and actionable. Use markdown headers, bullet points for options, and code blocks for examples.

Structure with clear hierarchy: overview, prerequisites, execution steps, examples, error handling, and limitations. Break complex workflows into discrete phases with clear inputs and outputs.

Include concrete examples showing correct usage. Specify what the skill cannot do to prevent misuse and manage expectations. Your SKILL.md file can also include additional reference files and assets to provide even more clarity and guidance around what you’re asking the agent to do when the skill is triggered.

5. Upload your skill

Depending on what Claude surface you’re building on, here’s how to upload your skill for use:

  • Claude.ai (Claude apps): Go to Settings and add your custom skill there. Custom skills require a Pro, Max, Ultra, Team, or Enterprise plan with code execution enabled. Skills uploaded here are individual to each user. They are not shared organization-wide and cannot be centrally managed by admins.
  • Claude Code: Create a skills/ directory in your plugin or project root and add skill folders containing SKILL.md files. Claude discovers and uses them automatically when the plugin is installed. Example structure:
my-project/
├── skills/
│   └── my-skill/
│       └── SKILL.md
  • Claude Developer Platform: Upload skills via the Skills API (/v1/skills endpoints). Use a POST request with the required beta headers:
curl -X POST "https://api.anthropic.com/v1/skills" \
  -H "x-api-key: $ANTHROPIC_API_KEY" \
  -H "anthropic-version: 2023-06-01" \
  -H "anthropic-beta: skills-2025-10-02" \
  -F "display_title=My Skill Name" \
  -F "files[]=@my-skill/SKILL.md;filename=my-skill/SKILL.md"

4. Testing and validation

Test your skill with realistic scenarios before deploying it. Systematic testing reveals gaps in instructions, ambiguities in descriptions, and unexpected edge cases that only surface during actual use.

Create a test matrix covering three scenarios:

  • Normal operations: Test the skill with typical requests it should handle perfectly. If you built a financial analysis skill, try "analyze Microsoft's latest earnings" or "build a datapack for this 10-K filing." These baseline tests confirm your instructions work as intended.
  • Edge cases: Test with incomplete or unusual inputs. What happens when data is missing? When file formats are unexpected? When users provide ambiguous instructions? Your skill should handle these gracefully—either producing degraded but useful output or explaining what's needed to proceed.
  • Out-of-scope requests: Test with tasks that seem related but shouldn't trigger your skill. If you built an NDA review skill, try requesting "review this employment agreement" or "analyze this lease." The skill should stay dormant, letting other skills or general Claude capabilities handle the request.

Consider implementing the following tests for even deeper validation:

  • Triggering tests: Does the skill activate when expected? Test with both explicit requests ("use the financial datapack skill to analyze this company") and natural requests ("help me understand this company's financials"). Does it stay inactive when irrelevant? A well-scoped skill knows when not to activate. Test similar but distinct requests to verify boundaries.
  • Functional tests: These include output consistency (do multiple runs with similar inputs produce comparable results?), usability (can someone unfamiliar with the domain use it successfully?), and documentation accuracy (do your examples match actual behavior?).

5. Iterate based on usage

Monitor how your skill performs in real-world usage. Refine descriptions if triggering is inconsistent. Clarify instructions if outputs vary unexpectedly. As with prompts, the best skills evolve through practical application.

General best practices for creating skills

These principles help you create skills that are maintainable, reusable, and genuinely useful rather than theoretical.

Start with use cases

Don't write skills speculatively. Build them when you have real, repeated tasks. The best skills solve problems you encounter regularly.

Before creating a skill, ask: Have I done this task at least five times? Will I do it at least ten more times? If yes, a skill makes sense.

Define success criteria—and include it in the skill

Tell Claude what a good out looks like. If you're creating financial reports, specify required sections, formatting standards, validation checks, and quality thresholds. Include these criteria in your instructions so Claude can self-check.

Use the Skill-Creator skill

The skill-creator skill guides you through creating well-structured skills. It asks clarifying questions, suggests description improvements, and helps format instructions properly. Available in the Skills repository on GitHub and directly via Claude.ai, it's particularly valuable for your first few skills.

Skill limitations and considerations

Understanding how skills work—and their boundaries—helps you design more effective skills and set appropriate expectations.

Skill triggering

Claude evaluates skill descriptions against your request to determine relevance. This isn't keyword matching—Claude understands semantic relationships. However, vague descriptions reduce triggering accuracy.

Multiple skills can activate simultaneously if they address different aspects of a complex task. Overly generic descriptions cause inappropriate activation, while missing use cases cause missed activations.

Appropriate file sizes

When writing skills, avoid bloating the context window with unnecessary content. Consider whether each piece of information needs to be loaded every time, or only conditionally.

Use a "menu" approach: if your skill covers multiple distinct processes or options, the SKILL.md should describe what's available and use relative paths to reference separate files for each. Claude then reads only the file relevant to the user's task, leaving the others untouched for that conversation.

These separate files don't need to represent mutually exclusive paths. The key principle is breaking content into reasonable chunks and letting Claude select what's needed based on the task at hand.

‍Real-world skills examples

Skill example #1: docx creation skill

#---
name: docx
description: "Comprehensive document creation, editing, and analysis with support for tracked changes, comments, formatting preservation, and text extraction. When Claude needs to work with professional documents (.docx files) for: (1) Creating new documents, (2) Modifying or editing content, (3) Working with tracked changes, (4) Adding comments, or any other document tasks"
license: Proprietary. LICENSE.txt has complete terms
---

# DOCX creation, editing, and analysis

## Overview

A user may ask you to create, edit, or analyze the contents of a .docx file. A .docx file is essentially a ZIP archive containing XML files and other resources that you can read or edit. You have different tools and workflows available for different tasks.

## Workflow Decision Tree

### Reading/Analyzing Content
Use "Text extraction" or "Raw XML access" sections below

### Creating New Document
Use "Creating a new Word document" workflow

### Editing Existing Document
- **Your own document + simple changes**
  Use "Basic OOXML editing" workflow

- **Someone else's document**
  Use **"Redlining workflow"** (recommended default)

- **Legal, academic, business, or government docs**
  Use **"Redlining workflow"** (required)

## Reading and analyzing content

### Text extraction
If you just need to read the text contents of a document, you should convert the document to markdown using pandoc. Pandoc provides excellent support for preserving document structure and can show tracked changes:

```bash
# Convert document to markdown with tracked changes
pandoc --track-changes=all path-to-file.docx -o output.md
# Options: --track-changes=accept/reject/all
```

### Raw XML access
You need raw XML access for: comments, complex formatting, document structure, embedded media, and metadata. For any of these features, you'll need to unpack a document and read its raw XML contents.

#### Unpacking a file
`python ooxml/scripts/unpack.py <office_file> <output_directory>`

#### Key file structures
* `word/document.xml` - Main document contents
* `word/comments.xml` - Comments referenced in document.xml
* `word/media/` - Embedded images and media files
* Tracked changes use `<w:ins>` (insertions) and `<w:del>` (deletions) tags

## Creating a new Word document

When creating a new Word document from scratch, use **docx-js**, which allows you to create Word documents using JavaScript/TypeScript.

### Workflow
1. **MANDATORY - READ ENTIRE FILE**: Read [`docx-js.md`](docx-js.md) (~500 lines) completely from start to finish. **NEVER set any range limits when reading this file.** Read the full file content for detailed syntax, critical formatting rules, and best practices before proceeding with document creation.
2. Create a JavaScript/TypeScript file using Document, Paragraph, TextRun components (You can assume all dependencies are installed, but if not, refer to the dependencies section below)
3. Export as .docx using Packer.toBuffer()

## Editing an existing Word document

When editing an existing Word document, use the **Document library** (a Python library for OOXML manipulation). The library automatically handles infrastructure setup and provides methods for document manipulation. For complex scenarios, you can access the underlying DOM directly through the library.

### Workflow
1. **MANDATORY - READ ENTIRE FILE**: Read [`ooxml.md`](ooxml.md) (~600 lines) completely from start to finish. **NEVER set any range limits when reading this file.** Read the full file content for the Document library API and XML patterns for directly editing document files.
2. Unpack the document: `python ooxml/scripts/unpack.py <office_file> <output_directory>`
3. Create and run a Python script using the Document library (see "Document Library" section in ooxml.md)
4. Pack the final document: `python ooxml/scripts/pack.py <input_directory> <office_file>`

The Document library provides both high-level methods for common operations and direct DOM access for complex scenarios.

## Redlining workflow for document review

This workflow allows you to plan comprehensive tracked changes using markdown before implementing them in OOXML. **CRITICAL**: For complete tracked changes, you must implement ALL changes systematically.

**Batching Strategy**: Group related changes into batches of 3-10 changes. This makes debugging manageable while maintaining efficiency. Test each batch before moving to the next.

**Principle: Minimal, Precise Edits**
When implementing tracked changes, only mark text that actually changes. Repeating unchanged text makes edits harder to review and appears unprofessional. Break replacements into: [unchanged text] + [deletion] + [insertion] + [unchanged text]. Preserve the original run's RSID for unchanged text by extracting the `<w:r>` element from the original and reusing it.

Example - Changing "30 days" to "60 days" in a sentence:
```python
# BAD - Replaces entire sentence
'<w:del><w:r><w:delText>The term is 30 days.</w:delText></w:r></w:del><w:ins><w:r><w:t>The term is 60 days.</w:t></w:r></w:ins>'

# GOOD - Only marks what changed, preserves original <w:r> for unchanged text
'<w:r w:rsidR="00AB12CD"><w:t>The term is </w:t></w:r><w:del><w:r><w:delText>30</w:delText></w:r></w:del><w:ins><w:r><w:t>60</w:t></w:r></w:ins><w:r w:rsidR="00AB12CD"><w:t> days.</w:t></w:r>'
```

### Tracked changes workflow

1. **Get markdown representation**: Convert document to markdown with tracked changes preserved:
   ```bash
   pandoc --track-changes=all path-to-file.docx -o current.md
   ```

2. **Identify and group changes**: Review the document and identify ALL changes needed, organizing them into logical batches:

   **Location methods** (for finding changes in XML):
   - Section/heading numbers (e.g., "Section 3.2", "Article IV")
   - Paragraph identifiers if numbered
   - Grep patterns with unique surrounding text
   - Document structure (e.g., "first paragraph", "signature block")
   - **DO NOT use markdown line numbers** - they don't map to XML structure

   **Batch organization** (group 3-10 related changes per batch):
   - By section: "Batch 1: Section 2 amendments", "Batch 2: Section 5 updates"
   - By type: "Batch 1: Date corrections", "Batch 2: Party name changes"
   - By complexity: Start with simple text replacements, then tackle complex structural changes
   - Sequential: "Batch 1: Pages 1-3", "Batch 2: Pages 4-6"

3. **Read documentation and unpack**:
   - **MANDATORY - READ ENTIRE FILE**: Read [`ooxml.md`](ooxml.md) (~600 lines) completely from start to finish. **NEVER set any range limits when reading this file.** Pay special attention to the "Document Library" and "Tracked Change Patterns" sections.
   - **Unpack the document**: `python ooxml/scripts/unpack.py <file.docx> <dir>`
   - **Note the suggested RSID**: The unpack script will suggest an RSID to use for your tracked changes. Copy this RSID for use in step 4b.

4. **Implement changes in batches**: Group changes logically (by section, by type, or by proximity) and implement them together in a single script. This approach:
   - Makes debugging easier (smaller batch = easier to isolate errors)
   - Allows incremental progress
   - Maintains efficiency (batch size of 3-10 changes works well)

   **Suggested batch groupings:**
   - By document section (e.g., "Section 3 changes", "Definitions", "Termination clause")
   - By change type (e.g., "Date changes", "Party name updates", "Legal term replacements")
   - By proximity (e.g., "Changes on pages 1-3", "Changes in first half of document")

   For each batch of related changes:

   **a. Map text to XML**: Grep for text in `word/document.xml` to verify how text is split across `<w:r>` elements.

   **b. Create and run script**: Use `get_node` to find nodes, implement changes, then `doc.save()`. See **"Document Library"** section in ooxml.md for patterns.

   **Note**: Always grep `word/document.xml` immediately before writing a script to get current line numbers and verify text content. Line numbers change after each script run.

5. **Pack the document**: After all batches are complete, convert the unpacked directory back to .docx:
   ```bash
   python ooxml/scripts/pack.py unpacked reviewed-document.docx
   ```

6. **Final verification**: Do a comprehensive check of the complete document:
   - Convert final document to markdown:
     ```bash
     pandoc --track-changes=all reviewed-document.docx -o verification.md
     ```
   - Verify ALL changes were applied correctly:
     ```bash
     grep "original phrase" verification.md  # Should NOT find it
     grep "replacement phrase" verification.md  # Should find it
     ```
   - Check that no unintended changes were introduced


## Converting Documents to Images

To visually analyze Word documents, convert them to images using a two-step process:

1. **Convert DOCX to PDF**:
   ```bash
   soffice --headless --convert-to pdf document.docx
   ```

2. **Convert PDF pages to JPEG images**:
   ```bash
   pdftoppm -jpeg -r 150 document.pdf page
   ```
   This creates files like `page-1.jpg`, `page-2.jpg`, etc.

Options:
- `-r 150`: Sets resolution to 150 DPI (adjust for quality/size balance)
- `-jpeg`: Output JPEG format (use `-png` for PNG if preferred)
- `-f N`: First page to convert (e.g., `-f 2` starts from page 2)
- `-l N`: Last page to convert (e.g., `-l 5` stops at page 5)
- `page`: Prefix for output files

Example for specific range:
```bash
pdftoppm -jpeg -r 150 -f 2 -l 5 document.pdf page  # Converts only pages 2-5
```

## Code Style Guidelines
**IMPORTANT**: When generating code for DOCX operations:
- Write concise code
- Avoid verbose variable names and redundant operations
- Avoid unnecessary print statements

## Dependencies

Required dependencies (install if not available):

- **pandoc**: `sudo apt-get install pandoc` (for text extraction)
- **docx**: `npm install -g docx` (for creating new documents)
- **LibreOffice**: `sudo apt-get install libreoffice` (for PDF conversion)
- **Poppler**: `sudo apt-get install poppler-utils` (for pdftoppm to convert PDF to images)
- **defusedxml**: `pip install defusedxml` (for secure XML parsing)

What makes it strong: Provides a clear decision tree that routes Claude to the right workflow based on task type, uses progressive disclosure to keep the main file lean while referencing detailed implementation files only when needed, and includes concrete good/bad examples that show exactly how to implement complex patterns like tracked changes.

Skill example #2: Brand guidelines

#name: brand-guidelines
description: Applies Anthropic's official brand colors and typography to any sort of artifact that may benefit from having Anthropic's look-and-feel. Use it when brand colors or style guidelines, visual formatting, or company design standards apply.
license: Complete terms in LICENSE.txt
---

# Anthropic Brand Styling

## Overview

To access Anthropic's official brand identity and style resources, use this skill.

**Keywords**: branding, corporate identity, visual identity, post-processing, styling, brand colors, typography, Anthropic brand, visual formatting, visual design

## Brand Guidelines

### Colors

**Main Colors:**

- Dark: `#141413` - Primary text and dark backgrounds
- Light: `#faf9f5` - Light backgrounds and text on dark
- Mid Gray: `#b0aea5` - Secondary elements
- Light Gray: `#e8e6dc` - Subtle backgrounds

**Accent Colors:**

- Orange: `#d97757` - Primary accent
- Blue: `#6a9bcc` - Secondary accent
- Green: `#788c5d` - Tertiary accent

### Typography

- **Headings**: Poppins (with Arial fallback)
- **Body Text**: Lora (with Georgia fallback)
- **Note**: Fonts should be pre-installed in your environment for best results

## Features

### Smart Font Application

- Applies Poppins font to headings (24pt and larger)
- Applies Lora font to body text
- Automatically falls back to Arial/Georgia if custom fonts unavailable
- Preserves readability across all systems

### Text Styling

- Headings (24pt+): Poppins font
- Body text: Lora font
- Smart color selection based on background
- Preserves text hierarchy and formatting

### Shape and Accent Colors

- Non-text shapes use accent colors
- Cycles through orange, blue, and green accents
- Maintains visual interest while staying on-brand

## Technical Details

### Font Management

- Uses system-installed Poppins and Lora fonts when available
- Provides automatic fallback to Arial (headings) and Georgia (body)
- No font installation required - works with existing system fonts
- For best results, pre-install Poppins and Lora fonts in your environment

### Color Application

- Uses RGB color values for precise brand matching
- Applied via python-pptx's RGBColor class
- Maintains color fidelity across different systems

What makes it strong: Provides precise, actionable information Claude doesn't inherently have (exact hex codes, font names, size thresholds) with a clear description that tells Claude both what it does and when to trigger it.

What makes it strong: Creative capability with clear boundaries, copyright protection built in, technical scaffolding for non-musicians, quality standards.

Skill example #3: frontend design skill

name: frontend-design
description: Create distinctive, production-grade frontend interfaces with high design quality. Use this skill when the user asks to build web components, pages, or applications. Generates creative, polished code that avoids generic AI aesthetics.
license: Complete terms in LICENSE.txt
---

This skill guides creation of distinctive, production-grade frontend interfaces that avoid generic "AI slop" aesthetics. Implement real working code with exceptional attention to aesthetic details and creative choices.

The user provides frontend requirements: a component, page, application, or interface to build. They may include context about the purpose, audience, or technical constraints.

## Design Thinking

Before coding, understand the context and commit to a BOLD aesthetic direction:
- **Purpose**: What problem does this interface solve? Who uses it?
- **Tone**: Pick an extreme: brutally minimal, maximalist chaos, retro-futuristic, organic/natural, luxury/refined, playful/toy-like, editorial/magazine, brutalist/raw, art deco/geometric, soft/pastel, industrial/utilitarian, etc. There are so many flavors to choose from. Use these for inspiration but design one that is true to the aesthetic direction.
- **Constraints**: Technical requirements (framework, performance, accessibility).
- **Differentiation**: What makes this UNFORGETTABLE? What's the one thing someone will remember?

**CRITICAL**: Choose a clear conceptual direction and execute it with precision. Bold maximalism and refined minimalism both work - the key is intentionality, not intensity.

Then implement working code (HTML/CSS/JS, React, Vue, etc.) that is:
- Production-grade and functional
- Visually striking and memorable
- Cohesive with a clear aesthetic point-of-view
- Meticulously refined in every detail

## Frontend Aesthetics Guidelines

Focus on:
- **Typography**: Choose fonts that are beautiful, unique, and interesting. Avoid generic fonts like Arial and Inter; opt instead for distinctive choices that elevate the frontend's aesthetics; unexpected, characterful font choices. Pair a distinctive display font with a refined body font.
- **Color & Theme**: Commit to a cohesive aesthetic. Use CSS variables for consistency. Dominant colors with sharp accents outperform timid, evenly-distributed palettes.
- **Motion**: Use animations for effects and micro-interactions. Prioritize CSS-only solutions for HTML. Use Motion library for React when available. Focus on high-impact moments: one well-orchestrated page load with staggered reveals (animation-delay) creates more delight than scattered micro-interactions. Use scroll-triggering and hover states that surprise.
- **Spatial Composition**: Unexpected layouts. Asymmetry. Overlap. Diagonal flow. Grid-breaking elements. Generous negative space OR controlled density.
- **Backgrounds & Visual Details**: Create atmosphere and depth rather than defaulting to solid colors. Add contextual effects and textures that match the overall aesthetic. Apply creative forms like gradient meshes, noise textures, geometric patterns, layered transparencies, dramatic shadows, decorative borders, custom cursors, and grain overlays.

NEVER use generic AI-generated aesthetics like overused font families (Inter, Roboto, Arial, system fonts), cliched color schemes (particularly purple gradients on white backgrounds), predictable layouts and component patterns, and cookie-cutter design that lacks context-specific character.

Interpret creatively and make unexpected choices that feel genuinely designed for the context. No design should be the same. Vary between light and dark themes, different fonts, different aesthetics. NEVER converge on common choices (Space Grotesk, for example) across generations.

**IMPORTANT**: Match implementation complexity to the aesthetic vision. Maximalist designs need elaborate code with extensive animations and effects. Minimalist or refined designs need restraint, precision, and careful attention to spacing, typography, and subtle details. Elegance comes from executing the vision well.

Remember: Claude is capable of extraordinary creative work. Don't hold back, show what can truly be created when thinking outside the box and committing fully to a distinctive vision.

What makes it strong: Creative capability with clear boundaries, copyright protection built in, technical scaffolding for non-musicians, quality standards.

Common questions

How do I write descriptions that actually trigger?

Focus on capabilities and scenarios, not generic keywords. Include action verbs, specific file types, and clear use cases. Instead of "document processing skill," write "extract tables from PDFs and convert to CSV format for data analysis workflows."

How does Claude decide which skills to invoke?

Claude evaluates your request against skill descriptions using semantic understanding. It's not keyword matching—Claude determines contextual relevance. Multiple skills can activate if they address different aspects of your request.

What's the right granularity for my descriptions?

Aim for single-purpose skills. "SEO optimization for blog posts" is focused enough for specific instructions while broad enough for reusability. Too broad: "Content marketing helper." Too narrow: "Add meta descriptions."

How do I share Skills across my organization?

Regardless of your team size, we suggest creating a shared document repository with skill specifications.

For smaller teams, use a template format with name, description, instructions, and version info.

For medium to large teams, establish a skills governance process:

  • Designate skill owners for each domain (finance, legal, marketing)
  • Maintain a central wiki or shared drive as your skill library
  • Include usage examples and common troubleshooting for each skill
  • Version your skills and document changes in a changelog
  • Schedule quarterly reviews to update or retire outdated skills

Best practices for all team sizes:

  • Document the business purpose for each skill
  • Assign clear ownership for maintenance and updates
  • Create onboarding materials showing new team members how to implement shared skills
  • Track which skills deliver the most value to prioritize maintenance efforts
  • Use consistent naming conventions so skills are easy to find

Enterprise customers can work with Anthropic's customer success team to explore additional deployment options and governance frameworks.

How do I debug skills?

Test triggering and execution separately. If skills don't activate, broaden your description and add use cases. If results are inconsistent, add specificity to instructions and include validation steps. Create a test case library covering normal usage, edge cases, and out-of-scope requests.

How do I share Skills across my organization?

‍In Claude.ai, Skills are currently individual to each user, though org-wide management and sharing capabilities are coming soon. In the meantime, regardless of your team size, we suggest creating a shared document repository with skill specifications. This prepares your organization for upcoming features while establishing good governance practices today.

Get started

Ready to build with Skills? Here's how to start:

Claude.ai users:

  • Enable Skills in Settings → Features
  • Create your first project at claude.ai/projects
  • Try combining project knowledge with Skills for your next analysis task

API developers:

Claude Code users:

Transform how your organization operates with Claude

Get the developer newsletter

Product updates, how-tos, community spotlights, and more. Delivered monthly to your inbox.

Please provide your email address if you'd like to receive our monthly developer newsletter. You can unsubscribe at any time.

How to create Skills for Claude: steps and examples | Claude by Anthropic