Manage costs and demonstrate ROI for Claude Code on Google Cloud

Best practices for managing costs and measuring return on investment for Claude Code on Google Cloud.

  • ProductClaude Code
  • DateOctober 27, 2026
  • Reading time17 min
  • Share

As organizations delegate more work to Claude Code, spend grows with it, and platform teams need a way to both control costs and understand impact. Inspired by a recent webinar (opens in new tab) with Google Cloud, we share how organizations using Claude Code can better track and optimize these considerations on Google Cloud, including three core levers: control, track, and prove.

Controls for managing Claude Code spend

Claude on Google Cloud has consumption-based pricing, so your bill is a readout of how much your developers are using Claude in your Google Cloud environment. Adoption drives usage; usage is what you pay for, and it’s also where the value shows up.

Your Claude Code bill is a product of how many tokens tasks consume and the models that handle them. Token consumption scales with task complexity and conversation length. Chat is a Q&A conversation. An agentic tool like Claude Code spends more tokens per task relative to chat because it's doing multistep work: reading files, running tools, and reasoning across a whole task. Meanwhile each model has its own price per token, so matching the model to the task is the other major cost control.

Visibility into the tokens and model choices impacting your organization’s bill each month is available through the Claude apps gateway and Google Cloud services. You can govern the spend and manage costs via three independent levers:

  • Control. Creating guardrails that guide usage without over-restricting access and unintentionally blocking people.
  • Track. Granular oversight of where the spend is happening, and where it will continue to go, before the bill arrives.
  • Prove. Identifying the value your org is getting from spending these tokens and attributing exactly where it’s coming from.

Here’s how to apply this control -> track -> prove framework to your own Claude Code on Google Cloud deployment.

graphic showing control - track - prove categories and the tools used in each

The governance toolbox

Claude on Google Cloud comes with tools and capabilities for controlling, tracking, and proving the value of your spend.

Graphic showing Google Cloud native and Claude Code + Claude apps gateway add

Google Cloud already gives you many native capabilities you can apply to tracking and controlling your Claude spend:

  • Per-project billing. Allows you to host a dedicated project for Claude Code as a clean way to track costs.
  • Billing budgets and alerts. Allows you to set budget alerts and get notified as actual spend crosses thresholds you define.
  • Spend caps (Preview). Allows you to enforce a service-level Google Cloud spend budget with ability to manually lift the cap.
  • BigQuery exports. Lets you analyze Claude spend alongside the rest of your cloud costs.
  • Quotas. Claude models on Google Cloud have per-minute limits on requests, input tokens, and output tokens for each model family and endpoint location.
  • Provisioned throughput. Pay a fixed fee for reserved capacity instead of pay-as-you-go.

Claude Code and Claude apps gateway add their own tracking and control capabilities. The gateway is a self-hosted service, shipped in the same claude binary your developers already use, that runs in your Google Cloud project between Claude Code and Claude on Google Cloud. Developers sign in through your identity provider, such as Google Workspace, so every request carries a verified identity. That lets you set model allowlists per IdP group, and spend caps per user, IdP group, or organization, by day, week, or month.

Here's how to choose and combine capabilities to manage the three levers measuring the cost and ROI behind your organization’s AI investments with Claude on Google Cloud:

Lever 1: Control

The control lever is all about providing guardrails that guide developers in their Claude Code use, instead of restricting them with arbitrary caps.

Guiding rather than restricting is important because high cost sessions are not necessarily bad — in fact, they're often high value, especially in Claude Code. Those sessions are generally your power users that are at the forefront, using new workflows and getting a lot of value from Claude and getting a lot of work done.

Waste tends to sit in the long middle of heavy spenders. For example, they're using Fable for a daily routine that Sonnet can easily handle. Or maybe they have forgotten some scheduled task they no longer care about, but it keeps on running automatically anyway.

There are four features that give you the guardrails to guide your users instead of restricting them:

  • Spend limits (opens in new tab). The Claude apps gateway allows you to set spend caps per user, per IdP group, or organization-wide, by day, week, or month. Group and organization caps are per-developer defaults that each member inherits, not a shared pool.
  • Threshold alerts. When used with Claude apps gateway, Claude Code on Google Cloud warns developers as they approach their cap, first past 75% and again past 95%. These are in-CLI warnings for developers, whereas Google Cloud Billing alerts are meant for admins. At the cap, the gateway returns 429 until the period resets or an admin raises the cap, and you can script cap increases through the gateway's admin API.
  • Model defaults and allowlists. Specify which models are available, per IdP group, via the Claude apps gateway which enforces the allowlist server-side on every request. We have found that setting a model default works really well, because most people will stick to the model default; if they want to switch models, they usually are switching for a reason. You can use model defaults in addition to or instead of model allowlists.
  • Gateway Admin API. The gateway serves an admin API for spend limits (opens in new tab), so you can set and change caps programmatically, for example using a ticketing workflow.
Graphic showing the phases of a spend-cap lifecycle

Combine these capabilities to control your overall bill, but remember that control is only the first lever. Price per token doesn't give you the full picture. The most important metric is the cost per task, which can be monitored and analyzed by tracking this usage.

Lever 2: Track

This lever is all about seeing where spend is going and how it’s being used. The good news is that you can track Claude Code usage, costs, and tool activity across your organization. Primary tracking strategies include:

  • Usage and cost observability. Claude Code's OpenTelemetry metrics and events (opens in new tab) report usage and estimated cost, broken down by skill, plugin, agent, and MCP server. Send them over OpenTelemetry Protocol (OTLP) to tools you already run, such as Google Cloud Monitoring, through an OpenTelemetry collector or relayed by the Claude apps gateway (for centralized OpenTelemetry config).
  • End-user usage view. Developers see their own spend and get usage warnings right in Claude Code before they hit a limit.
  • Data export to your existing systems. Google Cloud Billing exports to BigQuery let you filter to Claude SKUs by model and token type, putting Claude spend alongside the rest of your cloud and AI spend. OTel flows to your O11y stack, and the gateway Admin API can feed spend-limit status straight into your ticketing system.
Graphic showing Claude Code telemetry on Google Cloud

Claude Code, whether running on developer machines or on cloud workstations, can export OpenTelemetry once you enable it, including sessions, active time, lines of code, commits, pull requests, tokens and cost, broken down by user, team, and model. The most recent releases of Claude Code also break usage down by skill, plugin, agent, and MCP server so you can see not just overall Claude Code usage but also which of your org’s internal skills and plugins get adopted. With the Claude apps gateway, you don't need to configure each machine. Set a telemetry destination on the gateway, and it turns telemetry on for signed-in developers. It also tags every export with the developer's verified email and IdP groups from their sign-in, rather than values configured on the client-side.

To attribute usage to your own cost centers and departments, set the OTEL_RESOURCE_ATTRIBUTES environment variable (for example, department=engineering,cost_center=eng-123). Claude Code adds these tags to every metric and event, so you can filter and aggregate by them. The metrics land in Google Cloud Monitoring (or other monitoring solutions like Grafana or Splunk) with those custom attributes.

A screenshot of a dashboard
A Claude Code usage dashboard in Cloud Monitoring, built from Claude Code's OpenTelemetry metrics. Illustrative recreation with sample data.

A typical adoption view shows active developers, number of sessions over the last 24 hours, and total tokens consumed. The orange box shows blocked requests when developers hit their gateway-enforced spend caps. That metric pairs well with your existing ticketing system as a workflow that allows developers to request an increase.

For ready-made Cloud Monitoring dashboard, refer to the Claude Code Monitoring template (opens in new tab), which turns Claude Code’s OpenTelemetry metrics into a single view of adoption, coding activity, and token usage and estimated spend, so you can track usage and costs by user and model as you roll out Claude Code on Google Cloud. You can copy this template directly from within the Cloud Monitoring console.

To set up custom Claude Code telemetry on Google Cloud, start with the Claude Code OTel quickstart (opens in new tab). Use it to configure s Claude Code to export OpenTelemetry straight to Google Cloud Observability suite including Cloud Logging and Cloud Monitoring. The quickstart also routes logs into partitioned BigQuery tables, one per event type (API requests, tool decisions, tool results, assistant responses, and completed hook executions), and ships SQL queries for spend per developer/model, tool success and latency, hook wait time, per-turn and per-session analytics.

Lever 3: Prove

The control lever governs and apportions usage and costs; the track lever allows you to visualize that spend. The prove lever is how you map usage to ROI for Claude Code on Google Cloud.

The metrics that platform engineers care most about measuring in Claude Code are contained within three dimensions: usage, developer satisfaction, and impact.

Adoption and usage metrics measure how people are using Claude in your organization, including your activated users and their weekly and daily usage. These reveal information like depth of use, user retention over time, and who your Claude Code power users are. These metrics are all derived via Claude Code OTel data.

Satisfaction metrics monitor the user experience for your engineers, including their happiness with Claude Code, perceived time savings, confidence in output, and any friction they might experience. Satisfaction metrics come from a short survey run before and after rollout, followed by ongoing user check-ins.

Impact metrics assess how Claude is delivering measurable engineering outcomes, comparing throughput, cycle time, and review speed against a baseline, plus qualitative measurements on specific bodies of work.

A starting set of impact metrics

Here's a starting set of impact metrics, grouped into three areas: time, effort, and volume.

Time measures how quickly work ships: PR cycle time from open -> merge, and code review turnaround.

Effort measures how much work each change takes: review iterations per PR, review comments and rework per PR.

Volume measures what the freed-up capacity delivers: PRs per engineer, deployment frequency, and named bodies of work: the specific backlog items your teams shipped with the freed capacity. These add a qualitative view alongside the counts..

These are directional reference points, not rules, but a good starting point for measuring Claude Code's impact in your organization. The baseline you need already exists: your delivery history in source control and tickets.

Define your unit of work

Most of these metrics count PRs, but a typo fix and a feature release are both one PR. Therefore, count merged PRs of a defined class instead: Claude opens the PR, and a person decides whether it ships. Labels such as hotfix or feature release, the ticket ID, and whether Claude was involved make those PRs easy to find in the systems you already run. Not every unit of work is a PR; a service cutover or an incident closed at its root cause are examples. The same rule applies: count one finished thing, where it lands.

Claude Code native telemetry

After putting cost governance and usage tracking in place, the next step is to map those to ROI. Claude Code’s native telemetry helps you capture contribution and productivity metrics that document the value your organization is deriving.

Graphic showing Claude Code native telemetry with three columns: Usage, Cost, Contribution / Productivity.

Claude Code’s OTel metrics let you track or derive code suggestion accept rate, lines of code modified, commits created, PRs created, cost per unit of output, and PRs per user.

All of these native metrics offer useful and actionable information. This info becomes even more valuable when paired with logged events like user prompts and tool decisions, captured via Claude Code telemetry on the Google Cloud. Logging user prompts, for example, is a good way to understand everything your user base is trying to build, because not every unit of work is necessarily a PR. Note that user prompts are not logged automatically due to potentially sensitive content; you have to specifically opt in.

One example would be using Claude Code to troubleshoot an incident if you’re an SRE or generate sample data for a live demo if you’re a sales engineer. Those sessions do not result in a PR, but they do accelerate those teams’ workflows. Keep in mind that Claude Code's PR metric counts the PRs Claude Code creates, not what eventually merges. Your source control and ticketing systems remain the record of what shipped, so correlate Claude Code telemetry with GitHub or GitLab and your ticket tracker for the full picture

Here’s the measurable impact that some Claude on Google Cloud customers have achieved with Claude Code.

  • Delivery Hero (opens in new tab) had a team overhaul a design system across 100 UI components. Claude Code did in minutes what would normally take a week of an engineer's time.
  • Shopify (opens in new tab)engineers build faster with Claude Code, but non-engineers are also building internal tools in minutes instead of days. Claude Code is expanding who can build at Shopify, not just speeding up the people already building.
  • Fifth Dimension (opens in new tab) engineers universally use Claude Code on Google Cloud. Combined, they're writing over 300,000 lines of code a month with a 98% acceptance rate.

Getting started

The goal of this post is to help you feel comfortable with the tools and capabilities that exist to help you manage Claude Code on Google Cloud costs and demonstrate ROI. As platform engineers, the system serves not only to notice and observe behavior in your user base. It also gives you the knowledge necessary to dynamically adjust governance and settings.

It’s a continuous loop: start with reasonable defaults, such as an org-wide spend cap, a default model, and a model allowlist, then refine by role and team as usage data comes in. By tracking actual use and correlating metrics to the value you’re getting from Claude Code, you can then deliver these to your stakeholders who need to analyze the ROI and business impact of using Claude Code.

Graphic showing a continuous loop for Control - Track - Prove framework

How organizations use Claude Code on Google Cloud and the value derived from that usage will both evolve as the amount of work and the type of work we're delegating to Claude keep getting deeper and more diverse. The control → track → prove framework outlined here is a stable starting point for measuring every aspect and outcome of your Claude Code deployment.

Here are resources to get you started:

Transform how your organization operates with Claude

Get the developer newsletter

Product updates, how-tos, community spotlights, and more. Delivered monthly to your inbox.

Please provide your email address if you'd like to receive our monthly developer newsletter. You can unsubscribe at any time.