How to prepare for AI-driven code modernization projects

How to organize AI-driven modernization projects for critical systems and regulated enterprises.

  • Product Claude Code
  • Authors Jonah Ezekiel, Lexie Tonelli
  • Date September 23, 2026
  • Reading time 19 min
  • Share

In our Notes from the Field series, Anthropic forward deployed engineers share best practices inspired by real customer deployments. In this article, we share our experience managing large code modernization projects.

Code modernizations once scoped as multi-year, all-hands efforts can now finish in months (or weeks), but the organizational work on either side often remains the same.

For example, every change to a critical banking system must go through change management, review, and approval. It is a robust process because regulators, auditors, and the business require it.

Those processes are what make critical systems trustworthy, and they were built on the assumption that a human wrote each change and a human would review each diff. Once agents accelerate writing the changes, the bottleneck shifts from producing changes to mobilizing the organization around them.

This article covers the work enterprises must do before the modernization takes place: defining what done means, what evidence a change must carry, how certified changes will reach production, and what has to be staged so the run can start.

We break this process into six steps:

  1. Define the target: the tech stack and behavior the modernized code must have.
  2. Create the certificate: the conditions that the changes must meet to be considered correct in the target state.
  3. Set the promotion policy: the path by which certified changes get into production at the rate they’re produced.
  4. Put the prerequisites in place: environment, CI/CD, review capacity, and approvals.
  5. Build and refine the agentic workflow: the custom Claude Code dynamic workflow that distributes the modernization across many smaller parallel subagent workstreams that produce the changes. This is built around the target, certificate, and promotion policy.
  6. Run the modernization: prove the workflow end to end on a small partition of the codebase, then scale.

Step 1: Define the target

The target is the end state of the modernization. The desired end state determines which of the three kinds of modernization you are doing, detailed in the table below.

Determine the modernization type

TypeWhat it isChoose whenThe target is
UpliftSame-stack version bump (e.g., C++11 → C++20).The stack is fine but the version has fallen behind: end-of-life runtimes, unpatched security issues, dependencies you can no longer upgrade.A runtime version and package set.
TransformCross-stack rewrite that keeps behavior fixed (e.g., COBOL → Java).The stack is the problem to resolve and the behavior is trusted.Everything needed for an uplift, plus the language, frameworks, and architectural conventions the new code must follow.
ReimagineGreenfield rebuild on a new architecture with modified behavior.The behavior needs to be changed alongside the code.Everything needed for a transform, plus a written behavioral spec for the new system.

Determining which type of modernization to do is often debated inside an organization. In our experience, the people closest to production want the stack swapped with behavior held constant to contain risk (transform modernization). On the other side are often the engineers who have lived with the codebase and want the modernization to pay down tech debt, plus other business stakeholders who want to take the opportunity to name new requirements (reimagine modernization).

Both positions are reasonable, but if the question is left unresolved it resurfaces later as an argument over whether a given change is “correct.” Building consensus on which path to take adds initial friction, but streamlines the project as a whole.

Map the codebase and create the behavioral spec

Understanding the current system is often a good first step for defining the target. Extracting what the old code actually does and creating an inventory of current behavior makes it easy to decide if parts should be changed or dropped, and so whether the modernization is a transform or a reimagine. This also often reveals unknown business logic and edge cases.

Claude can do much of that discovery by mapping dependencies and documenting workflows that nobody remembers building. The code modernization plugin’s assess, map, and extract-rules commands mine business rules with source citations that engineers can then review.

However, Claude’s discovery alone may not capture how a legacy system fully behaves. Interviews with business users and developers, and internal documentation, can fill those gaps. Context gathering may take some time upfront, but the quality of that context shapes every decision the workflow makes later.

For a reimagine, defining the target requires additional work: a detailed behavioral spec should be written down and agreed with user groups.

An interactive dependency map example from the code modernization plugin.

Establish the project’s justification and goals

Alongside defining the target, the organization should consider why the modernization is worth undertaking at all. Modernizing legacy systems can reduce ongoing maintenance and operational costs, however, in our experience, cost reduction has not been the driving goal of most modernization projects.

“Risk reduction is often the most important modernization benefit. Consider the risk of not doing the modernization when debating whether or not to undergo the project.”

For example, a system carrying unpatched vulnerabilities can mean a cyber breach or an outage severe enough to put the business itself at risk. An unsupported runtime or a shrinking pool of engineers who understand the system exacerbates the risk.

Agentic coding tools like Claude Code have shortened modernization timelines, but budgets are still hard to estimate, which leads to inertia. We have released the costs of some of our large-scale modernizations as have others. These can serve as a rough baseline, and we have additional guidance on budget projections at the bottom of this guide.

The main challenge in initiating these projects is usually building the internal consensus and commitment from the teams that own the system, and the teams that depend on it. Building the business case and setting the goals of the project, often at the leadership level, make this part of the process easier. This also helps anchor the tradeoffs in the certificate and promotion policy that follow. When stakeholders disagree over how much risk a change can carry, the risk of not modernizing is the counterweight.

Step 2: Define the certificate

The certificate is the set of conditions or tests that every modernization change must meet. Pick the conditions that give the strongest cumulative evidence that the change is correct against the target.

Each condition should be checkable without a human in the loop, so the agentic workflow can iterate on a change until it meets the certificate or flag it for human review if it can’t.

What goes into the certificate depends on the target, but will usually draw from this list:

  • The original test suite passes
  • Claude-authored tests written during the modernization all pass
  • Test coverage meets an agreed threshold
  • Performance benchmarks stay within an agreed bound
  • Independent adversarial reviews by Claude, each in a fresh context window, find no blocking issues
  • For user interfaces, Claude-driven computer use finds no regressions
  • Current and target versions produce the same output from the same input, which can be live, recorded, or Claude-generated
  • Persisted state and wire formats round-trip between current and target versions
  • Changes run in staging for an agreed period with no regressions in error rates, latency, or alerts
  • Static analysis and security scans show no new findings
  • For compiled targets, the build is clean and type checks pass
“Write the certificate with the people who will review and promote changes into production. Bring in the developers, user groups, and business leads who depend on the codebase now, while the certificate and agentic workflow are still being designed.”

Their expertise shapes what the certificate measures, and their early involvement is what earns their buy-in when changes reach review. A good check on the finished certificate is whether they would be comfortable merging on the certificate's evidence alone. If they see their own bar in it, the promotion policy in Step 3 can be lighter.

What the certificate checks against, and how, depends on the modernization type.

  • For an uplift modernization, parity is against the original codebase, and the original test suite can be the core of the certificate.
  • For a transform modernization, parity is also against the original codebase, but the original test suite rarely runs on the new stack. Replay of production traffic, differential testing between old and new, and a prod-parallel deployment do most of the work instead.
  • For a reimagine modernization, the certificate is anchored in the behavioral spec. This is the hardest case. A spec is less objective than an existing system to diff against, so a larger degree of model judgement is involved, which can lead to more variable outcomes. Here, the certificate leans on tests written from the spec, independent adversarial reviews by Claude that check each change against the sec, and differential checks where the new system keeps the old one’s behavior. Expect to revise the certificate as the spec is clarified: gaps in the spec show up here first.

Older systems often have thin test coverage, flaky tests, and little telemetry. Part of defining the certificate is identifying these gaps. If it will be difficult to support a strong certificate, one of the most useful things to do at this step is to use Claude to build the missing evidence, whether that’s standing up a prod-parallel setup, building a replay harness, or writing more tests.

Step 3: Set the promotion policy

Agents will produce changes far faster than any human team can review them diff-by-diff. The promotion policy is a tiered review path–written down and agreed in advance–that sets the depth of human review for a change, so the modernization can finish on an acceptable timeline.

Like the certificate, work this step with the reviewers, and fit it into your organization's existing change-management process wherever you can. The details will differ by organization and the risk tradeoffs it faces, but a few rules hold everywhere:

  • Tier changes by blast radius and agent confidence. Use your organization's own change or risk classification if it has one. Keep full human review for critical paths.
  • Fix recurring flags at the source. Group and analyze the flagged changes over time. When the same kind of flag keeps recurring, fix the cause in the agentic workflow or the certificate rather than reviewing each one.
  • Design the output format with the reviewers. Agree on what information and format make review the fastest, and what signals give more confidence than others. Have them review early sample outputs in Step 5.
  • Allocate SME time effectively. SMEs won't read every final diff, but their judgment is still the scarce input. Make it easy for them to go straight to the changes in the highest-risk tiers, and to the flagged agent decisions within each one, without wading through large diffs. A small number of expert hours then covers the changes that carry the most risk.

Many of these rules front-load SME hours by engaging them early in the project. Their feedback tunes the certificate and the agentic workflow before the full modernization begins.

Their sign-off on the samples also becomes further justification for a lighter review path where there is high confidence. This is the reverse of the traditional, non-agentic pattern, where review happens at the end.

The path of a change from generation to production.

The promotion policy should also reflect where the modernization sits on the spectrum between speed and review depth. A modernization racing to a hard deadline, such as a runtime losing support, needs a faster policy with lighter human review and an explicit agreement to accept more risk per change.

A modernization on a longer timeline can afford deeper human review and a slower cutover. Stakeholders will land on different points of this spectrum depending on their risk appetite and constraints so it is worth locking in before the work starts.

In a regulated environment, taking a lighter human review path for any change can cause real discomfort. Individual approvers hesitate to sign off because they carry the risk of a bad change, while leadership carries the larger risk of an aging system.

In our experience, it is best to have the directive for the promotion policy come from the top of the organization. It is also better to agree on it beforehand so responsibility for a bug that reaches production is shared, not pinned on whoever approved the change.

“All of this still depends on a certificate detailed enough to serve as real evidence, and on reviewers who understand how Claude arrived at a change well enough to trust it.”

Step 4: Put the prerequisites in place

Much of this step runs through teams outside the modernization: platform or infrastructure for the host, QA or release engineering for test capacity, security and compliance for approvals. Each of those teams often has its own backlog or approval process, so open the conversations early, as soon as you have identified the requirements, often while Steps 1 through 3 are still underway.

Environment

  • A dedicated remote host for running the workflow with the codebase and other relevant sources reachable by Claude
  • Test capacity as required by the certificate
  • Anything that strengthens the certificate: production telemetry, a prod-parallel setup, or production data for replay

Codebase and CI/CD

  • A dependency map of the codebase, grounded in build and compile logs; import analysis; or runtime traces. Note: The plugin’s map command is a good starting point, but depending on the size and age of the codebase, more extensive upfront work may need to be done
  • Planned treatment of any dependencies or packages, as part of the target definition
  • A compatibility check ready to add to CI/CD, if needed
  • An agreed code-freeze policy, if you are modernizing in place
  • A communication plan for active developers covering any code freezes and new compatibility requirements

Teams and review

  • Agreement from other teams that depend on the codebase on how they take part, like signing off on the certificate or reviewing under the promotion policy, with reviewer time set aside

Security and compliance

  • A model access path for Claude Code approved for source code
  • Least-privilege access for the agentic workflow: write only to modernization branches and no production credentials
  • Secrets and PII scrubbed or masked from the modernization branch
  • Every change traceable and PR linked to an agent transcript and certificate evidence
  • License and vulnerability checks on new dependencies

Step 5: Build and refine the agentic workflow

Use Claude Code to develop a customized dynamic workflow for modernizing the codebase.

We recommend starting with the code modernization plugin, and putting everything the workflow may need on the file system or over MCP, where Claude can reach it. This includes the target, certificate, promotion policy, codebase, documentation, and whatever data sources or tooling the certificate requires. You can give this article to Claude as context too. This forms the central knowledge base for the project.

With that in place, building the modernization workflow is the easy part. Have SMEs review Claude’s work as needed, including any codebase-specific skills or extracted rules before anything downstream relies on it.

Refine what you've built by applying it to small parts of the codebase, with SMEs reviewing the changes it produces, the agents’ process, and the evidence the certificate was met.

“You should modify the workflow, not each change, when issues surface. The goal is confidence that, once scaled, changes will meet the certificate almost everywhere and reviewers will be comfortable merging under the promotion policy.”

Step 6: Run the modernization

First, complete the modernization end to end on a small part of the codebase, including reviewing and landing the changes through the promotion policy. Fix anything that doesn’t work while it’s still cheap, repeat the process until you are confident, then scale to the full codebase.

While transform and reimagine modernizations involve building the target alongside the existing system and cutting over once complete, an uplift has a second option: modernizing in place on the live codebase while development continues.

This is the usual choice when the system cannot be down, or when the codebase changes so quickly that it’s difficult to keep a separate modernized copy up to date. What we have seen work in this case is splitting the codebase into logical partitions from the leaves inward; freezing and modernizing one partition at a time; and gating CI/CD so new commits cannot undo a partition once it has been modernized.

A note on cost

We often get asked what a modernization like this will cost in tokens. Each modernization effort is different, but the main cost drivers include:

  • How much of the codebase has to be read versus changed;
  • How involved the certificate is (verification, not writing the change, is usually the larger share in a regulated environment);
  • How much new test writing and test repair the certificate demands; and
  • How much reconciliation work comes from other teams merging around you while the run is in progress.
“When completing the modernization on a small part of the codebase, measure token-usage and use that to extrapolate for the rest of the run. Treat anything the pilot couldn’t see, such as reconciliation on a live codebase, as an unknown. This way you can get an estimate for the cost floor for the full modernization.”

Measurements from the pilot also show where to optimize your agentic workflow for cost. Find the parts of the workflow that consumed the most tokens and consider how to make them more efficient. Move compute-heavy verification signals behind cheaper gates so they only run once easier checks have passed.

Consider using models like Sonnet that balance cost and capability for the mechanical, high-volume work the certificate fully checks. Keep more intelligent models for hard transformations and the adversarial reviews that verify correctness.

You can also escalate to a more expensive model when a less expensive one fails to meet the certificate, but analyze retry rates carefully while piloting, since several cheap attempts can cost more than one expensive one. If you give Claude access to both the workflow and the pilot data, it can do much of this analysis with you.

Beyond the modernization

The modernized codebase is one output. The others are the workflow that produced it, a written certificate for what counts as correct, a promotion policy your change-management process has already accepted, and an evidence trail for every change that landed. Codify the playbook as a reusable asset, so the pattern is already in place for the next upgrade or rewrite.

Our forward deployed engineers work through these steps with customers on their most critical systems. If you're preparing a modernization, talk to our team.

Additional resources

Transform how your organization operates with Claude

Get the developer newsletter

Product updates, how-tos, community spotlights, and more. Delivered monthly to your inbox.

Please provide your email address if you'd like to receive our monthly developer newsletter. By submitting, you acknowledge the Anthropic Privacy Policy(opens in new tab) and can unsubscribe at any time.