How Warp builds self-improving agents on Claude

Learn how Warp devised a simple development pattern that anyone can use to create self-improving agents.

  • ProductClaude Platform
  • AuthorMichael Segner
  • DateAugust 26, 2026
  • Reading time10 min
  • Share

In our series, we highlight how startups are transforming their industries with AI. In this article, we share how Warp turned stateless user feedback into a self-improvement loop for its agents.

The quick pitch
NameWarp
Founded2020
FoundersZach Lloyd (CEO)
StackRust, Golang, GitHub Actions, internal agent orchestration platform (Oz), Claude Platform
Growth$73M raised. 800K monthly developers build on Warp. 56% of the Fortune 500 uses Warp. 10M Claude Code sessions run inside Warp to date, 400K+ per week. 40M total Warp Agent conversations.

Agents need to handle recurring tasks reliably and effectively. A first-pass prompt that gets 80% of the task correct can create a noisy and annoying experience for the user. Warp learned this the hard way, and used this to inform its product strategy, creating an improved experience for nearly 1M developers worldwide.

Warp, the AI-powered terminal and agentic development environment, builds on the Claude Platform. The team ran into this “noisy experience” problem with their internal code review agent. Engineers complained that their agent made unhelpful comments and produced low-quality output.

The team initially tried stopgap solutions, like manually rewriting the prompt based on observed code review failures. This made output more usable but didn’t scale. Improving context files like AGENTS.md also helped, but was far from a complete fix.

Ultimately, they realized, the real issue was that feedback to an agent, no matter what its purpose, typically disappears when the session ends, removing critical context from the agentic loop. Their solution: an Agent Skills-based framework to create self-improving agents where feedback compounds over time to continually refine and enhance agent output.

Read on to learn how they built it with skills on top of the Claude Platform.

Agent self-improvement loops built on skills

The central technique is a self-improvement loop using skills, which are file based encodings of knowledge that keep instructions out of the raw prompt. Warp evolved a self-improving agent architecture consisting of two skills, with human feedback in between.

The inner/base skill holds the functional domain knowledge and instructions. For example, when a PR is opened, Warp’s code agent executes using that base skill and context to produce its review.

Human feedback on agent output is a critical component for the self-improvement loop. For code review this could be something as simple as a thumbs up, but the more explicit the better.

“A human could affirm, ‘this was a good, useful comment’,” Warp founder Zach Lloyd explains, “But the human could also give detailed reasons why a code review wasn't good. Specifics like ‘you suggested renaming this variable, but our code base convention is this type of global variable uses this particular naming context’ tell the agent how to do it right next time.”

The outer/improver skill functions as an observer agent that runs on a schedule rather than per-task. It pulls the accumulated human feedback, compares what the agent suggested against how humans responded, and proposes a small, focused edit to the base skill.

Because skills are plain files, agents are extremely good at updating them. These updates, which are reviewable, approvable, and mergeable, can flow through a normal PR/code-review workflow; once merged, the next run of the inner skill inherits the improvement.

Warp now runs this pattern across its entire open-source repo, with separate spec-writing, review, and triage agents, each carrying their own self-improvement loop.

“File-based skills are a way of encoding knowledge for agents without putting that knowledge directly in the prompt, as something the agent can simply look up in the course of doing its job,” says Zach. “The framework is really simple actually: there's the base domain-specific skill and then there's the improver skill that refines that domain-specific skill. This simplicity is the beauty of this approach.”

How to write self-improving skills for agents

Here are some of the Warp team’s tried and true tips for writing self-improving skills for agentic loops:

  • Write principles, not rules. "Construct the skill as though you're instructing a smart person, not like you're programming a computer,” Zach says. “Including direction in the skill like ’Look for repeated code’ provides better direction than exhaustive variable naming rules.”
  • Explain the why. Providing the rationale behind the rule lets the agent reason about the problem instead of following rigid instructions, again allowing for better generalization.
  • Make feedback effortless to give. Capture it where people already work, like by commenting directly on a PR or issue. Also, make this happen automatically, with no extra submission step. “Low friction is what keeps signal flowing,” Zach notes. “If you make it too hard you're not going to get the feedback and you're not going to be able to improve the skill."
  • Keep skills small and use progressive disclosure. A good skill file isn't large; it references resource files and scripts rather than dumping everything into context at once.
  • Feedback quality > volume, but volume helps. A small amount of detailed, domain-specific feedback from a senior engineer can be worth more than lots of cursory feedback because binary thumbs up/down doesn't say why. “You can get really good signal even from a relatively small sample size if it's very detailed feedback from a person around domain specific knowledge that the agent otherwise would have no way of getting,” Zach continues. “That said, the bigger the corpus of quality signal, the better. At Warp we're using a loop to manage our whole open source repo. We have hundreds of people contributing and we're doing thousands of code reviews.”
  • Put extra effort into the improver skill. Putting extra effort into writing the improver skill (the observer agent) pays off beyond the immediate agent loop, because improver skills are very reusable across different use cases. “Outside of the domain specific knowledge component, this is a fairly reusable mechanism—the improver skill for a code review agent is not that different from the improver skill for any other agent.”

The loop in action: Warp’s issue triage agent

Warp’s issue triage agent demonstrates the self-improving agent skills framework. The pattern is triggered whenever someone files a new GitHub issue: a GitHub Action fires an agent that analyzes the issue for complexity and feasibility, assigns labels, and suggests a direction for the fix. That triage agent runs off an inner skill file holding the domain knowledge about what each label means and how to research the codebase before acting.

On a sample issue, the first-stage inner skill did a solid job but missed one label, ready to spec, which signals that a contributor can start building product and technical specs against the issue. A maintainer on the Warp team caught the gap and left feedback directly on the issue, exactly where the work was happening. Critically, he explained both what he expected and why he expected it: actionable feedback easy for the agent to absorb later.

The outer improver skill runs in Oz, Warp's agent orchestration platform, as a scheduled “update triage” agent. The agent authenticated to GitHub, ran a Python script bundled with the skill to pull recent issues carrying feedback, summarized them into a JSON file, and read that back into context. The bundled script is itself a best practice; skills can reference resource files instead of writing fresh code on every run.

From there, the agent identified the concrete feedback signals in the maintainer comments and proposed the smallest edit that captured them. It opened a PR editing the inner skill to apply the "ready to spec" label when an issue describes a real problem, even though the exact UI or UX shape is not yet defined.

Because the whole update is a skill file, it moves through the normal code-review workflow. The PR arrived with a description explaining which signals prompted the change and what it altered. A human reviews, approves, and merges, and the next run of the triage skill inherits the new knowledge. That final human step closes the loop and keeps a person in control of what actually changes.

This is the same mechanism Warp now runs at scale across its open-source repo, where spec-writing agents, review agents, and triage agents each carry their own self-improvement loop.

Any agent, no matter what its task, gets better over time if you build one of these loops into it from the start to capture human feedback signals, turn them into skill updates, and expand agents from one-off helpers into capable systems that compound across your org.

Best practices from the Warp team
Are you conflating skills with memory?Skills are procedural and stable—"how to do X," run-agnostic, changed deliberately. Memory is auto-written by the agent at inference time and never stops changing.
Do you need one improver loop, or one per agent?Meet in the middle: a templated base loop captures the overlap across your agents, with domain-specific weights layered on. A handful of improvers can each own one; a hundred should share.
What happens when the feedback is wrong?Assume it will be. Don't let the agent accept feedback blindly — give it context to sanity-check, filter whose input counts, and keep a human in the loop at either the filtering or final-review stage.
Is your domain verifiable?Build the verification harness first, then let the agent tune against it: generate a reference corpus, compare output to reference, fix, repeat.
And if it isn't domain verifiable?Lean on deterministic evals against golden outputs wherever they exist. Where you must use human feedback, restrict it to domain experts — don't open the floodgates.
How do you know the whole system is improving?Track the global metrics humans already eyeball—time to merge, contributor count, cost—and feed them back into the improver agents. Go crawl-walk-run on deployment.

View the full webinar for a live demo and deeper discussion of how Warp uses Claude to build agents that learn from team feedback and improve themselves over time.

Start building with the Claude Platform today.

Transform how your organization operates with Claude

Get the developer newsletter

Product updates, how-tos, community spotlights, and more. Delivered monthly to your inbox.

Please provide your email address if you'd like to receive our monthly developer newsletter. You can unsubscribe at any time.