IDC brings Quanta into Claude and adopts Claude across the company

IDC integrated Claude as part of its Quanta platform, and it has rolled Claude out across its own business

  • Category Enterprise
  • Product Claude Cowork, Claude Code, Claude Enterprise
  • Date October 28, 2026
  • Reading time 6 min
  • Share

IDC Research (IDC), a global leader in technology intelligence for more than 60 years, worked with Anthropic to bring IDC Quanta into Claude, available to IDC customers today. IDC Quanta gives customers access to IDC’s trusted and validated forecasts, market data, research, and more, and now, they can ask questions in Claude to get answers enriched with IDC’s insights in minutes. IDC has also rolled Claude out across the company, where teams use it every day.

Applying market research has traditionally meant reading through long reports to get to the answers a customer needs, such as a vendor shortlist or a competitive brief. Now, an IDC customer describes the market, strategy, or purchase they're working on, and the IDC Quanta MCP connector for Claude returns finished analysis built on IDC's trusted forecasts and data.

What customers can do with IDC Quanta in Claude

IDC Quanta, an AI-powered technology intelligence platform that helps customers do better work, faster, with credible, verified intelligence from IDC’s proprietary data and research. In Claude, IDC Quanta enables customers to benchmark performance, size markets, choose vendors, and shape strategy. It’s as simple as a customer describing the question they're working on, and Claude answering it using IDC's intelligence.

The questions that users ask vary by role, but they tend to look like this:

  • Competitive briefs: A corporate strategy lead asks Claude for a competitor brief. Claude returns the competitor’s positioning, market share, product capabilities, and recent acquisitions, cited to IDC's research. A job that used to take a day’s worth of research is complete in minutes.
  • Vendor shortlists: A CIO evaluating procurement software asks Claude which vendors are the best fit based on her existing architecture and unique business requirements. Claude returns the top three by IDC's procurement database and MarketScape research as an Excel scorecard, ready for the evaluation team to act on.
  • Analysis of their own numbers: A CFO uploads next year's IT budget, and asks how it compares to IDC's forecast. Claude returns where the two differ, and by how much, while updated data stays private to the customer.

IDC Quanta works wherever the customer already uses Claude, including the Claude app on desktop and mobile, Cowork, and the Microsoft Office add-ins. It gives Claude the same data and definitions an IDC analyst works from, so a market share or growth rate matches what IDC would publish, and each answer cites the IDC document or dataset it came from.

How IDC uses Claude internally

IDC has also put Claude to work across the company, where its engineers, product, marketing and sales teams are using it daily to build, plan, and sell. A clear example of the difference it's making is in engineering: IDC's engineers rebuilt the internal data repository its analysts use for research in three weeks instead of an estimated three months, and since they began using Claude Code for testing, bugs in the code they ship have come down significantly.

Engineering was the first team to adopt Claude, and the rest of the company has followed. Here's how they're using it:

  • Building and testing software: Product managers use Claude Code to build working prototypes before engineering starts, which has cut the time it takes a feature to reach engineering from months to weeks. Engineers use it to run tests in parallel, and a code review that once filled five days is done in about 30 minutes.
  • Planning and strategy: Product teams give Cowork their research and internal files, and it writes the first draft of the plan. Planning sprints that took three weeks now take three days. Writing a new test to check that code works now takes about 20 minutes, down from days.
  • Optimizing sales: IDC's sales team runs a tool built with Claude that reads an export from the company's CRM. In minutes, it tells each rep which of their deals have stalled and which are worth chasing.
  • Producing marketing content: IDC's content marketing team built an assistant in Claude to draft much of its marketing content. It optimizes the content for search and AI answer engines (SEO/AEO), and checks it against buyer personas and IDC's own research. From there, the team edits, proofs, and publishes the work, publishing content faster than it could on its own.

“Assessing the impact of a competitor’s acquisition used to mean a market intelligence professional spending hours pulling multiple reports, synthesizing the findings, and turning them into an executive-ready brief. Now, they can open Claude, ask what that acquisition means for their business, and get a board-ready analysis in minutes, grounded in IDC’s research and more than 15 billion data points,” said Lorenzo Larini, CEO, IDC. “We brought IDC Quanta into Claude because that’s where many of our customers already work, giving them a faster, more intuitive way to put IDC’s trusted data and research to work.”

“IDC has spent 60 years helping leaders make better technology decisions, and now it’s using Claude to rethink how its teams work and how it delivers value to its customers,” said Paul Smith, Chief Commercial Officer, Anthropic.

Getting started

IDC Quanta customers who use Claude can add the IDC Quanta connector from within Claude. Others can contact IDC or book a demo. To learn more about Claude for Enterprise, visit anthropic.com/enterprise.

Transform how your organization operates with Claude

Get the developer newsletter

Product updates, how-tos, community spotlights, and more. Delivered monthly to your inbox.

Please provide your email address if you'd like to receive our monthly developer newsletter. You can unsubscribe at any time.