Increase web search accuracy and efficiency with dynamic filtering

Dynamic filtering makes Claude more accurate and efficient on complex web search tasks. Here’s how it works, and how to enable it on the API.

  • Product Claude Platform
  • Date February 17, 2026
  • Reading time 6 min
  • Share

Alongside Claude Opus 4.6 and Sonnet 4.6, we’re releasing new versions of our web search and web fetch tools. Claude can now natively write and execute code during web searches to filter results before they reach the context window, improving its accuracy and token efficiency.

Web search with dynamic filtering

Web search is a highly token-intensive task. Agents using basic web search tools need to make a query, pull search results into context, fetch full HTML files from multiple websites, and reason over it all before responding. But the context being pulled in from search is often irrelevant, which degrades the quality of the response.

To improve Claude’s performance on web searches, our web search and web fetch tools now automatically write and execute code to post-process query results. Instead of reasoning over full HTML files, Claude can dynamically filter the search results before loading them into context, keeping only what’s relevant and discarding the rest.

We’ve previously found this technique to be effective across other agentic workflows, and we’ve added tools such as code execution and programmatic tool calling for native support on our API. We’re now bringing these same techniques to web search and web fetch.

Evaluating Claude’s ability to search the web‍

We evaluated web search on Sonnet 4.6 and Opus 4.6 with and without dynamic filtering and no other tools enabled. Across two benchmarks, BrowseComp and DeepsearchQA, dynamic filtering improved performance by an average of 11% while using 24% fewer input tokens.

BrowseComp: Searching the web to find one answer‍

BrowseComp tests whether an agent can navigate many websites to find a specific piece of information that is deliberately hard to find online. Dynamic filtering improved Claude’s accuracy significantly, bringing Sonnet 4.6 from 33.3% to 46.6% and Opus 4.6 from 45.3% to 61.6%.
‍

DeepsearchQA: Searching the web to find many answers‍

DeepsearchQA presents agents with research queries that have many correct answers, all of which must be found via web search. It tests whether an agent can systematically plan and execute multi-step searches without missing any answers. It’s measured by an “F1 score,” which balances precision and recall—capturing both the accuracy of returned answers and the completeness of the search.

Dynamic filtering improved Claude’s F1 score from 52.6% to 59.4% for Sonnet 4.6 and from 69.8% to 77.3% for Opus 4.6.

Token costs will vary depending on how much code the model needs to write to filter context. Price-weighted tokens decreased for Sonnet 4.6 on both benchmarks but increased for Opus 4.6. To better understand your own costs, we recommend evaluating this tool against a representative set of web search queries your agent is likely to encounter in production.

Customer spotlight: Quora

Poe by Quora is one of the largest multi-model AI platforms, giving millions of users access to over 200 models through a single interface. Internal teams at Quora found that Opus 4.6 with dynamic filtering “achieved the highest accuracy on our internal evals when tested against other frontier models,” said Gareth Jones, Product and Research Lead. “The model behaves like an actual researcher, writing Python to parse, filter, and cross-reference results rather than reasoning over raw HTML in context.”

Dynamic filtering in the web search and fetch tools

Dynamic filtering will be turned on by default when using our new web search and web fetch tools with Sonnet 4.6 and Opus 4.6 on the Claude API. For complex web search queries, such as sifting through technical documentation or verifying citations, you can expect similar performance improvements to those shown above.

Here’s how to use it in the API:

{
  "model": "claude-opus-4-6",
  "max_tokens": 4096,
  "tools": [
    {
      "type": "web_search_20260209",
      "name": "web_search"
    },
    {
      "type": "web_fetch_20260209",
      "name": "web_fetch"
    }
  ],
  "messages": [
    {
      "role": "user",
      "content": "Search for the current prices of AAPL and GOOGL, then calculate which has a better P/E ratio."
    }
  ]
}

Code execution, memory, and more tools are now generally available

We’re also graduating several tools to general availability to help agents perform better across token-intensive tasks:

  • Code execution: Provides a sandbox for agents to run code during a conversation to filter context, analyze data, or perform calculations.
  • Memory: Store and retrieve information across conversations through a persistent file directory, so agents can retain context without keeping everything in the context window.
  • Programmatic tool calling: Execute complex multi-tool workflows in code, keeping intermediate results out of the context window.
  • Tool search: Dynamically discover tools from large libraries without loading all definitions into the context window.‍
  • Tool use examples: Provide sample tool calls directly in your tool definitions to demonstrate usage patterns and reduce parameter errors.

Getting started

Improved web search and web fetch—as well as code execution, memory, programmatic tool calling, tool search, and tool use examples—are available now on the Claude Platform. Read our API documentation to get started.

Transform how your organization operates with Claude

Get the developer newsletter

Product updates, how-tos, community spotlights, and more. Delivered monthly to your inbox.

Please provide your email address if you'd like to receive our monthly developer newsletter. You can unsubscribe at any time.