Improving skill-creator: Test, measure, and refine Agent Skills

Skill authors can now verify that their skills work, catch regressions, and improve descriptions.

  • Product Claude Code
  • Date March 3, 2026
  • Reading time 6 min
  • Share

Skill-creator now helps you write evals, run benchmarks, and keep your skills working as models evolve. These updates are available now in Claude.ai and Cowork, as a plugin for Claude Code, and within our repo.

Since launching Agent Skills last October, we've noticed that most authors are subject matter experts, not engineers. They know their workflows but don't have the tools to tell whether a skill still works with a new model, triggers when it should, or if it actually improved after an edit.

Today we're announcing skill-creator enhancements that help authors build with more confidence. We are bringing some of the rigor of software development (testing, benchmarking, iterative improvement) to skill authoring without requiring anyone to write code.

Two kinds of skills

Skills generally fall into two categories:

Capability uplift skills help Claude do something the base model either can't do or can't do consistently. Our document creation skills are good examples. They encode techniques and patterns that produce better output than prompting alone.

Encoded preference skills document workflows where Claude can already do each piece, but the skill sequences them according to your team's process. Examples: a skill that walks through NDA review against set criteria, or one that drafts weekly updates with data from various MCPs.

This distinction matters because these two types of skills may need testing for different reasons:

  • Capability uplift skills may become less necessary as models improve. Evals tell you when that's happened.
  • Encoded preference skills are more durable, but only as valuable as their fidelity to your actual workflow. Evals verify that fidelity.

Either way, testing turns a skill that seems to work into one you know works.

Using evals to test and improve skills

Skill-creator now helps you write evals, which are tests that check Claude does what you expect for a given prompt. If you've written software tests, this will feel familiar: define some test prompts (plus files if needed), describe what good looks like, and skill-creator tells you whether the skill holds up.

Our PDF skill, for instance, previously struggled with non-fillable forms. Claude had to place text at exact coordinates with no defined fields to guide it. Evals isolated the failure, and we shipped a fix that anchors positioning to extracted text coordinates.

Evals help in many ways, but two important uses are to catch quality regressions and understand model progress.

First, catching regressions in quality. As models and the infrastructure around them evolve, a skill that worked well last month might behave differently today. Running evals against a new model gives you an early signal when something shifts before it impacts your team’s work.

Second, knowing when general model capabilities have outgrown your skill. This applies mainly to capability uplift skills. If the base model starts passing your evals without the skill loaded, that's a signal the skill's techniques may have been incorporated into the model's default behavior. The skill isn't broken; it's just no longer necessary.

We've also added a benchmark mode that runs a standardized assessment using your evals. This is something you can run after model updates or as you iterate on the skill itself. It tracks eval pass rate, elapsed time, and token usage.

Your evals and results stay with you. Store them locally, integrate them with a dashboard, or plug them into a CI system.

Faster, more consistent evaluation with multi-agent support

Running evals sequentially can be slow, and accumulating context can bleed between test runs. Skill-creator now spins up independent agents to run evals in parallel with multi-agent support — each in a clean context with its own token and timing metrics. Faster results, no cross-contamination.

We've also added comparator agents for A/B comparisons: two skill versions, or skill vs. no skill. They judge outputs without knowing which is which, so you can tell whether a change actually helped.

Getting skills to trigger at the right time

Evals measure output quality, but that only matters if your skill triggers when it should. As your skill count grows, description precision becomes critical: too broad and you get false triggers, too narrow and it never fires. Skill-creator now helps you tune descriptions for more reliable triggering — it analyzes your current description against sample prompts and suggests edits that cut both false positives and false negatives.

We ran it across our document-creation skills and saw improved triggering on 5 out of 6 public skills.

Looking ahead

As models improve, the line between "skill" and "specification" may blur. Today, a SKILL.md file is essentially an implementation plan, providing detailed instructions telling Claude how to do something. Over time, a natural-language description of what the skill should do may be enough, with the model figuring out the rest.

The eval framework we're releasing today is a step in that direction. Evals already describe the "what." Eventually, that description may be the skill itself.

Getting Started

All skill-creator updates are available now on Claude.ai and Cowork. Ask Claude to use the skill-creator to get started.

Claude Code users can install the plugin or download from our repo.

Transform how your organization operates with Claude

Get the developer newsletter

Product updates, how-tos, community spotlights, and more. Delivered monthly to your inbox.

Please provide your email address if you'd like to receive our monthly developer newsletter. By submitting, you acknowledge the Anthropic Privacy Policy(opens in new tab) and can unsubscribe at any time.