Turn artifacts into Mac and Windows apps

Open the artifacts you use every day like any other app, and let them do more on your computer

  • Product Claude apps
  • Date November 24, 2026
  • Reading time 4 min
  • Share

Starting today, you can use Claude artifacts to create, run, and share desktop apps. The "Install as app" feature is rolling out in beta in Claude for Mac and Windows.

When an artifact is installed as a Mac or Windows app, it gets its own icon and opens in its own window instead of inside Claude. You can share it with others, and it needs your permission before it can interact with your computer. You choose how much to allow.

Each app can use Claude and your connectors, and it updates automatically when the underlying artifact is edited. This simplifies the process for building and maintaining apps for both knowledge workers and developers. Requests the app makes to Claude count toward your plan’s usage limits.

Artifacts started out as a work output you’d share, like a chart or a webpage. People now use them as tools for everyday work, like a meeting prep page that regularly pulls from their calendar and email, or a tracker for the orders that need to ship that day.

If you rely on a tool for work, it should open like the rest of your apps and remind you when something needs your attention.

What installed apps can do

Installed apps can send notifications or add items to your menu bar or system tray. You choose permissions for each app, and Team and Enterprise admins can turn app permissions and full access on or off for their organization.

People at Anthropic have used these to make:

You can see more demo apps made by one of our engineers here (opens in new tab).

Retro pixel-art desktop of demo apps made as artifacts, with the Library app menu open and four app windows

Permissions

There are three levels of permissions:

  • Default: Installed apps can only do what they’d be able to do in a browser.
  • App permissions: Apps can ask to use common features that Claude can tightly control, like creating always-on-top windows, listening for global shortcuts, or sending notifications.
  • Full computer access: Apps can ask to run programs and read, change, or delete your files without asking each time.

Your permission only covers the current version of the app, so Claude asks again after every update, even your own edits. If part of an app comes from another website, that part can change without Claude asking you again.

You can only give full access to apps you made or, on Team and Enterprise, apps made by people in your organization. Anthropic doesn’t review apps before you install them, so only give full access to apps you trust.

Getting started

Describe your app to Claude, try it as an artifact, and then click "Install as app." You don’t have to package or sign it, and it uses your Claude account, so there’s no API key or separate login.

Install as app is rolling out in beta on all plans. HIPAA-ready organizations and hybrid deployments can’t use it. It’s on by default for Team, with full access off. On Enterprise, it’s off until an owner turns it on. You need to be online and signed in to Claude to open an app. Some artifacts can’t be installed, including Claude Docs, Slides, and Sheets.

Update Claude for Mac or Windows, open an artifact you use every day, and choose "Install as app" from the Share menu.

Transform how your organization operates with Claude

Get the developer newsletter

Product updates, how-tos, community spotlights, and more. Delivered monthly to your inbox.

Please provide your email address if you'd like to receive our monthly developer newsletter. By submitting, you acknowledge the Anthropic Privacy Policy(opens in new tab) and can unsubscribe at any time.