Claude can now connect to your world

Claude can now connect to your apps and tools through Integrations, while advanced Research searches across the web, Google Workspace, and connected services to quickly deliver comprehensive reports.

  • Product Claude apps
  • Date May 1, 2025
  • Reading time 5 min
  • Share

Today we're announcing Integrations, a new way to connect your apps and tools to Claude. We're also expanding Claude's Research capabilities with an advanced mode that searches the web, your Google Workspace, and now your Integrations too. Claude can research for up to 45 minutes before delivering a comprehensive report, complete with citations. In addition to these updates, we're making web search available globally for all Claude users on paid plans.

Integrations

Last November, we launched the Model Context Protocol (MCP)—an open standard connecting AI apps to tools and data. Until now, support for MCP was limited to Claude Desktop through local servers. Today, we're introducing Integrations, allowing Claude to work seamlessly with remote MCP servers across the web and desktop apps. Developers can build and host servers that enhance Claude’s capabilities, while users can discover and connect any number of these to Claude.

When you connect your tools to Claude, it gains deep context about your work—understanding project histories, task statuses, and organizational knowledge—and can take actions across every surface. Claude becomes a more informed collaborator, helping you execute complex projects in one place with expert assistance at every step.

To start, you can choose from Integrations for 10 popular services, including Atlassian’s Jira and Confluence, Zapier, Cloudflare, Intercom, Asana, Square, Sentry, PayPal, Linear, and Plaid—with more to follow from companies like Stripe, GitLab and Box. Developers can also create their own Integrations in as little as 30 minutes using our documentation or solutions like Cloudflare that provide built-in OAuth authentication, transport handling, and integrated deployment.

Each integration drastically expands what Claude can do. Zapier, for example, connects thousands of apps through pre-built workflows, automating processes across your software stack. With the Zapier Integration, Claude can access these apps and your custom workflows through conversation—even automatically pulling sales data from HubSpot and preparing meeting briefs based on your calendar.

With access to Atlassian’s Jira and Confluence, Claude can collaborate with you on building new products, managing tasks more effectively, and scaling your work by summarizing and creating multiple Confluence pages and Jira work items at once.

Connect Intercom to respond faster to user feedback. Intercom's AI agent Fin, now an MCP client, can take actions like filing bugs in Linear when users report issues. Chat with Claude to identify patterns and debug using Intercom's conversation history and user attributes—managing the entire workflow from user feedback to bug resolution in one conversation.

Advanced Research

We're introducing several new updates to build on our recently-released Research capability. Claude can now conduct deeper investigations across hundreds of internal and external sources, delivering more comprehensive reports in anywhere from five to 45 minutes.

With its new ability to do more complex research, available when you toggle on the Research button, Claude breaks down your request into smaller parts, investigating each deeply before compiling a comprehensive report. While most reports complete in five to 15 minutes, Claude may take up to 45 minutes for more complex investigations—work that would typically take hours of manual research.

We've also expanded Claude's data access. We launched Research with support for web search and Google Workspace, but now with Integrations, Claude can also search any application you connect.

When Claude incorporates information from sources, it provides clear citations that link directly to the original material. This transparency ensures you can confidently use Claude's research findings, knowing exactly where each insight originated.

Getting started

Integrations and advanced Research are now available in beta on the Max, Team, and Enterprise plans, and will soon be available on Pro. Web search is now globally available to all Claude.ai paid plans. For more information on getting started with Integrations, MCP servers, and security and privacy practices when connecting data sources to Claude, visit our Help Center. ‍

Update: Expanded availability. (June 3, 2025)

Integrations and Research are now available on the Pro, Max, Ultra, Team, and Enterprise plans. Web search is available globally on all Claude plans.

‍

Transform how your organization operates with Claude

Get the developer newsletter

Product updates, how-tos, community spotlights, and more. Delivered monthly to your inbox.

Please provide your email address if you'd like to receive our monthly developer newsletter. By submitting, you acknowledge the Anthropic Privacy Policy(opens in new tab) and can unsubscribe at any time.