Your apps can now open in Claude, and Claude can work in them

Our partners can now embed their apps directly in Claude, so you and Claude can work in the same tool, on the same screen, without switching tabs.

  • Product Claude apps, MCP
  • Date November 10, 2026
  • Reading time 4 min
  • Share

Earlier this year, we launched interactive connectors (opens in new tab) to bring a small live view of tools into Claude. Starting today, where a connector supports it, you can open a tool beside your conversation or expand it to full screen, and ask Claude to work alongside you and make changes directly.

This is rolling out on the web and in the Claude desktop app on all plans, as part of the new Claude experience (opens in new tab) that brings chat and Cowork together. You’ll see these features once your account is updated with the new Claude or your organization turns it on.

What’s new:

  • Claude can work in your open tools. You can ask Claude to make changes to a page, row, or file that you have open and approve its actions the same way you approve a connector’s actions. Changes appear in the tool as Claude makes them, so you can keep working right alongside it.
  • The whole tool opens next to your conversation. You can work in the tool and hide the chat or go full screen when you need room. For tools like Confluence or Notion, that means you get the full editor, signed into your own account, rather than a limited preview.
  • Open a connected tool directly, without having to write a Claude prompt. When you want Claude’s help, you can ask from the same screen.
  • Pin the tools you use most. You can arrange them alongside your artifacts and access them with one click in your sidebar and the + menu.

Work with Claude in the tools you use

We’re starting with a small group of tools from our directory, including Asana, Canva, Carta, Dropbox, monday.com, Smartsheet, Vercel, and Webflow.

Here’s what you can do with some of the tools available in Claude today:

  • Adobe. Ask Claude to retouch, edit and add effects to photos; highlight, edit and redact PDFs.
  • Atlassian. Open a Confluence page beside your chat, ask Claude to write and edit, and review its changes live on the page.
  • Box. Open a Box file beside your chat, ask Claude to revise it, and compare the versions side by side before you keep the changes.
  • HubSpot. Prioritize pipeline tasks and follow-ups, then act on them in Claude.
  • Notion. Ask Claude to create a Notion doc or database. Build as you chat, or edit it yourself, without leaving Claude.
Logos of 13 tools that support interactive connectors in Claude

Figma, Harvey, and Shopify are also building integrations, and we encourage other developers to do the same.

For developers: built on MCP Apps

Interactive connectors run on MCP Apps, the open extension to the Model Context Protocol (opens in new tab) that lets an MCP server bring its own interface into AI applications. An MCP App you build isn’t limited to Claude and can run in any AI application that supports the extension (opens in new tab).

Until now, MCP Apps in Claude have mainly appeared as interactive views in the conversation. Claude now supports more of the extension, such as app tools, along with embedded sites, so a developer’s full app can run inside Claude.

Support for these capabilities is in public preview for developers. Developers can start building with them today. Read our docs (opens in new tab) to start building.

Getting started

You can connect the tools we mention above from the directory (opens in new tab), then open any tool from your chat or pin it to your sidebar.

For admins: If your organization already allows all of a connector’s tools, its new features appear as they roll out. Admins can restrict a connector’s tools the same way they do today.

Transform how your organization operates with Claude

Get the developer newsletter

Product updates, how-tos, community spotlights, and more. Delivered monthly to your inbox.

Please provide your email address if you'd like to receive our monthly developer newsletter. You can unsubscribe at any time.