Your favorite work tools are now interactive connectors inside Claude

Open Asana, Slack, Figma, and more in chat with MCP Apps

  • Product Claude apps
  • Date January 26, 2026
  • Reading time 4 min
  • Share

Starting today, we’re bringing interactive connectors to Claude with MCP Apps. You can open and interact with tools in Claude. Build and update project timelines in Asana. Draft, edit and send Slack messages in a formatted preview. Visualize ideas as diagrams in Figma—all without switching tabs.

Claude already connects to your tools and takes actions on your behalf. Now, with MCP Apps, those tools show up as interactive connectors right in the conversation, so you can see what's happening and collaborate in real time.

Here's what you can now do directly in Claude:

  • Amplitude – Build analytics charts, then explore trends and adjust parameters interactively to uncover hidden insights.
  • ‍Asana – Turn chats into projects, tasks, and timelines your team can see and execute in Asana.
  • Box - Search for files, preview documents inline, then extract insights and ask questions about your content.
  • Canva - Create presentation outlines, then customize branding and design in real-time to produce client-ready decks.
  • Clay - Research companies, find contacts with email and phone info, pull data like company size and funding, then draft personalized outreach directly in your conversation.
  • Figma – Prompt to turn text and images into flow charts, Gantt charts, or other visual diagrams in FigJam.
  • Hex - Ask data questions and get answers complete with interactive charts, tables, and citations.
  • monday.com - Manage your work, run projects, update boards, smartly assign tasks, and visualize progress with insights.
  • Slack (from Salesforce) – Search and retrieve Slack conversations for context, generate message drafts, format them your way, and review before you post.

Coming soon: Salesforce - Bring enterprise context to Claude with Agentforce 360, enabling teams to reason, collaborate, and act from a single, connected interface.

MCP Apps: Built on an open standard‍

The underlying technology is built on the Model Context Protocol (MCP), the open standard for connecting tools to AI applications. MCP Apps is a new extension to MCP that lets any MCP server deliver interactive connectors with a rich user interface within any supporting AI product—not just Claude.

We open sourced MCP to give the ecosystem a universal way to connect tools to AI. Now we're extending MCP further so developers can build interactive UI on top of it, wherever their users are.

To learn more, see the announcement of MCP Apps - The First Official MCP Extension.

Getting started

Start using interactive connectors (MCP Apps) in Claude today. Head to claude.ai/directory and connect to apps under the "featured" section to get started. Available in Claude on mobile, web and desktop for Free, Pro, Max, Ultra, Team, and Enterprise plans. Also now available on Claude Cowork.‍

Transform how your organization operates with Claude

Get the developer newsletter

Product updates, how-tos, community spotlights, and more. Delivered monthly to your inbox.

Please provide your email address if you'd like to receive our monthly developer newsletter. You can unsubscribe at any time.