Introducing artifacts for legal work

Claude for Legal now includes ready-to-use artifacts for legal work that teams can adapt with their own data and connectors, and share across the business.

  • ProductClaude Enterprise
  • DateOctober 28, 2026
  • Reading time5 min
  • Share

Today, we’re introducing ready-to-use artifacts that legal professionals can adapt to how their teams work and share with colleagues across the business. Since we launched Claude for Legal in May, the most common requests from legal teams have been for simpler setup and easier ways to work with colleagues.

Artifacts are interactive tools, such as trackers and dashboards, that teams can use and share in Claude. Our new legal gallery includes artifacts for specific tasks, such as reviewing a stack of contracts, tracking regulatory changes, and taking in legal requests from the business. Each artifact opens with an example, so legal professionals can see how the work comes together before adding their own data and connectors. Each answer or output has a link to its source.

We are also funding public interest groups building artifacts for access-to-justice work and legal education programs teaching tomorrow’s lawyers to build with Claude, and we are starting a Legal Ambassadors Program so legal professionals can learn from each other.

With these artifacts, a legal professional brings their own documents and sources, Claude completes the first pass, and a lawyer applies their judgment to the results. They cover the work legal teams raised with us most often:

  • Cite check compares a legal document with its sources and flags quotes that don’t match, wrong page numbers, and sources that don’t support the claim.
  • Jurisdiction survey matrix compares a legal topic, such as data breach notice rules, across states or countries in one table, with links to the underlying law.
  • Matter board turns engagement letters, emails, or spreadsheets into one board of open matters, showing the owner, next step, and next deadline.
  • Playbook deviation board compares contracts with your company’s standard terms, flags each clause that differs, and sends it to the person who approves exceptions.
  • Regulatory horizon scan maps upcoming regulations on a timeline, based on your company’s business and where it operates, and ranks them by impact with links to the sources.
  • Tabular review builds a table from a set of contracts, showing the terms you ask about, such as severance or non-competes, with links to the exact language.

Tailored to how teams work and shared with guardrails

Every legal team works differently and artifacts work best when they’re connected to the systems legal teams already use. Legal professionals can ask Claude to tailor artifacts to their team and use connectors to bring in their playbooks or research sources, so nobody has to upload documents manually.

Since we launched Claude for Legal, we’ve added more than 60 legal connectors, including Bloomberg Law, Filevine, Ivo, Legora, and Patlytics. See our legal directory (opens in new tab) for the complete list.

Artifacts enable collaboration inside and outside the organization. A legal team can work on an artifact with colleagues across the business or with clients and partners, with sharing settings that ensure privacy and support ethical walls between teams.

We partnered with legal tech companies and law firms to build artifacts for legal professionals. Each artifact is in the gallery for legal professionals to discover, test, and adapt to their work:

  • AI Governance Benchmark built by Goodwin (opens in new tab) benchmarks a company's approach to AI governance to surface potential gaps.
  • Harvey Intake built by Harvey (opens in new tab) gives business users one place in Claude to send legal questions and requests, answering routine ones from Legal’s own guidance in Harvey and routing the rest to a lawyer, whose reply comes back in Claude.
  • Obligations Checker built by Foley & Lardner (opens in new tab) reviews agreements for the obligations of both parties and helps validate expectations pre-closing and track expectations post-closing.
  • Subpoena Response Tool built by PwC (opens in new tab) turns your team's precedents, standard objections and templates into automated, audit-ready first drafts so lawyers can focus on the complex issues while responding faster.

We are excited to see legal tech companies, law firms, legal aid organizations create and share their own artifacts, and have more artifacts coming from Legora and Orrick.

The gallery includes nine access-to-justice artifacts, five of which were built by nonprofit and public interest organizations we supported with Claude credits:

  • Criminal Charge Reality Check built by Zealous (opens in new tab) takes a criminal charge and shows defense teams the sentencing range, public data on how those cases usually end, and standard playbooks for release. New York only.
  • Immigration Papers Reader built by Mobile Pathways (opens in new tab) turns a client’s immigration paperwork into a plain-language first read of key dates and missing documents.
  • Rent Ledger Reviewer built by Rising for Justice (opens in new tab) helps attorneys find errors in a landlord’s rent ledger when preparing an eviction case. Based on D.C. law.
  • Record-Sealing Screener built by Rising for Justice (opens in new tab) helps attorneys assess whether a client’s criminal record is eligible for sealing. Based on D.C. law.
  • Record Clearance built by The Access Project (opens in new tab) helps legal aid teams work out whether a client’s record can be cleared under their state’s rules.

This builds on the Oxford Justice Innovators Programme, our 12-month program with the Oxford Institute of Technology and Justice and Microsoft that supports up to 10 innovators expanding access to justice.

We are also launching the Legal Ambassadors Program, a community for legal professionals who build with Claude to share their work and learn from each other. Join the waitlist (opens in new tab).

Getting started

Legal teams can browse the gallery (opens in new tab) in Claude or start from our Claude for Legal (opens in new tab) page.

To plan a rollout for your organization, talk to our sales team or work with one of our implementation partners, including Accenture, AnswerRocket, Caylent, Deloitte, KPMG, Lazer, Perficient, phData, Protiviti, Provectus, PwC, Sia Partners, and Tenex. For more information on each of these partners, see our partner directory (opens in new tab).

Transform how your organization operates with Claude

Get the developer newsletter

Product updates, how-tos, community spotlights, and more. Delivered monthly to your inbox.

Please provide your email address if you'd like to receive our monthly developer newsletter. You can unsubscribe at any time.