Introducing Citations on the Anthropic API

Claude can now cite specific passages from your documents, delivering verifiable responses with built-in source tracking.

  • Product Claude apps
  • Date June 23, 2025
  • Reading time 5 min
  • Share

Update: Now available in Amazon Bedrock. (June 30, 2025)

Today, we're launching Citations, a new API feature that lets Claude ground its answers in source documents. Claude can now provide detailed references to the exact sentences and passages it uses to generate responses, leading to more verifiable, trustworthy outputs.

Citations is generally available on the Anthropic API and Google Cloud’s Vertex AI.

Trust by verification

All Claude models are trained to be trustworthy and steerable by design. Citations builds upon this foundation, addressing a specific need in AI applications: verifying the sources behind AI-generated responses.

Previously, developers relied on complex prompts that instruct Claude to include source information, often resulting in inconsistent performance and significant time investment in prompt engineering and testing. With Citations, users can now add source documents to the context window, and when querying the model, Claude automatically cites claims in its output that are inferred from those sources.

Our internal evaluations show that Claude's built-in citation capabilities outperform most custom implementations, increasing recall accuracy by up to 15%.1

Use cases

With Citations, developers can create AI solutions that offer enhanced accountability across use cases like:

  • Document summarization: Generate concise summaries of long documents, like case files, with each key point linked back to its original source.
  • Complex Q&A: Provide detailed answers to user queries across a large corpus of documents, like financial statements, with each response element traced back to specific sections of relevant texts.
  • Customer support: Create support systems that can answer complex queries by referencing multiple product manuals, FAQs, and support tickets, always citing the exact source of information.

How it works

When Citations is enabled, the API processes user-provided source documents (PDF documents and plain text files) by chunking them into sentences. These chunked sentences, along with user-provided context, are then passed to the model with the user's query. Alternatively, users can provide their own chunks for the source documents.

Claude analyzes the query and generates a response that includes precise citations based on the provided chunks and context for any claims derived from the source material. Cited text will reference source documents to minimize hallucinations.

This approach offers superior flexibility and ease of use, as it doesn't require file storage and seamlessly integrates with the Messages API.

Pricing

Citations uses our standard token-based pricing model. While it may use additional input tokens to process documents, users will not pay for output tokens that return the quoted text itself.

Customer spotlight: Thomson Reuters

Thomson Reuters uses Claude to power their AI platform, CoCounsel, helping legal and tax professionals synthesize expert knowledge and deliver comprehensive advice to clients.

“For CoCounsel to be trustworthy and immediately useful for practicing attorneys, it needs to cite its work. We first built this ourselves, but it was really hard to build and maintain. That's why we were excited to test out Anthropic’s Citations functionality. It makes citing and linking to primary sources much easier to build, maintain, and deploy to our users. This capability not only helps minimize hallucination risk but also strengthens trust in AI-generated content. The Citations feature will enable us to build an even more accurate and thorough AI assistant for lawyers,” said Jake Heller, Head of Product, CoCounsel, Thomson Reuters.

Customer Spotlight: Endex

Endex uses Claude to power an Autonomous Agent for financial firms.

"With Anthropic's Citations, we reduced source hallucinations and formatting issues from 10% to 0% and saw a 20% increase in references per response. This removed the need for elaborate prompt engineering around references and improved our accuracy when conducting complex, multi-stage financial research,” said Tarun Amasa, CEO, Endex.

Get started

Citations is now available for the new Claude 3.5 Sonnet and Claude 3.5 Haiku. To start using Citations, explore our documentation.

Transform how your organization operates with Claude

Get the developer newsletter

Product updates, how-tos, community spotlights, and more. Delivered monthly to your inbox.

Please provide your email address if you'd like to receive our monthly developer newsletter. You can unsubscribe at any time.