Introducing Claude Ship

Open a pull request and get back to building. Claude can now review pull requests, fix them, and approve the ones that a team's policy allows.

  • Date November 23, 2026
  • Reading time 6 min
  • Share

Anyone who has opened a pull request knows how this goes. They start on the next thing, and then the review comes back. So they stop, dig back into the old code, push a fix, and wait for the review to run again. Then they go find someone to approve it.

There's a good reason it works this way. Most teams want a person to approve every change, and that's easy to keep up with when people write every line. But a lot of developers build with agents now. On the Claude Code team, Claude writes most of our code, and we wanted everything after the PR to move that fast too.

That's why we built Claude Ship, available today in beta. It can review PRs, fix them, and decide what's ready to merge based on policies each team sets. Teams stay in control of where it runs and which changes need a person. The goal: ship code as fast as teams write it.

Eligible Claude Enterprise organizations can claim at least $10,000 in Claude Ship credits to use within 30 days of claiming. Claim by January 15, 2027. Terms apply.

How Claude Ship works: review, fix, and approve

Claude Ship is made up of Code Review, which is already generally available, and two new agents in beta: PR Steward and Claude Approvals. Together, they take a pull request through review, fixes, and an approval decision so teams don't have to manage each step manually.

Claude Ship helps teams review PRs, fix them, and decides what's ready to merge. Claude Ship uses AI and may miss bugs, security vulnerabilities, or other issues.

Code Review performs an in-depth review of pull requests against the codebase through multiple lenses. It collects findings, adversarially verifies them, categorizes them, and posts them to a PR. On the Claude Code team, where Claude's review is one layer of a broader process, merged PRs more than doubled from June to September while the share reverted fell by more than 40%. Code Review gives teams fast reviews, clear findings, and a choice of Quick, Standard, or Deep review levels for each repository.

Example of Code Review posting findings on a pull request.

PR Steward works to keep a PR green, but is designed not to approve or merge pull requests. It jumps in on failing CI checks, merge conflicts, and review feedback from Code Review, other review tools, or team members. After every push, it comments with what it changed and how to undo it. Developers can comment @claude with an instruction to steer the work, or @claude stop to have it step back.

Example of PR Steward working on fixes on a pull request.

From there, Claude Approvals applies an approval policy that the team writes as a file in the repository. Claude can approve routine changes on its own if the policy allows it, or can require deeper human sign-off for certain scenarios. It works like a smarter CODEOWNERS file. Teams can have Claude Approvals consider a variety of signals in its decision-making process, including Code Review findings or their own classifiers using natural language. For most customers, we recommend enabling this first in observe-only mode to build confidence before configuring branch protection to require Claude Approvals' green light.

Example of a Claude Approvals policy file.
Example of a pull request that met its approval policy.

Two ways to get started

For developers: /ship it from Claude Code

Developers can try Claude Ship on their own pull requests with the new /ship command in Claude Code. When a change is ready, they run /ship. Claude pushes it, opens the PR, reviews the change, and works on feedback and failing checks to help get it ready to merge. What can merge depends on the developer's permissions and the repository's branch rules.

Example of running /ship in Claude Code.

For admins and engineering leaders: set the rules, one repository at a time

Turning Claude Ship on for an entire repository puts it to work across a team's pull requests automatically, under settings and an approval policy the team controls. Developers don't need to manually invoke the /ship command.

  • Admins choose where it runs. An admin turns on Code Review and PR Steward for each repository. Claude Approvals starts when a connected repository has a policy file on its default branch, and an admin can turn it off.
  • Each repository gets the settings it needs. Admins choose the review level (Quick, Standard, or Deep), choose when reviews run, and configure spend limits.
  • Teams keep the tools they have. Claude Ship works with existing branch protection and required checks.

Teams set the pace. They can start with one repository, choose a review level and when reviews run, set a monthly spend limit, and run their approval policy in observe mode until they trust it.

How the Claude Code team ships

We run Claude Ship on many of our own pull requests. One of the biggest changes is who can act on customer feedback. For example, a product manager on the Claude Code team can now read a piece of feedback, talk through ideas and tradeoffs with Claude Tag, have it open a PR, and move on to the next thing while Claude Ship takes it through review, fixes, and an approval decision.

Recently, a customer was confused because our Analytics API documentation implied an Admin key could pull Pro and Team usage. The PM asked Claude Tag whether a fix was in flight, and it opened one. Code Review found nothing blocking, a docs reviewer signed off, Claude Approvals passed, and the fix merged that same evening.

What customers are saying

Availability

Claude Ship is available on Claude Team and Enterprise plans for repositories on GitHub. Code Review is generally available, and PR Steward and Claude Approvals are in beta.

Claude Ship usage is billed on tokens, so turning it on can add to an organization’s costs. The amount depends on the number and size of pull requests covered, the review level, how often reviews run, and how much work PR Steward does. Admins can set spend limits for Code Review and PR Steward. Claude Approvals has no base charge, but classifiers in a policy are billed on the tokens they use, and a policy that uses Claude's review triggers a billed Code Review, even in observe mode. Running /ship counts as regular Claude Code usage.

Claude Ship is not available to organizations with Zero Data Retention, the HIPAA configuration, or customer-managed encryption keys.

Get started

Developers can update Claude Code and run /ship on their next change. /ship is rolling out in Claude Code and the desktop app starting today.

Teams already using Code Review can add PR Steward on a repository, and an approval policy in observe mode.

Teams new to Code Review can read the setup guide to connect GitHub and turn on their first repository.

Learn more in documentation.

Transform how your organization operates with Claude

Get the developer newsletter

Product updates, how-tos, community spotlights, and more. Delivered monthly to your inbox.

Please provide your email address if you'd like to receive our monthly developer newsletter. By submitting, you acknowledge the Anthropic Privacy Policy(opens in new tab) and can unsubscribe at any time.