Introducing dynamic workflows in Claude Code

  • Product Claude Code
  • Date May 28, 2026
  • Reading time 3 min
  • Share

Update: Dynamic workflows are now generally available.

Today we're introducing dynamic workflows in Claude Code, helping Claude take on the most challenging tasks end-to-end. Work you'd normally plan in quarters now finishes in days. Claude dynamically writes orchestration scripts that run tens to hundreds of parallel subagents in a single session, checking its work before anything reaches you.

Some problems are too big for one pass by a single agent, especially in complex, legacy codebases: a bug hunt across an entire service, a migration that touches hundreds of files, a plan you want stress-tested from every angle before you commit to it. Dynamic workflows can handle all of these end-to-end.

Dynamic workflows are generally available in the Claude Code CLI, Desktop, and the VS Code extension for Pro, Max, Ultra, Team, and Enterprise plans, as well as on the Claude API, on Amazon Bedrock, Vertex AI, and Microsoft Foundry.

Note: Dynamic workflows can consume substantially more tokens than a typical Claude Code session, so we recommend starting on a scoped task to get a feel for usage in your work.

For the best experience, turn on auto mode when using dynamic workflows. From there, you have two ways to start a workflow:

  1. Ask Claude to create a dynamic workflow directly (e.g., “Create a workflow”), or
  2. Switch on a new Claude Code-specific setting called ultracode. This is accessible through the effort menu and it sets the effort level to xhigh, while letting Claude decide automatically when to use a workflow to handle your task.

Dynamic workflows in action

Early access users and teams inside Anthropic have been using dynamic workflows for a wide range of use cases, including:

  • Codebase-wide bug hunts, profiler-guided optimization audits, and security audits: Claude searches a service or repo in parallel, then runs independent verification on every finding so the report surfaces real issues. The same shape works for hardening passes: auth checks, input validation, and unsafe patterns across an entire codebase.
  • Large migrations and modernization efforts: Claude can handle framework swaps, API deprecations, language ports that span thousands of files end-to-end.‍
  • Critical work you need checked twice: When the cost of a wrong answer is high, a workflow gives Claude independent attempts at the problem and adversarial agents working to break the result before you see it.

Rewriting Bun with dynamic workflows

An example of what dynamic workflows can unlock at scale is the recent rewrite of Bun. Jarred Sumner used dynamic workflows to port Bun from Zig to Rust with 99.8% of the existing test suite passing, roughly 750,000 lines of Rust, and eleven days from first commit to merge. One workflow mapped the right Rust lifetime for every struct field in the Zig codebase. The next wrote every .rs file as a behavior-identical port of its .zig counterpart, hundreds of agents working in parallel with two reviewers on each file. A fix loop then drove the build and test suite until both ran clean. After the port landed, an overnight workflow addressed unnecessary data copies and opened a PR for each for final review. While not yet in production, all of this was handled by dynamic workflows. Jarred will be writing about this more in the future.

How it works

When a workflow kicks off, Claude plans dynamically based on your prompt, breaks it into subtasks, and fans the work out across subagents running in parallel. Results are checked before they're folded in, and you come back to a single, coordinated answer. Agents address the problem from independent angles, other agents try to refute what they found, and the run keeps iterating until the answers converge—which is how a workflow reaches results a single pass can't.

Dynamic workflows are built for parallel and long-running work that can extend into hours and days, doing the most complex engineering work that previously would have taken weeks. Progress is saved as the run goes, so a job that's interrupted picks up where it left off instead of starting over. Because the coordination happens outside the conversation, the plan stays on track no matter how big the task gets.

It’s important to note that dynamic workflows consume meaningfully more usage than a typical Claude Code session. The first time a workflow triggers, Claude Code shows what's about to run and asks you to confirm. Organization admins can also optionally disable workflows through managed settings.

Getting started

Dynamic workflows are on by default for Max, Ultra, Team, and Enterprise plans, and when using Claude Code via the API. Pro plan users can enable them in /config. Ask Claude to create a workflow or turn on the Claude Code-specific setting ultracode to get started. Admins can manage availability in settings.

Read the documentation to learn more.

Transform how your organization operates with Claude

Get the developer newsletter

Product updates, how-tos, community spotlights, and more. Delivered monthly to your inbox.

Please provide your email address if you'd like to receive our monthly developer newsletter. You can unsubscribe at any time.