Introducing Personal Finance in Claude

Ask Claude about your money and get straight answers from the accounts you connect.

  • Date November 5, 2026
  • Reading time 5 min
  • Share

Getting answers about your money no longer means opening every banking app and doing the math yourself. With Personal Finance in Claude, you can securely connect your bank and card accounts and ask in your own words. Access is read-only, and Personal Finance can’t move, manage, or invest your money.

Claude gives you answers in everyday language, from your balances and transactions, and explains any term that's new to you. Like the rest of Claude, Personal Finance has no ads or sponsored recommendations, and it doesn’t offer credit cards, loans, or savings accounts of its own, so your money questions get a straight answer.

Personal Finance starts rolling out in beta this week, on the Pro, Max, and Ultra plans in the US.

What it looks like

Say it's late in the month and payday is still 10 days away. When you ask Claude, "Where did my money go this month?" it adds up your spending across the accounts you connected and sorts it by category. In this example, that comes to $4,309.37, with more than half going to rent and utilities and $1,024.51 to food and drink.

From there, you can dig deeper: "Is that more than usual?" "Anything else I'm missing?" "So what's left before payday?" Claude checks the previous months and points to a membership renewal. Then Claude tells you about four payments that will come out of your checking account before payday, and what you’ll have left: $1,393.22.

If you ask whether anything looks off, Claude reads across every account you've connected and can point to what's easy to miss, like charges that hit twice, unexpected fees, or a bill that’s crept up all year. You can also ask bigger questions, like "Am I spending more than I make?" or "What's an APR, and what has mine cost me this year?" Claude explains the term, then adds up the interest you've been charged.

Ask for a weekly spending chart, a calendar of what's due, or a dashboard of the numbers you choose, and Claude builds one you can keep adjusting.

Security and privacy

Claude's access is read-only. Personal Finance helps you understand your money, and it isn't designed to give investment advice. Claude can make mistakes in its answers, so ask which transactions are behind a number, and check important figures with your bank.

Your accounts are only connected once you sign in to your bank yourself through Plaid, a service that connects apps to banks. That's where you agree to its terms and approve Claude's read-only access, so Claude doesn't ask for or see your bank password.

For the accounts you choose to connect (and only those), Claude sees the bank's name, each account's name, type, and last four digits, balances and credit limits, and up to two years of transactions. When you chat with Claude in the Personal Finance hub, those conversations aren't used to train our models. For anything you share with Claude outside the hub, your privacy settings apply. You can unlink an account anytime, and then Claude can no longer see its data. More details can be found in our Privacy Center.

Getting started

When you see Personal Finance in Claude's sidebar, open it, connect one account, and ask a single question, like "Can I afford a trip this spring?" or "How much could I save each month?" You'll find the setup steps, and how your data is used and kept, in the Help Center. (opens in new tab)

What’s next

Personal Finance is a first step. For life’s bigger money decisions, we think people are best served by Claude working alongside the licensed professionals and regulated firms they trust. We’re exploring how to make that possible in Claude, and we’d like to hear from banks, wealth managers, and financial services companies who want to help shape it.

Transform how your organization operates with Claude

Get the developer newsletter

Product updates, how-tos, community spotlights, and more. Delivered monthly to your inbox.

Please provide your email address if you'd like to receive our monthly developer newsletter. By submitting, you acknowledge the Anthropic Privacy Policy(opens in new tab) and can unsubscribe at any time.