Introducing the reseller program for the Claude Partner Network
Businesses have long relied on trusted local partners to help them adopt new technologies. As more businesses move AI into production, they need partners who bring deep technical expertise, with strong support behind them.
Today, we’re announcing a reseller program for the Claude Partner Network (opens in new tab). We’re launching in Japan and Korea with nine initial partners: Classmethod, KDDI iret, NEC Corporation, Nomura Research Institute, and Serverworks in Japan; and Samsung SDS, LG CNS, Megazone Cloud, and SK AX in Korea.
Resellers sell Claude to their customers and hold the commercial relationship, while services partners help customers deploy and build with Claude. Many partners do both. By offering a dedicated reseller program, Anthropic will help businesses work with partners in their local languages and currencies, and through existing contracts with the authorized partners they already work with.
In Japan alone, the number of enterprises using Claude has increased tenfold since October 2025, and partners in Japan and Korea have delivered some of the most sophisticated Claude deployments. For example, one of our launch partners (opens in new tab) rebuilt a 20-year-old project management system for a construction company in seven months.
“Companies in Japan have long grown alongside local partners they trust,” said Hidetoshi Tojo, Executive Officer, Head of Japan, Anthropic. “With this reseller program, our partners can bring Claude to customers in their own language and currency, through the contracts they already have. We look forward to working with them to help more organizations in Japan put Claude to work safely.”
“Companies in Korea are moving quickly from testing AI to putting it to work across their businesses,” said KiYoung Choi, Representative Director of Korea, Anthropic. “Our reseller partners know their industries and customers well, and this program gives them the training and support to help more organizations in Korea adopt Claude with confidence.”
What this means for partners and businesses
The new reseller program will help local partners scale faster through dedicated support and training from the Claude Partner Network. Businesses can find and work with partners that are trained, certified, and supported by Anthropic.
- Certification: A partner’s employees can build real expertise with Claude and earn certification through Anthropic Partner Academy (opens in new tab). Certification gives customers confidence in a partner’s ability to make Claude work for them.
- Structured support: Partners provide technical support to their customers, backed by Anthropic.
- Simple invoicing: Partners sell Claude directly to their customers through one contract and one invoice, in their local currency.
- Unified architecture: Partners can resell Claude on Amazon Bedrock. They can build with the architecture that works best for them and allow customers to use their committed cloud spend.
Expanding the Claude Partner Network offers more choice for businesses and partners. Businesses can still buy Claude directly from Anthropic, or through Amazon Bedrock, Google Cloud, and Microsoft Foundry. For partners, reselling adds another way to serve their customers.

“With over 500 Claude-certified employees, we use Claude every day in our own work. We look forward to helping more Japanese enterprises adopt Claude safely and achieve real results.”
“We will empower customers to scale Claude in-house through AI-driven development and AI agents by combining our multi-cloud AI expertise with proven insights from our own internal adoption of Claude.”
“Together with Anthropic, NEC is helping Japanese enterprises and public sector customers move AI into production with Claude. We combine our systems integration and security expertise with lessons from using Claude company-wide as part of Client Zero, our practice of being our own first customer.”
“Valuing Claude’s safety and performance since 2023, NRI has halved document review time, boosted development productivity with company-wide Claude Code adoption, and supported many clients. We will accelerate clients’ business expansion through this program.”
“We have helped customers modernize their IT infrastructure since the early days of the cloud, and we believe AI is bringing an even greater turning point. As an authorized reseller in the Claude Partner Network, we now take customers from procurement to secure deployment and everyday use.”
“Joining Anthropic's Claude Partner Network Reseller Program reflects the hands-on experience we have gained deploying Claude and our deep expertise with cloud technologies. We are committed to helping enterprises adopt and get the most out of Claude, tailored to each customer's environment and needs.”

“Becoming a reseller in the Claude Partner Network marks a new phase in our work with Anthropic. By combining Claude with Samsung SDS’s industry expertise, we will help grow AI adoption in Korea.”

“Joining the Claude Partner Network reseller program strengthens how LG CNS supports our customers in their AI transformation. We will continue to bring Claude to customers across industries and businesses, with a focus on agentic AI and agentic coding.”
“Real value from AI comes from matching the right AI to the right business needs. Together with Anthropic, we help customers use Claude effectively and provide end-to-end support for their AI environments.”
What’s next
In the coming months, we’ll add more partners and countries to the reseller program.
We built the Claude Partner Network to help any partner build a Claude practice and to assist customers in finding qualified partners to bring Claude into their businesses.
Anthropic has committed $100 million to support partner training, dedicated technical support, and shared marketing.