Introducing routines in Claude Code

Define repeatable routines that work your backlog, review your PRs, and respond to events in the cloud.

  • Product Claude Code
  • Date April 14, 2026
  • Reading time 5 min
  • Share

Today, we're introducing routines in Claude Code in research preview. A routine is a Claude Code automation you configure once — including a prompt, repo, and connectors — and then run on a schedule, from an API call, or in response to an event. Routines run on Claude Code’s web infrastructure, so nothing depends on your laptop being open.

Developers already use Claude Code to automate the software development cycle, but until now, they've managed cron jobs, infrastructure, and additional tooling like MCP servers themselves. Routines ship with access to your repos and your connectors, so you can package up automations and set them to run on a schedule or trigger.

How it works

Scheduled routines

Give Claude Code a prompt and a cadence (hourly, nightly, or weekly) and it runs on that schedule:

Every night at 2am: pull the top bug from Linear, attempt a fix, and open a draft PR.

If you're using /schedule in the CLI, those tasks are now scheduled routines.

API routines

You can also configure routines to be triggered by API calls. Every routine gets its own endpoint and auth token. POST a message, get back a session URL. Wire Claude Code into your alerting, your deploy hooks, your internal tools—anywhere you can make an HTTP request:

Read the alert payload, find the owning service, and post a triage summary to #oncall with a proposed first step.

If you're building cloud-hosted agents on the Claude Platform rather than automating Claude Code, scheduled deployments in Claude Managed Agents give your own agents the same run-on-a-schedule behavior.

Webhook routines, starting with GitHub

Subscribe a routine to automatically kick off in response to GitHub repository events. Claude will create a new session for every PR matching your filters and run your routine.

Please flag PRs that touch the /auth-provider module. Any changes to this module need to be summarized and posted to #auth-changes.

Claude opens one session per PR and will continue to feed updates from that PR to the session, so it can address follow-ups like comments and CI failures.

We plan to expand webhook-based routines to trigger from more event sources in the future.

What teams are building

A few common patterns have emerged for early users creating routines:

Scheduled routines

  • Backlog management: triage new issues nightly, label, assign, and post a summary to Slack
  • Docs drift: scan merged PRs weekly, flag docs that reference changed APIs, and open update PRs

API routines

  • Deploy verification: your CD pipeline posts after each deploy, Claude runs smoke checks against the new build, scans error logs for regressions, and posts a go/no-go to the release channel
  • Alert triage: point Datadog at the routine's endpoint, Claude pulls the trace, correlates it with recent deployments, and has a draft fix waiting before on-call opens the page
  • Feedback resolution: a docs feedback widget or internal dashboard posts the report, Claude opens a session against the repo with the issue in context, and drafts the change

GitHub routines

  • Library port: every PR merged to a Python SDK triggers a routine that ports the change to the parallel Go SDK, and opens a matching PR
  • Bespoke code review: on PR opened, run your team's own checklist across security and performance, leaving inline comments before a human reviewer looks

Getting started

Routines are available today for Claude Code users on Pro, Max, Ultra, Team, and Enterprise plans with Claude Code on the web enabled. Head to claude.ai/code to create your first routine, or type /schedule in the CLI.

Routines draw down subscription usage limits in the same way as interactive sessions. In addition, routines have daily limits: Pro users can run up to 5 routines per day, Max users can run up to 15 routines per day, and Team and Enterprise users can run up to 25 routines per day. You can run extra routines beyond these limits with extra usage. See the docs for more information.

Transform how your organization operates with Claude

Get the developer newsletter

Product updates, how-tos, community spotlights, and more. Delivered monthly to your inbox.

Please provide your email address if you'd like to receive our monthly developer newsletter. By submitting, you acknowledge the Anthropic Privacy Policy(opens in new tab) and can unsubscribe at any time.