Introducing the Claude apps gateway for Amazon Bedrock and Google Cloud

  • Product Claude Code
  • Date June 29, 2026
  • Reading time 4 min
  • Share

Today, we're introducing the Claude apps gateway for Amazon Bedrock and Google Cloud. Previously, running Claude Code on these platforms has meant provisioning a cloud credential per developer, manually pushing settings to every laptop, and standing up separate tooling to see per-developer spend. The gateway is a self-hosted control plane that gives you corporate SSO login, centrally enforced policy, role-based access, and per-user cost attribution for Claude Code.

Deploying the gateway

The gateway is run as a single stateless container deployed on Linux and backed by a PostgreSQL database. It holds your upstream credential, authenticates developers against your identity provider, distributes and enforces managed settings, and reports per-user usage to a collector you operate. Onboarding a developer means adding them to your Identity Provider (IdP). Offboarding means removing them.

The gateway is built and shipped by Anthropic inside the same claude binary your developers already install, so you can run it in one stateless container on your infrastructure. Because the gateway and the client are built together, the /login flow is gateway-aware, the client applies managed settings automatically at sign-in, and policy is enforced consistently on every request.

How the gateway works

The gateway handles:

  • Identity. It acts as an OpenID Connect (OIDC) relying party against Google Workspace, Microsoft Entra ID, Okta, or any standards-compliant OIDC provider, and issues a short-lived session. No long-lived secrets sit on developer machines.
  • Policy. You can define managed settings once on the server, and clients receive the policy at sign-in and the gateway enforces it on every request. You can adjust allowed models and default settings centrally.
  • Telemetry. The client stamps a usage metric for every request, and the gateway relays it over OTLP to a collector you configure, in your network and on your retention schedule.
  • Routing. The gateway holds your upstream credential and routes inference to the Claude API, Amazon Bedrock, or Google Cloud, with optional failover between providers.
  • Spend caps. The gateway allows you to set daily, weekly, and monthly spend limits. Limits can be applied per organization, group, or user.

The gateway does not send inference traffic or usage data to Anthropic unless you configure it to use the Claude API. We're also publishing the protocol the gateway uses, so other gateway developers can implement the same features.

Getting started

The gateway is available now. To get started:

  • Deploy the gateway: Download the Claude Code CLI binary, point gateway.yaml at your OIDC issuer and upstream credential, and register one OIDC app in your IdP.
  • Roll it out: Configure the forceLoginMethod and forceLoginGatewayUrl parameters in managed-settings.json on client machines. Clients connect to your gateway on first boot.

See the documentation to learn more.

Transform how your organization operates with Claude

Get the developer newsletter

Product updates, how-tos, community spotlights, and more. Delivered monthly to your inbox.

Please provide your email address if you'd like to receive our monthly developer newsletter. You can unsubscribe at any time.