Bringing QuickBooks Financial Platform into Claude

Intuit’s QuickBooks and Accountant Suite plugins let businesses and accountants manage their books in Claude and review changes before they're saved.

  • Product Claude
  • Date December 8, 2026
  • Reading time 4 min
  • Share

Today we're launching the QuickBooks in Claude (opens in new tab) and the Intuit Accountant Suite (opens in new tab) plugins, built in partnership with Intuit for small business owners and the accountants who serve them. With the QuickBooks plugin, business owners can ask Claude to categorize transactions, reconcile accounts, manage bills, and draft reminders for overdue invoices, then review and approve changes before they're saved. The Intuit Accountant Suite plugin (beta) lets accountants manage all of their clients' books in one place and apply their firm's own standards of practice.

The existing QuickBooks connector covers reports, invoicing, and payroll lookups. The new plugin adds read and write access to your general ledger, the master record of your business transactions. This is the first time Intuit has made it possible for its customers to work directly in their general ledger through an AI partner. Actions you take with the QuickBooks in Claude plugin are recorded in QuickBooks, so everything stays in one place.

What you can do with QuickBooks in Claude

Set up your account. If you're new to QuickBooks, the plugin can walk you through creating an account in minutes. Then it helps you connect your bank accounts and cards, and bring in sales from systems like Shopify, PayPal, Stripe, and Square. Among customers new to QuickBooks who start in Claude, 62% connect a bank account in their first week.

Catch up on your books. If you've fallen a few months behind, you can ask Claude to use the QuickBooks in Claude plugin to work through your bank feed and categorize the backlog, match transactions to invoices and bills, and reconcile your accounts against your bank statements.

Teach it how your business works. If a vendor always goes in the same category, tell Claude to remember that as a rule. You approve each rule before it's used.

Get paid. You can ask who's late on an invoice and it can draft a reminder email. You can also check whether you have enough cash to cover payroll and bills.

See how your business is doing. Ask for your profit and loss or cash flow, then dig into anything that looks off. "Why did my expenses go up this month?" is a good place to start.

Manage your clients' books. With the Intuit Accountant Suite plugin, accountants can manage all of their clients in one place, using their firm's own standards. Claude can help with routine work like categorizing transactions and reconciling statements, and accountants approve changes before they're saved. The plugin is available today in beta in the U.S.

You stay in control of your books and your data

Claude does the work, and you review and approve changes before they're saved. A traceable ID links each change to the conversation behind it, so you can see what Claude proposed and what you approved. Your books stay in QuickBooks. You choose what to share with Claude and can disconnect the plugin at any time.

How businesses use QuickBooks in Claude

More than 85,000 businesses have used QuickBooks in Claude through organic discovery alone, and 80% of them are repeat users. Many are using it to manage their business finances, with customers completing more than 120,000 reconciliations, the monthly task of matching books to bank activity that depends on accuracy.

Getting started

Intuit QuickBooks in Claude is available today in the U.S. on all Claude plans. Install it from the Claude Marketplace (opens in new tab), then connect your QuickBooks account or create a new one. Some features depend on your QuickBooks plan. Our setup guide (opens in new tab) walks you through it.

Try asking:

  • "Catch me up on my books for November."
  • "Can I cover payroll this month?"
  • "Which customers owe me money?"

Transform how your organization operates with Claude

Get the developer newsletter

Product updates, how-tos, community spotlights, and more. Delivered monthly to your inbox.

Please provide your email address if you'd like to receive our monthly developer newsletter. You can unsubscribe at any time.