J.Crew brings its signature approach to styling to life with Claude

J.Crew's new Style Advisor uses Claude to offer a more personalized way to shop online, with complete looks instead of individual products.

  • Category Enterprise
  • Product Claude Code
  • Date November 12, 2026
  • Reading time 5 min
  • Share

Online, shopping usually happens one product at a time, so a customer who finds a sweater has to search again for the pants and shoes that go with it. To change that, J.Crew today launched Style Advisor, an AI stylist on JCrew.com (opens in new tab) that helps customers shop by complete outfit. J.Crew’s team built it with Claude Code (opens in new tab) using multiple Claude models, from Fable to Haiku, each matched to the work it does best. It is available now for women’s and men’s styles in the U.S.

For more than 40 years, J.Crew’s own stylists have built complete looks by balancing proportion, color, and layering and by pairing pieces in unexpected ways. Style Advisor brings that expertise online. Customers describe what they need, such as an outfit for a beach wedding or a first job interview, and it answers with complete looks drawn from J.Crew’s own photo shoots. They can keep refining from there, so shopping becomes a visual conversation.

How it's built

J.Crew’s product team used Claude Fable (opens in new tab) 5.1, Anthropic’s model for complex, open-ended work, to plan how Style Advisor should reason like a stylist, then built a working prototype with Claude Opus (opens in new tab) 5.5 in Claude Code. J.Crew’s engineers took that prototype to production. In each conversation, Claude Sonnet (opens in new tab) 5.5 acts as the stylist and decides each step of the response, while Claude Haiku (opens in new tab) 5.5 handles quick, focused tasks so Style Advisor answers quickly. Because every look comes from J.Crew’s stylists, its recommendations stay consistent with J.Crew’s styling point of view.

How customers use Style Advisor

  • Shop complete outfits. Every recommendation starts from looks J.Crew stylists created for the brand's catalog shoots, and Style Advisor shows them in photos so customers see the full outfit.
  • Build from a single piece. A customer can start with one item and get suggestions for the pieces that complete the look.
  • Dress for the occasion. Customers can say where they're going, whether that's a vacation, a holiday party, or a wedding, and get recommendations for it.
  • Get J.Crew's point of view. Style Advisor applies the same styling principles a J.Crew stylist would use in a store.

What's next

At launch, Style Advisor helps customers find new outfit ideas and shop with more confidence. Over time, J.Crew plans to make it more personal by tailoring suggestions to each customer's preferences and past purchases, and to bring it to more markets and product lines.

“As consumer expectations evolve and AI opens up new possibilities for retail, J.Crew is challenging the traditional model of online shopping, moving beyond individual product searches toward a more connected and inspiration-led experience,” said Libby Wadle, Chief Executive Officer of J.Crew Group. “For a long time, we’ve been thinking about how customers will want to shop in the future, and how we can lead that evolution rather than react to it. We see an opportunity to fundamentally rethink the shopping experience. Through our work with Anthropic, we're bringing decades of J.Crew styling, merchandising and creative expertise together to help shape what’s next for customer behavior.”

“J.Crew has one of the most recognizable points of view in fashion, and its team used Claude to bring that expertise to customers in a new way,” said Paul Smith, Chief Commercial Officer, Anthropic. “They used a frontier model to build the experience and faster, more efficient models to run it, so customers get quick answers that stay true to the brand’s styling.”

Start building with Claude Code (opens in new tab) today.

Transform how your organization operates with Claude

Get the developer newsletter

Product updates, how-tos, community spotlights, and more. Delivered monthly to your inbox.

Please provide your email address if you'd like to receive our monthly developer newsletter. By submitting, you acknowledge the Anthropic Privacy Policy(opens in new tab) and can unsubscribe at any time.