JPMorganChase expands Claude Code to more employees across the firm

  • Category Enterprise
  • Product Claude Code
  • Date November 9, 2026
  • Reading time 4 min
  • Share

JPMorganChase is rolling out Claude across the firm, to more employees beyond engineers. In the Commercial and Investment Bank, work moves into production faster, and the firm redeploys that capacity against its business priorities.

Teams are modernizing other legacy systems, and engineers are building their own agents, including pull request review and self-healing agents, and sharing what works.

Infrastructure and operations teams use Claude Code (opens in new tab) for monitoring, alerting and root cause analysis. The firm's security team uses our frontier models to find and fix vulnerabilities faster, work we first described in Project Glasswing (opens in new tab).

Reaching product teams and advisors

The people closest to the business are building with Claude too. Product teams turn requirements directly into engineering backlogs, and other teams use Claude Code for risk and controls assessments and program planning.

Knowledge work is already underway. Much of the product development lifecycle happens outside the code: research, requirements, design and planning.

In their Asset & Wealth Management business, JPMorganChase is putting the people with the deepest business insight and the boldest ideas alongside their technology and product experts into small, empowered teams. This is helping them to more easily build and deliver customized client investment solutions at scale. Claude Code is now part of their engineering workflow, and teams are moving faster while putting every change through more rigorous testing before it reaches clients.

Last month, J.P. Morgan Asset Management announced a connector that brings 55ip's ActiveTax Technology® into Claude for Financial Advisors (opens in new tab), putting tax-aware portfolio transition analysis into advisors' daily work.

Built for a regulated firm

Claude Code runs in controlled environments, including Devspace, the firm’s containerized development platform, on its own infrastructure. The intent is to prevent agents from getting direct access to employee credentials or internal systems. Access widens in stages, and new Claude models go through the firm’s own approval process before anyone there can use them.

Code ships under the same discipline. Thousands of automated tests and approval gates check every change, and an automated gate returns a hard pass or halt that the pipeline enforces, so Claude can't sign off on its own work. People stay accountable for every production change.

Over the past year, JPMorganChase’s use of Claude has grown from software engineering to cyber defense to tools for financial advisors, and what JPMorganChase asks of us is shaping what we build for other regulated institutions. Claude working inside the controls of one of the world’s largest financial institutions is what we are building toward.

Transform how your organization operates with Claude

Get the developer newsletter

Product updates, how-tos, community spotlights, and more. Delivered monthly to your inbox.

Please provide your email address if you'd like to receive our monthly developer newsletter. By submitting, you acknowledge the Anthropic Privacy Policy(opens in new tab) and can unsubscribe at any time.