KPMG's Todd Lohr on AI when your data is also your clients' data

Todd Lohr, KPMG US Vice Chair and Head of Client Technology & Innovation, on adopting frontier AI and building safeguards at the same time, and what that means for a firm that holds its clients' most sensitive data.


  • Category Perspectives
  • Product Claude Enterprise
  • Date November 23, 2026
  • Reading time 9 min
  • Share

KPMG is one of the world's largest professional services firms, with more than 276,000 employees providing audit, tax, and advisory services across 138 countries and territories. Todd Lohr, KPMG US Vice Chair and Head of Client Technology & Innovation, focuses on bringing AI to clients through products and platforms. He has worked on KPMG's AI capabilities for more than a decade.

Much of the data KPMG handles belongs to its clients, often in highly regulated industries. Lohr spoke with us about what that means for adopting frontier AI, how embedding enterprise safeguards can unlock AI capabilities and accelerate responsible deployment, and where Enterprise Frontier Safeguards will fit.

Why did KPMG decide to work with Anthropic?

We’ve followed Anthropic very closely since its founding, and its mission was intriguing from a partnership perspective because we share a lot of the same values.

At KPMG, trust is foundational. It's what clients expect from us across our core business of audit, tax, and advisory, and it's what underpins confidence in the capital markets.

What are frontier models changing about your business right now?

Ten years ago we were focused on using predictive analytics, machine learning, and bringing very bespoke applications of LLMs to our clients. The last three years have been marked by bringing general intelligence to both our clients and KPMG workforce. Now we're at another pivot point, where our strategy is to embed our industry and domain knowledge, like tax and legal, into AI platforms and products. We’re working with partners like Anthropic not only on how we help our clients disrupt their industries but also how we disrupt professional services more broadly.

Our tax business runs on Digital Gateway (opens in new tab), which we see as a market-leading platform for how we deliver services. With Claude now integrated into the platform, we’ve introduced Digital Gateway Powered by Claude (opens in new tab), bringing frontier AI directly into how we work and deliver for clients with greater intelligence, speed, and scale.

More capability means more value, but also more potential for misuse. How do you weigh the two?

I’m optimistic about what AI can bring to humanity and to businesses, from healthcare and longevity to agriculture. We’re already seeing AI create entirely new ways to serve our clients in all industries.

Healthcare is a good example. Emerging capabilities like ambient listening can generate clinician notes directly from patient conversations, and physicians tell us this type of tool could give them back hours each day. Clinicians remain firmly in the loop, and every hour they spend with patients rather than with systems is an hour that can improve care.

With that said, the same technology can create security and safety challenges. There are going to be people who use it for nefarious reasons. It’s critically important that as an industry we understand that, take an honest look at how it’s being used, and create a responsible, safe, and secure framework for how we deploy these technologies.

That’s why our Trusted AI framework (opens in new tab) is foundational to how we innovate at KPMG. As a professional services firm, we take seriously our responsibility to help organizations realize the value of AI safely and securely while preparing for what’s next. That includes rigorous testing, ongoing monitoring, human oversight, and independent assurance to help ensure AI systems remain transparent, reliable, and aligned to their intended purpose.

Additionally, we're using Claude Mythos to identify system vulnerabilities, and cyber AI more broadly to defend against them. This is an area where we’re investing heavily alongside partners like Anthropic.

KPMG had an early look at Enterprise Frontier Safeguards (opens in new tab). What was your reaction?

It was positive to see how much thought and intention Anthropic put into the safeguards and working with partners on the program. Specifically, what stood out was data retention: how we will be able to keep the data within our organization and still have access to frontier models.

That's critically important for a firm like KPMG because we are the trustee of our clients' data in some of the most sensitive, regulated environments. We want our clients and firm to have the benefit of the powerful combination of that data and AI, but we need to do it at all times in view of how our clients want us to use their data, and what we can use it for.

What will Enterprise Frontier Safeguards let you do that you couldn't before?

Enterprise Frontier Safeguards will allow us to move faster, with confidence, in how we're able to use AI and where we can use it. One of the key tenets of the safeguards architecture will be the ability for us to retain data in cloud infrastructure we control.

Where we have regulated or highly sensitive data, having these safeguards built-in will allow us to confidently accelerate our AI deployment across those highly regulated and sensitive client engagements.

How will the automated misuse review in Enterprise Frontier Safeguards fit with KPMG's own Trusted AI program and risk processes?

As AI capabilities become more powerful and autonomous, organizations need the ability to identify potential misuse, emerging risks, and unintended outcomes at a scale that manual processes simply can't support. Automated misuse review helps provide that additional layer of oversight by continuously evaluating how AI systems are being used and flagging signs of serious misuse for our team to review.

We see automated misuse review as a natural extension of our Trusted AI approach and an enhancement to our existing risk management processes. Combining automated monitoring, KPMG human oversight, governance controls, and independent assurance creates a stronger and more resilient framework than any one approach alone.

What do you expect from AI vendors when it comes to safeguards?

Trust is paramount to our brand. It's literally our business model. We’re not going to make a trade-off between AI capability and trust. We expect both.

The more capable AI models become, the more important those safeguards become, and strong guardrails are what give organizations the confidence to put powerful AI to work at scale. We have an expectation with all of our vendors that safety, security, the safeguards around the use of AI, and alignment to our Trusted AI beliefs and programs are central to how we work together.

We have to strongly prioritize safeguards in every aspect of our business, and certainly in our use of AI.

What would you tell other leaders weighing frontier models right now?

You need to use these models. I can't think of a business or an industry that is not going to have some level of disruption from AI. "Wait and see" is not likely a sustainable answer for most organizations.

So, you have to adopt and secure at the same time. Think through the safety and security aspects, define the guardrails, and put them in place so you can move faster through the enterprise. Most organizations aren't going to have the luxury of not deploying these models. But they're going to have to do it in a way that's aligned to their business strategy and goals and done in a safe and secure manner.

What are you building with Claude next?

We've already started to put Claude to work to build AI-native ways of working in our business, specifically in tax and private equity. We've also built frontier AI cybersecurity services, and we’re using Claude Mythos to look at vulnerabilities across the enterprise, and then using AI to quickly patch and secure the enterprise against them.

What you're going to see in the next several months is an acceleration effect. As AI enables organizations to identify vulnerabilities and risks faster, AI will also become increasingly important to responding at that same speed.

Learn more about Anthropic’s Enterprise Frontier Safeguards (EFS) (opens in new tab), now in public beta. EFS provides state-of-the-art detection of sophisticated misuse, while remaining compatible with zero data retention (ZDR): neither Anthropic nor any cloud providers retain enterprises’ data.

Transform how your organization operates with Claude

Get the developer newsletter

Product updates, how-tos, community spotlights, and more. Delivered monthly to your inbox.

Please provide your email address if you'd like to receive our monthly developer newsletter. You can unsubscribe at any time.