Linked billing on the Claude Platform

  • Product Claude Platform
  • Date November 17, 2026
  • Reading time 4 min
  • Share

Today we're introducing linked billing on the Claude Platform in beta. Third-party platforms, such as coding agents and workflow automation tools, can let their end customers pay for Claude API usage without sharing an API key. End customers keep their existing Anthropic billing and set their own spend limits, and platforms get a simpler, more secure way to offer Claude.

A more secure alternative to sharing API keys

Paying for Claude API usage on a third-party platform usually means sharing an API key, which works like a password: anyone who has the key can make requests billed to the customer, so the platform has to keep it safe.

With linked billing, customers link their Claude Platform organization instead, and usage is billed directly to it. No API key changes hands, so platforms have no customer keys to store, encrypt or rotate, and customers’ API keys never leave their organization.

Platforms can see usage for each linked customer. Customers approve each linked platform, set a spend limit, and can unlink at any time.

Linked billing on the Claude Platform
Linked billing on the Claude Platform

Platforms can offer Claude to customers without building the billing

Linked billing gives platforms a new way to offer Claude to their customers. Platforms send requests, and Anthropic bills the end customers directly. With linked billing, platforms can:

  • Launch faster. Anthropic hosts the approval flow and the billing, so there’s no metering or invoicing to build.
  • Understand usage by customer. Get each linked customer’s request count, token usage and models used in Console, or programmatically with the Usage and Cost Analytics API (beta).
  • Choose who pays. Decide on each request whether the platform or the end customer pays, so platforms can pass Claude API costs to customers or cover some features themselves by product or instance.

Customers get more visibility and control

Customers can easily link to platforms using Anthropic’s hosted flow. They can then draw down from their existing Anthropic commitment, or pay as they go. With linked billing, customers can also:

  • Link once for the whole organization. A Console user with an Owner, Admin, or Billing role approves the link, so it works the same for individual developers and large teams.
  • Set limits for each platform. Customers can set a monthly spend limit for each platform, or a default that applies to each one.
  • See where API spend goes. Console shows spend for each linked platform.
  • Unlink at any time. Customers can unlink directly from Console.

Requests run in the platform’s organization, so settings in the customer’s organization, such as IP allowlists, encryption keys, and data retention, don’t apply.

Platforms that support linked billing today include Asana, ClickHouse, Factory, Gumloop, Harness, Higgsfield AI, Kilo Code, Linear, Major, Mintlify, Omni, OpenArt, Niteshift, Railway, Ramp, Runlayer, Tessera, Tines, and Warp.

Getting started

Linked billing is available today in beta on the Claude Platform. Third-party platforms can add support by creating an app in Console and following the steps in the docs. Claude Platform customers can link their organization from any supported platform, and find platforms that offer linked billing on Claude Marketplace.

Transform how your organization operates with Claude

Get the developer newsletter

Product updates, how-tos, community spotlights, and more. Delivered monthly to your inbox.

Please provide your email address if you'd like to receive our monthly developer newsletter. By submitting, you acknowledge the Anthropic Privacy Policy(opens in new tab) and can unsubscribe at any time.