Make your own phone widgets with Claude

You can now ask Claude to build custom widgets for your iPhone, iPad, or Android Home Screen. Widgets are available in beta on Pro, Max, and Ultra plans. Update the Claude app to get started.

  • Product Claude apps
  • Date December 14, 2026
  • Reading time 4 min
  • Share

You can now build personal widgets for the things you want to check quickly on your phone, like notes for your next meeting or tasks left before a launch. Tell Claude what you want to see and how it should look. Claude can pull in details from an app you connect, and if you want to change something, just ask. When you’re happy with your widget, add it to your Home Screen alongside the apps you already use.

Widgets made with Claude

Here are a few examples and the prompts we used. You can start with the same prompts, though your widgets may look different.

Meeting prep. See what you need to know before your next meeting, with a button to join.

Make me a Home Screen widget with my next meeting, what I need to know for it, and a button to join.
Next meeting widget showing Budget review in 24:56, with a Join button, two notes and the location Cedar + video.

Launch countdown. Count down to your team’s next launch and see what’s left to do.

Make me a Home Screen widget that counts down to our January 14 launch and lists what’s left: QA, the pricing page, and the press kit.
Launch countdown widget showing 31 days left and three remaining tasks

Store orders. On Android, you can scroll through your store’s orders and ask Claude questions about them.

Make me a Home Screen widget with the orders in my store’s spreadsheet where I can ask questions about them.
Store orders widget on Android: the list scrolls, then a typed “What sold best today” gets an answer in the widget.

Pickleball scoreboard. Keep track of your wins and losses on a retro scoreboard.

Make me a Home Screen widget with a retro scoreboard to track my pickleball wins and losses.
Pickleball scoreboard widget showing 4 wins and 2 losses

How widgets work

Some widgets need access to your apps or other information, so Claude usually asks for your permission first. Each widget can use one app you’ve connected to Claude, or websites you approve. Widgets can also use Claude, for example to pull out what you need to know for a meeting.

Widgets continue to update when the Claude app is closed, usually refreshing every 15 to 60 minutes. If you don’t open the app for seven days, updates from Claude and your connected app will pause until you open it again. Creating widgets counts toward your plan’s usage limits, and so do the widgets’ requests to Claude, even when the app is closed. Past your limit, they use your usage credits if you’ve turned them on.

On Android, you can also scroll through lists, type directly into a widget, and match it to your wallpaper.

Widgets are in beta, so Claude may not get one right on the first try. You can’t share widgets yet, and most health and finance connectors aren’t supported.

Getting started

Update the Claude app, then ask Claude to make a Home Screen widget. Widgets require iOS 26.4 or later, or Android 12 or later. For more information, see our Help Center articles for iOS (opens in new tab) and Android (opens in new tab).

To add one on iPhone, touch and hold your Home Screen, then tap Edit > Add Widget > Claude. Swipe to Widgets and tap Add Widget. Then tap Choose and pick yours.

Transform how your organization operates with Claude

Get the developer newsletter

Product updates, how-tos, community spotlights, and more. Delivered monthly to your inbox.

Please provide your email address if you'd like to receive our monthly developer newsletter. By submitting, you acknowledge the Anthropic Privacy Policy(opens in new tab) and can unsubscribe at any time.