Making Claude a better electrical engineer

How collaboration with domain experts, like custom circuit board manufacturers, helps us train Claude to handle specialized tasks more effectively.

  • ProductClaude Enterprise
  • DateDecember 12, 2025
  • Reading time6 min
  • Share

Diode Computers designs and manufactures custom circuit boards with AI. Diode’s toolchain turns circuit board design into a software problem; much like how software engineers can be more efficient with tools like Claude Code, Diode is applying the same techniques to help electrical engineers design boards that are ready to fab in hours.

Diode develops and maintains the Zener language, a domain-specific language built on top of Starlark for describing printed circuit board (PCB) schematics, and pcb, which uses the Zener language to provide automations on top of KiCad.

An important task for electrical engineers is building reference designs: when a designer wants to use a certain chip, they rely on hundreds of pages of documentation to understand what components the chip needs to be operational. A typical chip might require up to a dozen ancillary parts—resistors, capacitors, inductors, and the like—and well-structured information can be sparse for how to wire them up.

Electrical engineers already use Claude Code to auto-generate reference designs in Zener from unstructured documentation before they are reviewed. But given the novelty of the environment, which includes domain specific tooling and requires deep subject matter expertise, there is room for improvement on Claude’s agentic performance at generating reference designs, and Claude’s general understanding of this specific electrical engineering task. In the task of auto-generating reference designs, common failure modes when attempting the task include:

  • Missing nuances from the datasheet about how circuits should be configured
  • Misinterpreting reference schematic images
  • Misunderstanding or misusing Zener

When we uncover gaps in Claude’s capabilities on domain specific tasks requiring deep subject matter expertise, we can partner with experts in the field to teach Claude to improve on these tasks. This knowledge is encoded in the Claude models that are released publicly, so that all users of Claude models benefit, be it in Claude Code, claude.ai, or their own Claude powered systems and applications.

Close-up of an engineer working with a printed circuit board designed with Claude’s help. Attribution: Diode Computers.

Scoping the problem

We partnered on a joint initiative with Diode to understand and improve Claude’s ability to auto-generate reference designs. In this agentic task, Claude is asked to take the documentation for a chip as input, and produce a full reference design for it in Zener. To do this correctly, Claude must read through many pages of documentation, understand dense technical writing and figures, and write a full configurable schematic that fully expresses all of the configurations and operating modes of the chip. In this agentic setup, Claude is given tools to read and write files and execute bash commands, and it has access to the Zener compiler, the documentation of the language, and a few examples, but nothing else.

Determining when a reference design is correct also isn’t trivial. Documentation is often underspecified about what exact components and parameters are required for operation. To solve this, each reference design is graded using a custom testbench: instead of absolute assertions about the presence of individual components (e.g. “a 20uF capacitor between power and ground”), the testbench encodes higher-level requirements (e.g. “at least 22uF of capacitance between power and ground”). This ensures the signal the model gets is accurate but not overly restrictive.

Given this well defined task, and clear criteria for judging the success and failure of this task, we worked with Diode to introduce improvements into the training of Sonnet 4.5 and subsequent Claude models to better auto-generate reference designs for circuit boards.

Benchmarking the outcome

To benchmark Claude’s performance on this task, we used a test set of generated reference designs in a blind head-to-head evaluation using Claude Opus 4.1, Claude Sonnet 4, and Claude Sonnet 4.5. We found that Claude Sonnet 4.5’s reference designs were preferred by Diode’s electrical engineers 8 out of 10 times. Compared to other models, Claude Sonnet 4.5 was more likely to pick up on small nuances in the documentation material and was better at following the conventions and semantics of their toolchain.

In blind head-to-head evaluations, Diode's electrical engineers preferred Sonnet 4.5's reference designs over those from Opus 4 (60% vs 40%) and Sonnet 4 (82% vs 18%).

Future Directions

The partnership with Diode can be replicated with any company in any domain or industry where Claude is deployed in an agentic manner on tasks with clear success and failure criteria. Anthropic is constantly improving Claude to make it the best virtual collaborator across the broadest set of domains and industries. Tasks and workflows that require deep subject matter expertise and require domain specific processes, tools and workflows are great candidates for closer collaboration with Anthropic.

If you are interested in partnering with Anthropic to improve future versions of Claude, please fill out this form and we’ll be in touch.

Acknowledgements

This article was written in collaboration between Davide Asnaghi and Lenny Khazan of Diode Computers, and Connor Jennings, David Hershey and Nicholas Marwell of Anthropic.

Transform how your organization operates with Claude

Get the developer newsletter

Product updates, how-tos, community spotlights, and more. Delivered monthly to your inbox.

Please provide your email address if you'd like to receive our monthly developer newsletter. You can unsubscribe at any time.