Maximizing the value of your Claude Code sessions

How to run efficient sessions that get the most value from every token.

  • ProductClaude Code
  • AuthorLydia Hallie
  • DateAugust 14, 2026
  • Reading time4 min
  • Share

TL;DR

  • Run /clear between tasks. This prevents prior irrelevant context from being sent back to the model, which can reduce token usage.
  • Set your model and effort level before you start. Changing either one mid-conversation can bust your prompt cache, which can increase token cost.
  • @-mention files instead of naming them. The file gets attached to your message directly, which saves a Read call, or a search if Claude has to go find it.
  • Add quiet flags to noisy commands, or run them in a subagent. Command output is added to the conversation just like a file, and stays there for the rest of the session.
  • Run /context once in a fresh session. It shows what's loaded (CLAUDE.md, MCP tool definitions), so you can cut out anything unnecessary.
  • /compact before you take a break from your keyboard. The prompt cache expires after an hour, and summarizing a conversation is much cheaper while it's still cached.

Maximizing value

Until pretty recently, the tools you wrote code with were a flat fee (or free). Your editor cost the same whether you fixed one test or fifty that afternoon, so an individual task didn't really have a price of its own.

With agentic coding tools like Claude Code, it does. The same completed task can also cost different amounts depending on how you use it.

In one session, Claude reads the test and the file it covers, makes the edit, and is done in a handful of turns. In another, it greps around the repo first, reads a dozen files on its way to the same two, and every one of those turns also drags along everything else that's been read into the conversation since this morning.

It's the same fix, but you spent a different number of tokens on it, and the whole time the model was also having to think about ten files it didn't need.

Being efficient with tokens doesn't mean using fewer of them overall. It means making sure the ones you do use go towards the thing you actually asked for.

So let's look at what decides the price of a token, then what decides how many of them a session sends, and along the way, what that means for how you run a session.

What decides the price of a token

You're billed per token, but what you're actually paying for is inference: the time it takes a GPU (or a TPU, or whatever the model happens to be running on) to run the model over your tokens.

Three things decide how much of that time a token takes: which model you're running, whether it's an input token (going in) or an output token (coming out), and whether it was cached.

Model

A bigger model does more work on both input and output tokens. Which model is worth it for which kind of work is a topic on its own, and we covered it in Choosing a Claude model and effort level in Claude Code.

For this post, all you need to know is that everything else we're about to cover gets multiplied by the model's price: use a larger model when the problem is genuinely hard or ambiguous, and a smaller one when the work is routine.

Curves are for illustration purposes only. They do not represent real benchmark data.

Input and output tokens

A request goes through the GPU in two phases, and they cost different amounts.

First, during prefill, the model reads your request and context: the system prompt, your CLAUDE.md, your message, and everything that's been added to the conversation since (the files Claude has read and the output of the commands it ran). Those are your input tokens.

Then, during decode, it writes output tokens: its thinking, the tool calls it makes, and the text you see. This happens one token at a time; a 200-token response is 200 runs of the model, one after the other. Per token, decode keeps the GPU busy for a lot longer, which is why output is priced at roughly 5x input.

A lot of the output tokens in a session are thinking tokens, and how much thinking the model does per turn is what the effort level controls. Like the model, the level you pick with /effort sticks around as your default for the next session too.

“Tip: run /model and /effort once in a fresh session to see what you're actually on. Both remember whatever you picked last time, and you want that decision to be deliberate.”
“Tip: if you already know a session is going to be grunt work, MAX_THINKING_TOKENS=0 claude turns thinking off for that one session (except on Fable 5), which is the step below /effort low.”

Prompt caching

If a request starts with exactly the same tokens as a request the server just saw, the state for that shared beginning comes out the same, so the server can keep it around from last time and only prefill whatever comes after it. This is called prompt caching.

Reading from the cache costs 0.1x the input price, because the server loads the state instead of computing it. Writing tokens into the cache costs a bit more than normal input, up to 2x, since the server also has to hold on to the state afterwards. But the write happens once per token, and the 0.1x reads happen on every turn after it.

Claude Code manages the prompt cache on every request, there's nothing to turn on. However you can break it, so it's important to know how to avoid these cost spikes.

Say we type "fix the failing test in utils.test.ts". Here's what Claude Code sends for it:

  1. Claude Code assembles the first request out of the system prompt (tool definitions included), your CLAUDE.md, and your message, and sends it off (input tokens). Nothing is in the cache yet, so all of it gets prefilled and written into the cache.
  2. The model can't fix a test it hasn't seen, so it thinks for a moment and responds with a Read call for utils.test.ts (output tokens). Claude Code reads the file, appends it to the conversation, and sends the whole thing again (input tokens). This time everything from request 1 is read back out of the cache at a tenth of the price, and the only thing prefilled at full price is what's new: the Read call and the file.
  3. Now the model wants the file under test (output). Another Read, another append, and everything goes out again: requests 1 and 2 from the cache, the second file at full price (input).
  4. The model responds with an Edit (output). Claude Code applies it, appends the result, and sends everything again. Same story: the Edit and its result are new, everything in front of them is a cache read (input).
  5. The model runs npm test (output). Claude Code appends the test output and sends everything again, with the test output as the only new part (input).
  6. The tests pass, and the model responds with a short summary (output). No tool call means nothing to append and no request 6, so we're done.

That's five requests for one small fix, and every one of them contained the entire conversation up to that point. A typical turn is lopsided: tens of thousands of tokens going in, a few hundred coming out. But only what's new in that turn gets prefilled at full price.

That's the whole per-turn bill: cache reads on the history, full input price on whatever's new, and the output price on the response.

“This applies on a subscription too. You don't see these prices directly, but the same requests are what draw down your limits.”

The cache has to match from the very start of the request forward, and requests always go out in the same order: tool definitions, then the system prompt, then the conversation (with CLAUDE.md at the front of it).

If anything in that prefix changes, everything behind it gets prefilled again. A tool result appended to the end of the conversation is the ideal case, since nothing is behind it. What throws the cache away is anything that changes the request further towards the front, or changes what the cache is keyed on:

  • /model: every model has its own cache, so on the next turn the entire conversation gets prefilled again at full price. (This includes opusplan, which switches models every time you go in or out of plan mode.)
  • /effort: the effort level is part of what the cache is keyed on too, so it's the same story. It's why both /model and /effort ask you to confirm when you switch in the middle of a conversation.
  • Fast mode: also part of the key, and the re-prefill happens at fast mode prices, so if you're going to turn it on, turn it on at the start. (Turning it off again is free, cache-wise.)
  • /compact: the conversation gets replaced with a shorter one, so nothing in it matches anymore (the system prompt in front of it survives). Writing the summary itself is cheap as long as the old conversation is still in the cache, so it's a lot cheaper before a long break than after one.
  • Time: every turn resets the clock, but the cache expires after an hour on a subscription or five minutes on an API key (ENABLE_PROMPT_CACHING_1H=1 makes it an hour). Come back later than that, and the next turn prefills the whole conversation again. Resuming an old session almost always does too: the cache is usually gone by then, and the system prompt gets rebuilt at launch anyway.

None of this means you should never switch models or effort. It means there are cheap moments to do it, the start of a session or right after a /clear, and expensive ones, the middle of a long conversation.

“Tip: if the last few turns went somewhere you don't want to keep, /rewind to just before them instead of running /compact. Rewinding only cuts those turns off the end, so everything before them is still cached and it costs nothing. Compacting rewrites the whole conversation, so it always costs something.”

What decides how many tokens a session sends

The main thing to know here is that nothing gets sent just once. Everything that ends up in the conversation, a file Claude read or the output of a command it ran, gets sent again on every turn after it, for the rest of the session.

It's cached, so each of those re-sends is cheap, but cheap isn't nothing, and it's taking up room in the context the model has to think around on every turn too.

That's really the whole cost model of a session: how many tokens end up in the context, how many turns they stay there, and how many contexts you're running at the same time.

What ends up in the context

Part of what's in the context is there before you type anything: the tool definitions, the system prompt, CLAUDE.md, and whatever else gets loaded at startup.

“Tip: run /context in a fresh session to see what's in there before you've typed anything. Keep CLAUDE.md to specific instructions and move workflow-specific ones into skills, which only get loaded when they're used. If there's an MCP server you don't need in this session, turn it off with /mcp.”

Nearly everything else that gets added during the session is tool results: the files Claude reads, and the output of the commands it runs.

How much Claude reads mostly comes down to how much it has to figure out on its own. If you say "the tests are failing", it first has to find out which tests: a grep or two, a few files opened to see which one is relevant, and all of those results stay in the context long after they've stopped being useful.

"Fix the failing test in utils.test.ts" skips the searching and costs one Read call for the file, and "Fix the failing test in @utils.test.ts" doesn't cost the Read call either.

“Tip: when you're referring to a file, @-mention it instead of typing the path. Claude Code attaches the file to your message before anything gets sent, so it's in the very first request and there's no Read call for it. The file itself takes up the same room in the context either way, so you only need to mention it once per conversation: it stays there, and @-mentioning it again on a later turn generally attaches a second copy.”

The other thing that fills up the context is the output of the commands Claude runs. Every time it runs your tests, a build, or a git log, whatever that prints gets appended to the conversation just like a file it read, and stays there for the same number of turns.

Really big outputs are actually fine: after 30,000 characters Claude Code writes the output to a file and only puts a short preview and the path in the conversation (BASH_MAX_OUTPUT_LENGTH if you want to change it).

The problem is everything under that. A test runner that prints 400 passing tests one line at a time comes in under the limit, and those 400 lines are now part of every remaining turn.

Claude will often take care of this for you with flags and tail, and if you'd rather not leave it up to Claude, there's a small hook in the docs that rewrites noisy commands before they run so only the lines that matter come back.

“Tip: put the two or three commands you run all day in CLAUDE.md, quiet flags included, the way you'd type them yourself ("run a single test file with npx vitest run <file> --reporter=dot"). It's a small addition, but it saves a turn and a few hundred lines of output in every session after it.”

How many turns it stays there

One long session costs more than the same work spread over a few short ones, and by more than you'd think, because turn 40 is also re-reading the 39 turns before it. You want the context in your session to be short and relevant, so don't carry one task's context into the next: /clear when you start something new, and /compact when the earlier part of the same task is done.

“Tip: /rename before you /clear if you'll want the session back later. When you /compact, tell it what to keep, or put a "Compact instructions" section in CLAUDE.md if it's always the same thing. And if you're on a 1M model and would rather have the auto-compact safety net where it used to be, /autocompact 200k puts it back (needs Claude Code v2.1.221+).”

Keep an eye on turns that happen when you're not typing, too. A /loop fires as a full turn in the session you set it up in, carrying that whole conversation with it every time, and if it's been more than an hour since the last turn, it's a cache miss on top. Start a fresh session in another terminal and run the loop from there.

Subagents

The other way to keep something out of your context is to have it happen in a different one, which is what subagents are for. A subagent gets its own context window, with its own system prompt, the tools, and your CLAUDE.md, but not your conversation. It runs its own turns, and the only thing that comes back to the main session is its answer. Everything else is thrown away once it's done.

The downside of not having your conversation is that a subagent sometimes has to re-read things the main session already had, and it's paying for its own turns while it does. For a small job it's just overhead.

It pays off when a job produces a lot of output you don't need to keep, like going through a log. Claude will often reach for one on its own for that kind of thing, and you can ask for one directly when it doesn't ("go through this log in a subagent"). Just keep in mind that the main session only gets back what the subagent chose to report.

“Tip: if there's a noisy job you hand off over and over, give it a subagent definition of its own with model: haiku (or sonnet). Otherwise it runs on whatever your main session is running on.”

Where to look first

Of everything above, four things are worth keeping an eye on, roughly in order of how much they cost:

Transform how your organization operates with Claude

Get the developer newsletter

Product updates, how-tos, community spotlights, and more. Delivered monthly to your inbox.

Please provide your email address if you'd like to receive our monthly developer newsletter. You can unsubscribe at any time.