Meet the winners of the Built with Opus 4.7 Claude Code hackathon

From medical training and electronics repair to coding education and factory maintenance, see the projects built by the winners of our latest virtual hackathon.

  • ProductClaude Code
  • DateJune 15, 2026
  • Reading time18 min
  • Share

Last week, we hosted Claude Build Day, our latest hackathon where builders got together in San Francisco to put their ideas to work using Claude Opus 4.8.

While we wait to see what they built, we chatted with the winners of our Built with Opus 4.7 hackathon about their projects. They tackled medical training, electronics repair, computer science education, interactive play, home repair, and factory maintenance.

Congratulations to the winners and to everyone who participated! We hope their ideas will inspire you.

First place: Medkit, Bedirhan Keskin

Bedirhan Keskin, an Istanbul-based physician-turned-software engineer, used Claude Managed Agents to build Medkit: a learning tool for medical residents or junior doctors, simulating real-life patient encounters in a gamified medical clinic.

"When you're alone in an emergency department with 50 patients waiting and you realize there are cases you never practiced in medical school, you end up practicing them on real patients in real time," says Bedirhan.

With Medkit, medical students practice diagnosing and treating simulated patients, using the tool to take medical history, order labs, read imaging, diagnose, and prescribe treatment. At the end, an agentic grader assesses the full encounter against the same published clinical guidelines that a board examiner would use.

Bedirhan built Medkit across four separate Claude Code sessions (voice engine, content generation, 3D game layer, and a core app), keeping each context clean and progressing on all at once. He followed a “talk, don’t type” approach, working almost entirely by voice.

Medkit is already gaining traction, with three medical faculties and a pharma company, all based in Istanbul, set to start running pilots in the coming weeks.

Advice to other builders: Work with Claude as a thought partner, not just a coding agent.

Bedirhan’s first instinct was to self-host the voice engine, but Claude suggested using a cloud provider to move faster. “What I value most about Claude is it’s not just a code generator, but a thought partner helping me see options I'd otherwise miss,” he says.

Medkit on Github

Second place: Wrench Board, Alexis Chapellier

Alexis Chapellier from Reignier-Ésery, France, spent years fixing electronics before creating RepairMind, an AI-powered management platform for repair shops. His Opus 4.7 hackathon project, Wrench Board, helps independent technicians figure out complex repairs. Users drop in a schematic and a boardview and describe the symptoms, and the agent creates a unified electrical graph, reasons over it, points to the exact pad to probe, reads measurements, and updates its hypotheses until it diagnoses the issue.

Alexis prototyped Wrench Board in Claude Design, separating the app’s responsibilities (design, schematic ingestion, boardview, diagnostic agent) and producing first a spec and then a plan for each one. He executed in Claude Code’s multi-agent mode, benchmarking at every step by running five or six agents in parallel during debugging, with one dedicated agent per domain.

Alexis’s big bet was on Opus 4.7’s new ability to understand visual schematics; he says he knew it was working when he asked the model to trace a power path on a motherboard.

“I watched Wrench Board’s boardview light up step by step, arrows appearing, components getting pointed at, names surfacing. At that moment, I understood the idea was holding up," he says.

Wrench Board’s next phase is to build a community of electronics repairers interested in trying the app and experts able to enrich the tool with their field experience. His Claude credits will go toward RepairMind, those first users, and all the infrastructure currently in flight.

“This hackathon is proof that a self-taught person coming out of a repair shop can ship an ambitious system in five days,” says Alexis, who was applying for “survival jobs” when he entered. “Claude Code amplifies whoever has an idea and the endurance to execute on it, regardless of their starting point.”

Advice to other builders: Go deep in the brainstorm and push back on the model.

Alexis uses Superpowers, a skills framework integrated into Claude that structures the brainstorm-then-plan steps, sometimes running brainstorms in parallel to make progress on different fronts. He starts in Claude Design, then hands off to Claude Code using the built-in button that shares the project directly, and pushes the model when it tells him no.

“During the hackathon, Claude told me several times that this or that wouldn't fit in the time available. In reality, I had plenty of time,” he says. “You have to know how to tell it, I'm going to try anyway."

Wrench Board on GitHub

Third place: Maieutic, Paula Vásquez-Henríquez

Paula Vásquez-Henríquez, who teaches computer science at Universidad del Desarrollo in Concepción, Chile, says over the past two years she is seeing more students pass tests without understanding their own code.

"Students now use AI to manufacture code, but they have no idea what the code does," she says. “They never learn to state a problem precisely, to draft a plan before coding, or to read their own code critically and notice where it drifted from what they intended. The autocomplete delivers working code before they've even finished forming the question, so the metacognitive loop, the thinking-about-your-thinking that actually creates a programmer, never closes. They graduate able to generate code but not reason about it.”

Paula, who is currently working on a PhD in Artificial Intelligence researching student–AI interaction patterns, entered the hackathon to solve this problem from both student and instructor perspectives.

Maieutic is an IDE designed to make students slow down at key moments. Students must describe in plain language what their program should do before writing any code; Claude asks targeted clarifying questions and keeps the editor locked until the spec is detailed enough that a competent programmer could implement it without guessing.

Students can then start writing Python but autocomplete is off; a chat panel answers reference questions directly but responds to reasoning questions with counter-questions rather than fixes, refusing to do the student's thinking for them.

The Intent-Diff Review, the core of the tool, has Claude compare the spec against the final code, classify each divergence as drift, revision, or bug, and then surface a neutral, non-accusatory question prompting the student to explain the issue themselves.

For instructors, a live dashboard shows one row per student with a one-sentence cognitive summary (e.g., "written the spec three times, still hasn't considered empty input"). Teachers can click on individual students to monitor their specific interactions with Claude, which also analyzes the full cohort to identify and surface any shared misunderstandings across the whole class so instructors can close that gap.

Since the hackathon ended, researchers at the University of Houston have reached out about co-authoring a paper, and Paula is putting her prize credits toward developing the tool further. She says hackathon week showed her that the gap between understanding a problem and shipping a tool for it has collapsed.

“I’m an educator in Concepción, Chile, not Silicon Valley,” she says. “I shipped a working full-stack product in a week because the tools let me stay in the role I'm genuinely expert in while they handle the rest. The people closest to real problems can now build for them directly.”

Advice to other builders: Think before you build.

This project was Paula dogfooding her own philosophy: specify before you build. “Maieutic exists because students jump straight to code, and the only way I built it well was by refusing to do exactly that myself,” she says. She dedicated two days to pure thought work, creating the design spec and the technical spec before writing a single line of code.

“Those two days of spec felt slow at the time, there's real pressure in a hackathon to start shipping immediately, but they were what let the rest of the week move fast,” she says.

Most Creative Use of Opus 4.7: Virtual Puppet Theater, Rene Hangstrup Møller

Intrigued with Opus 4.7’s spatial reasoning capabilities, full stack developer Rene Hangstrup Møller built Virtual Puppet Theater, a browser-based app that turns webcam video and voice into a dynamic interactive puppet show. A real-time animated puppet mirrors a user’s movements while a second AI-driven companion puppet banters with the user; spoken prompts can transform the scenery and spawn 3D props on the fly.

Rene used Claude across the full pipeline: concept discussion, planning, and code writing, while he handled direction, architecture, review, and decision-making. The app is based on Bun, Vite, and TypeScript, using MediaPipe hand tracking (running in WASM) and Three.js to render the puppet stage in 3D at 60 fps. A small WebSocket server connects to Claude Opus 4.7 via the Anthropic SDK to drive the AI puppet's dialogue and generate 3D props on the fly, while voice is handled by the Web Speech API for input and ElevenLabs for output (with browser speech synthesis as a fallback). Opus's spatial reasoning capabilities, refined through a screenshot-based feedback loop, handle the visual output.

There's no objective in Virtual Puppet Theater beyond open-ended play and Rene says she has no product plans for his winning project. For him, it was about learning and fun. "I tested it with my youngest son and he had a blast,” Rene says. “Seeing him interact with the puppet, describe scenes, and giggle at the responses was really the only user validation I needed.”

Virtual Puppet Theater’s source code is available on GitHub under MIT licensing, he adds, “if anyone wants to take it further.”

Advice to other builders: If you’re participating in a hackathon, plan time to create the demo video.

‍"It takes way longer than you think to produce a 3-minute video,” Rene says, noting that he went up against the hackathon deadline using Claude and Hyperframes to create and edit his Virtual Puppet Theater video. “Many people in the hackathon Discord warned about this, and they were right. Next time, I'd reserve that entire last day just for producing the demo."

Virtual Puppet Theater on Github

"Keep Thinking" Prize: MaestrIA, Benjamin Torralbo

Benjamin Torralbo grew up apprenticing alongside his father, Juan Rodrigo Torralbo, a certified Maestro Mayor carpenter in Chiloé, Chile. “My father has 30 years of craft, has restored UNESCO-listed churches, but is still invisible to the Chilean system, like hundreds of thousands of other tradespeople,” Benjamin says. “Meanwhile, people needing home repairs don't know what is wrong, what it costs, who to call, and whether they're being charged fairly.”

His MaestrIA hackathon project solves both sides as a web app that gives ordinary people master-level home repair diagnostics while giving skilled tradespeople a way to demonstrate expertise.

With MaestrIA, users photograph their problem, describe it in voice or text, and share their location. Claude streams its reasoning in real time with animated bounding boxes over the photos, then delivers structured diagnoses: what's broken, material, severity 1–5, project budget and time estimate. The agent then renders a map of nearby maestros filtered by trade while a second agent drafts a WhatsApp message to send.

MaestrIA’s technical heart is a JSON file, injected into every diagnosis, that contains 17 diagnostic rules, 7 native Chilote woods, 16 terms of local trade dialect, 19 benchmark prices, and 9 common mistakes of the craft all distilled from hours of interviews Benjamin did with his father. Without touching the system prompt, that single file lifted his eval seven points (74% to 81% against a human master's judgment) and is how MaestrIA can diagnose "rising damp on alerce wood siding" instead of generic "wood damage."

With no prior programming experience, Benjamin says his role was site foreman overseeing Claude’s technical execution. “Before writing any feature, I asked Claude Code to design the specs, the staged action plan, and the security model: input sanitization against prompt injection, rate limiting, origin validation, and Zod schemas as the single source of truth,” he says. “Then I reviewed each feature diff by diff.”

Benjamin wants MaestrIA to grow into new builds, hardware-store integration, formal budgets, contracts, reviews, and a certification system. Eventually, each trade will have its own Maestro Mayor encoded inside, including carpenters, architects, plumbers, electricians, and masons.

His prize credits go toward developing the app, digitizing his father's company as a live pilot, and his own technical growth. “Claude Code lets a 20-year-old from Chiloé with no programming experience build software that his own dad can use and that can help 280,000 more maestros like him in Chile,” he says. “And it opens the door for millions of people who've always had valuable ideas but no way to bring them to life."

Advice to other builders: Eval first, features later.

“The single most important thing I did was build an auditable 9-dimension eval against 12 real cases with ground truth recorded by my dad,” Benjamin says. “That eval, not my intuition, told me what was working and what wasn't. If I did another hackathon, the eval would be the first commit.”

Best Use of Claude Managed Agents: ARIA, Idriss Benguezzou & Adam Hnaien

Most factories have that one veteran technician who can tell when a machine is about to break, just by the sound it makes. The Best Use of Claude Managed Agents prize-winning project, ARIA (Adaptive Runtime Intelligence), turns an experienced maintenance engineer’s instincts into an affordable, fast-to-set-up AI system that continuously watches factory machines and generates custom diagnostics and repair plans the moment trouble appears.

With ARIA, a maintenance engineer uploads a manufacturer's PDF, answers four plain-language calibration questions, and within 15 minutes the plant is profiled. From there, five agents watch live signals. If an agent detects a failure or predicts one is imminent, it produces a work order analyzing component, failure mode, urgency, parts, and intervention window.

The project’s builders, both of whom have on-the-floor industrial experience, met in the hackathon’s teammate-finding Discord channel. Idriss Benguezzou, a French industrial-software engineer with a Master's in data/AI, had been mapping out the idea and most of its architecture for a while. Adam Hnaien, a self-taught engineering student experienced with Claude Code and multi-agent workflows, immediately recognized ARIA as a valuable solution for industrial maintenance.

Idriss and Adam spent all of the hackathon’s second day in planning mode with a GitHub Project board, scoping every milestone, issue, and acceptance criterion before writing the first line of code. “We wanted to go in at 200% from M2 onward,” Adam says. “One day of planning let us spend the rest of the week executing, not improvising.”

Both estimate that Claude Code wrote ~80% of the raw lines while they made domain logic and design decisions by hand. Idriss handled threshold evaluation, KB schema, and anomaly detection because, he says, “you can't prompt your way to knowing what a maintenance technician actually looks at." Adam took on UX, visual language, and ARIA’s constellation concept because, he says, “you can't prompt your way to taste.”

Managed Agents handled agent infrastructure. “Without Claude Managed Agents, we'd have spent the week building infrastructure that Anthropic already hosts: a sandboxed Python environment, secure execution, session persistence, MCP dispatching,” Adam says. “Instead, we spent that week building the product around that infrastructure. That's the difference between shipping ARIA in five days and shipping ARIA in five weeks.”

After the hackathon’s results were announced, companies working on exactly this problem reached out about the project. Idriss will fold ARIA's agent architecture, KB schema, and signal pipeline into his own industrial IoT platform; his credits will go toward more building and experimentation. As for Adam, his plan is to continue exploring opportunities in industrial agentic AI and use the API credits to continue building and experimenting.

Advice to other builders: Let Claude audit. Ask Claude to find if there’s anything wrong with what you've already built before building the next thing, says Idriss. “That loop is underrated.”

ARIA on GitHub

Learn about our Claude Community programs, including meetups, hackathons, and more.

‍

Transform how your organization operates with Claude

Get the developer newsletter

Product updates, how-tos, community spotlights, and more. Delivered monthly to your inbox.

Please provide your email address if you'd like to receive our monthly developer newsletter. You can unsubscribe at any time.