Meet the winners of our Claude Opus 4.8 Build Day hackathon

From reconstructing Tang Dynasty architecture to polling a synthetic San Francisco, see what the winners of our latest hackathon built with Claude Opus 4.8 in a day.

  • ProductClaude Code
  • DateJune 17, 2026
  • Reading time8 min
  • Share

On June 13, we brought more than 300 founders and builders to San Francisco for a 12-hour hackathon with Claude Opus 4.8. More than 1,500 people had applied; 310 took part, many traveling from around the world, each with $500 in credits and one day to turn an idea into a working demo.

We caught up with the three winning teams about what they built and how they used Claude to do it.

Congratulations to the winners and everyone who took part. We hope their projects give you a few ideas of your own.

First place: Tekton, Holly Tang and Austin Burgess

Holly Tang and Austin Burgess built Tekton, a 3D reconstruction platform that brings Tang Dynasty architecture back to life, with every component traceable to its historical source.

When a historic wooden building burns, centuries of craftsmanship can disappear with it. Tekton reconstructs those buildings in 3D and traces every piece back to a documented source.

Give Tekton a historical building and Claude researches it, pulling together schematics, construction documents, photographs, and diagrams, then assembles a 3D model across 339 incremental construction states. When you click any component in the model, Tekton shows where the detail came from and why it was placed there. The team calls this an evidence chain, running from source material to verified model. They built it for academic validation, restoration work, and cultural preservation, starting with Tang Dynasty architecture and the spire of Notre-Dame.

The verification ran entirely on Opus 4.8. Independent verifier sub-agents graded each reconstruction in isolated context windows, and self-correction loops rechecked component placement until all 20 tests passed. Every build was measured against the historical record and its citations, so the finished model follows the documented rules of how the structure was originally built.

Holly Tang and Austin Burgess met a month earlier, in line for coffee at a Code with Claude event. Holly, a designer, has been helping with Austin's startup, Pearl. "I love watching documentaries, and it always upset me to see beautiful buildings lost to fire," Holly says. She had prototyped a single reconstruction on her own; Austin's contribution was scaling it to work on any building, end to end.

To build Tekton, the two worked in stages: they got the spire of Notre-Dame rendering at scale first, then added finer detail, then expanded toward the rest of the structure. Time ran out before the full cathedral was done. Even so, several hackathon attendees asked about it or offered to help make it more accurate. Holly and Austin want to make Tekton open source, so museums, historians, nonprofits, and governments can build on it.

Advice to other builders: Map the whole project before you build any of it.

"We built an entire PRD and a Notion board with around 50 tickets, one for each specific task," Austin says. "It was almost like, here's the complete project end to end, and this is exactly what we want for each step." With the plan set, he broke the build into separate workflows and ran them in parallel.

Tekton on GitHub

Second place: Sim Francisco, Tanmayi Priya Dasari and Tejas Prabhune

Tanmayi Priya Dasari and Tejas Prabhune built Sim Francisco, a Census-seeded digital twin of San Francisco's population that can poll a synthetic city in seconds and forecast real-world outcomes.

Sim Francisco is a working model of San Francisco's population. It has 10,000 synthetic residents drawn from US Census data, each with their own demographics, personal history, and worldview, placed on a map of the city and reacting to the news in real time.

Ask the city a question and it polls the entire synthetic electorate, neighborhood by neighborhood. Running on models with an October 2023 knowledge cutoff, it forecast the 2024 presidential vote at 81.3% Democratic against an actual 83.8%, and San Francisco's March 2024 Prop A at 70% against an actual 70.38%. It tracks prediction markets like Kalshi and Polymarket within a couple of points.*

Opus 4.8 wrote the entire front and back end and verified the backend's behavior end to end. To verify the model’s work, the team had Claude work alongside a verifier and an adversarial agent to build a backend that reproduced the city's real demographic distributions.

Tanmayi Priya Dasari and Tejas Prabhune are electrical engineering and computer science majors at UC Berkeley who met through the Machine Learning club on campus. For Tejas, Sim Francisco doubles as a test for the post-training company he's building, where he's working out whether simulated personas can stay consistent enough to train models on long-horizon tasks.

Advice to other builders: Don't settle for the first approach that works, especially when it's expensive.

The team's first version made a separate inference call for each of the 10,000 residents, which got costly. "Over time, Claude ran an evolutionary clustering algorithm it created itself," Tejas says, batching residents into about 300 representative personas. The grouped version held the same accuracy against Kalshi, Polymarket, and historical results while cutting inference cost by 10 to 100 times.

Sim Francisco on GitHub

Third place: Custom Universe, Jake Stevens and Mauricio Pereira

Jake Stevens and Mauricio Pereira built Custom Universe, a real-time engine that turns a single phone photo into a fully editable, photorealistic 3D scene.

Snap a phone photo of a chair, and Custom Universe turns it into a 3D object you can drop into a scene, restyle with a text prompt, and move around while the rendered image updates in real time.

The project is aimed at robotics labs, which need large volumes of synthetic data to train robots for specific tasks and settings. A lab can scan a machine from a factory floor, drop it into a scene, and generate data to fine-tune a robotics model for that exact environment. Building that kind of setup usually means hiring physicists and engineers to handle the physics and collision geometry. Custom Universe lets you arrange a scene by dragging objects around instead, and the team plans to add precise placement, like nudging an object 30 centimeters across a kitchen counter.

Opus 4.8 built the project end to end and operated the remote NVIDIA H100 that ran the model throughout the hackathon. The team also used Claude to work out which models produced the right output and to build the pipeline that brings phone-scanned objects, captured with Apple's RealityKit, into the web app.

Jake Stevens and Mauricio Pereira met at the event. Jake is a Rochester Institute of Technology (RIT) computer-vision graduate who runs Luminal, a startup focused on speeding up AI models; the scene builder started as a side project he had wanted to try. Mauricio, an MIT robotics graduate who runs Coat Robotics, brought the problem he knew firsthand: robotics still lacks training data, and building synthetic environments is hard. Custom Universe relies on open-source models and algorithms and is free to use; the team says users can run it on their own GPUs.

Advice to other builders: Use Claude to choose your tools, not just to write the code.

"A lot of the iteration was looking at which model was giving us the right output, so we used Claude to do a lot of the research," Mauricio says. The team also handed Claude unfamiliar technologies to integrate. "For example, Apple RealityKit, and how we were going to make sure people can input their scanned objects to our website. We asked Claude: add this to the pipeline."

Custom Universe on GitHub

Learn about our Claude Community programs, including meetups, hackathons, and more.

*Sim Francisco is an independent hackathon project that uses forecasting election outcomes as an example. This does not represent an Anthropic endorsement of using AI-simulated election predictions as a use case.

‍

Transform how your organization operates with Claude

Get the developer newsletter

Product updates, how-tos, community spotlights, and more. Delivered monthly to your inbox.

Please provide your email address if you'd like to receive our monthly developer newsletter. You can unsubscribe at any time.