Bringing memory to Claude

  • Product Claude Enterprise, Claude apps
  • Date September 11, 2025
  • Reading time 5 min
  • Share

Editor's note: Mentions of Max in this post from before October 30, 2026 include what are now the Max and Ultra plans.

Update: Expanding to Pro and Max plans (Oct 23, 2025)

‍Memory is now rolling out to Pro and Max plan users

‍Whether you’re iterating on a strategy proposal, debugging an issue, or managing multiple projects, Claude picks up right where you left off. Like Team and Enterprise users, you get project-scoped memory (each project has its own separate memory), full control to view and edit what Claude remembers, and incognito chat for conversations that don’t save to memory. Before this rollout, we ran extensive safety testing across sensitive wellbeing-related topics and edge cases—including whether memory could reinforce harmful patterns in conversations, lead to over-accommodation, and enable attempts to bypass our safeguards. Through this testing, we identified areas where Claude’s responses needed refinement and made targeted adjustments to how memory functions. These iterations helped us build and improve the memory feature in a way that allows Claude to provide helpful and safe responses to users.To get started, enable memory in Settings.

‍

Today, we’re introducing memory to the Claude app, where Claude remembers you and your team’s projects and preferences, eliminating the need to re-explain context and keeping complex work moving forward.

Memory is fully optional, with granular user controls that help you manage what Claude remembers. We’re also introducing Incognito chats that don’t appear in your conversation history or save to memory.

Memory is rolling out to Team and Enterprise plan users starting today. Enterprise admins can choose whether to disable memory for their organization at any time. Incognito chat is available to all Claude users.

Memory built for work

With memory, Claude focuses on learning your professional context and work patterns to maximize productivity. It remembers your team’s processes, client needs, project details, and priorities. Sales teams keep client context across deals, product teams maintain specifications across sprints, and executives track initiatives without constantly rebuilding context.

If you use projects, Claude creates a separate memory for each project. This ensures that your product launch planning stays separate from client work, and confidential discussions remain separate from general operations. These project boundaries help you and your teams manage complex, concurrent initiatives without mixing unrelated details, serving as a safety guardrail that keeps sensitive conversations contained.

Two side-by-side Claude chat interface screenshots showing project-specific conversations

Claude uses a memory summary to capture all its memories in one place for you to view and edit. In your settings, you can see exactly what Claude remembers from your conversations, and update the summary at any time by chatting with Claude. Based on what you tell Claude to focus on or to ignore, Claude will adjust the memories it references.

Incognito chat

Sometimes you need Claude’s help without using or adding to memory. Incognito chat gives you a clean slate for conversations that you don’t want to preserve in memory. It is perfect for sensitive brainstorming, confidential strategy discussions, or when you simply want a fresh conversation without context from previous chats. Your regular memory and conversation history remain untouched. If you’re using memory on a Team or Enterprise plan, your standard data retention settings apply.

A Claude chat interface in Incognito mode, indicated by a ghost icon and

Starting with teams at work

Memory introduces new safety considerations and we've designed the feature to be useful in work settings, while avoiding sensitive conversations and topics. We're also taking a thoughtful phased approach to ensure these powerful capabilities are deployed responsibly, and will continue to evaluate and test how memory works across the different ways people use Claude before expanding availability.

Getting started

To see memory in action, enable the feature in Settings, and let Claude generate memory with your past chats at initial set-up. Ask Claude questions like “what were we working on last week?” to see what Claude remembers across your existing chats and connected tools. If you would like to bring your memory details over from a different AI tool or export your memory from Claude for backup or migration, you can follow these instructions.

Great work builds over time. With memory, each conversation with Claude improves the next.

Transform how your organization operates with Claude

Get the developer newsletter

Product updates, how-tos, community spotlights, and more. Delivered monthly to your inbox.

Please provide your email address if you'd like to receive our monthly developer newsletter. You can unsubscribe at any time.