Introducing the Message Batches API

Claude now offers a Message Batches API that processes large volumes of queries asynchronously at lower cost.

  • Product Claude Platform
  • Date October 8, 2024
  • Reading time 4 min
  • Share

Update: The Message Batches API is Generally Available on the Anthropic API. Customers using Claude in Amazon Bedrock can use batch inference. Batch predictions is also available in preview on Google Cloud’s Vertex AI. (December 17, 2024)


We’re introducing a new Message Batches API—a powerful, cost-effective way to process large volumes of queries asynchronously.

Developers can send batches of up to 10,000 queries per batch. Each batch is processed in less than 24 hours and costs 50% less than standard API calls. This makes processing non-time-sensitive tasks more efficient and cost-effective.

The Batches API is available today in public beta with support for Claude 3.5 Sonnet, Claude 3 Opus, and Claude 3 Haiku on the Anthropic API. Customers using Claude in Amazon Bedrock can use batch inference. Support for batch processing for Claude on Google Cloud’s Vertex AI is coming soon.

High throughput at half the cost

Developers often use Claude to process vast amounts of data—from analyzing customer feedback to translating languages—where real-time responses aren't necessary.

Instead of managing complex queuing systems or worrying about rate limits, you can use the Batches API to submit groups of up to 10,000 queries and let Anthropic handle the processing at a 50% discount. Batches will be processed within 24 hours, though often much quicker. Additional benefits include:

  • Enhanced throughput: Enjoy higher rate limits to process much larger request volumes without impacting your standard API rate limits.
  • Scalability for big data: Handle large-scale tasks such as dataset analysis, classification of large datasets, or extensive model evaluations without infrastructure concerns.

The Batches API unlocks new possibilities for large-scale data processing that were previously less practical or cost-prohibitive. For example, analyzing entire corporate document repositories—which might involve millions of files—becomes more economically viable by leveraging our batching discount.

Pricing

The Batches API allows you to take advantage of infrastructure cost savings and is offered at a 50% discount for both input and output tokens.

Claude 3.5 Sonnet
  • Our most intelligent model to date
  • 200K context window
Batch Input
  • $1.50 / MTok
Batch Output
  • $7.50 / MTok
Claude 3 Opus
  • Powerful model for complex tasks
  • 200K context window
Batch Input
  • $7.50 / MTok
Batch Output
  • $37.50 / MTok
Claude 3 Haiku
  • Fastest, most cost-effective model
  • 200K context window
Batch Input
  • $0.125 / MTok
Batch Output
  • $0.625 / MTok

Customer Spotlight: Quora

Quora, a user-based question-and-answer platform, leverages Anthropic's Batches API for summarization and highlight extraction to create new end-user features.

"Anthropic's Batches API provides cost savings while also reducing the complexity of running a large number of queries that don't need to be processed in real time," said Andy Edmonds, Product Manager at Quora. "It's very convenient to submit a batch and download the results within 24 hours, instead of having to deal with the complexity of running many parallel live queries to get the same result. This frees up time for our engineers to work on more interesting problems.”

Get started

To start using the Batches API in public beta on the Anthropic API, explore our documentation and pricing page.

Transform how your organization operates with Claude

Get the developer newsletter

Product updates, how-tos, community spotlights, and more. Delivered monthly to your inbox.

Please provide your email address if you'd like to receive our monthly developer newsletter. You can unsubscribe at any time.