Make long-running agents faster with message threads

New in the Messages API, send your conversation once, and the API receives only what’s new with every turn.

  • Product Claude Platform
  • Date November 2, 2026
  • Reading time 3 min
  • Share

Message threads is now available in public beta on the Claude Platform. With message threads, agents no longer need to resend the full conversation history on every turn, reducing latency for long-running sessions.

How message threads works

A coding agent might make hundreds of requests in one session, and each request resends every earlier message and tool result. Once a conversation reaches hundreds of thousands of tokens, resending all of it adds time before Claude starts responding. With message threads, agents send only what’s new since the last turn, which reduces time to first token (TTFT).

With message threads on by default for most Claude Code users, requests with 500k to 1M tokens see median TTFT drop by about 35%.

To use message threads, add the thread parameter to Messages API requests. The first request includes the full conversation and starts a thread. Each request after that includes only the new messages and the ID of the previous response. Between turns, we hold each thread in memory, where it’s encrypted and not written to disk. A thread expires 5 minutes after its last request and your client then resends the full conversation to start a new one. While each request is smaller with message threads, Claude still reads the full conversation on every turn, so token usage stays the same.

Message threads is best for active sessions where latency matters, including:

  • Long-running coding agents, where each tool result or file edit adds to the conversation.
  • Computer use agents, where screenshots stay with the thread instead of being re-uploaded on every turn.
  • Document and image-heavy workflows, where requests are made smaller.

The more context an agent carries, the more message threads can reduce time to first token.

Getting started

Message threads is available now in public beta on the native Claude Platform, and on Claude Platform on AWS, Claude in Microsoft Foundry, and on Claude Models on Google Cloud (Anthropic managed). Standard Claude token rates and existing rate limits apply. See the documentation to get started.

Transform how your organization operates with Claude

Get the developer newsletter

Product updates, how-tos, community spotlights, and more. Delivered monthly to your inbox.

Please provide your email address if you'd like to receive our monthly developer newsletter. By submitting, you acknowledge the Anthropic Privacy Policy(opens in new tab) and can unsubscribe at any time.