Claude Enterprise supports Microsoft Purview sensitivity labels (MIP)

  • Product Claude Enterprise, Claude apps
  • Date December 9, 2026
  • Reading time 5 min
  • Share

Claude Enterprise now supports Microsoft Purview sensitivity labels (MIP), so you can apply the classification your company already uses for files and email to how your employees use Claude. You can block labeled content in the Microsoft 365 connector and in Claude for Microsoft 365, check files uploaded to chats and projects in real time with inference hooks, and see labels retroactively on uploaded files in the Compliance API.

The security center is also now generally available for Claude Enterprise, and admins can view their organization's connectors through the Admin API and Compliance API in beta.

Block labeled files and emails in the Microsoft 365 connector and Claude for Microsoft 365

Owners can now choose which Microsoft Purview sensitivity labels to block. Connect your Microsoft Entra tenant in Organization settings, pick your labels, and Claude won’t act on files and email that have them in the Microsoft 365 connector or Claude for Excel, PowerPoint, Word, and Outlook. One list covers both the Microsoft 365 connector and the add-ins for each Office app.

When Claude tries to open a blocked file or email through the Microsoft 365 connector, Claude gets a notice instead of the content. In the add-ins, people see a message that Claude is unavailable for that document or email. Blocking a label doesn't change anyone's access in Microsoft 365.

Label blocking depends on the labels Microsoft reports and doesn't cover all files or surfaces, so review the Help Center to learn more about its limitations.

Check files uploaded to chats and projects with inference hooks

Inference hooks connect Claude to the data security tools your organization already uses. With file checks, now in beta, your tools can allow or deny a file based on its Microsoft Purview sensitivity label or its content when someone attaches it in a chat or project, including chats in the unified Claude experience. Denied files aren't stored or passed to Claude.

You set the rules in your own tools. File checks are off by default for existing inference hook customers, and sending file content is a separate setting, so you can check labels without sending the file itself. File checks don't cover every file or every Claude surface. See our documentation for what is and isn't checked.

See labels on uploaded files in the Compliance API

Your team can also see labels after a user uploads a file. For Word, Excel, PowerPoint, and PDF files, the upload event in the Compliance API's Activity Feed can now include the IDs of sensitivity labels read from the file. Not every label or upload is covered. The IDs appear in a new field on upload events, so your SIEM can read them from the same feed, with no new endpoint. For example, you can set an alert for the ID of your Highly Confidential label.

Review your security posture in the security center

Beyond sensitivity labels, the security center is now generally available for Claude Enterprise customers. It compares your organization's settings for Claude Enterprise with Anthropic's configuration best practices. You can see each control's status, record attestations for controls Claude can't check, and download a PDF report. With role-based access controls, you can now create a custom role, such as a security auditor, that lets people view the security center without making them an Owner. Learn more about the security center.

View your organization's connectors in the Admin API and Compliance API

Admins can now use the Admin API and Compliance API to see how each connector in their organization is configured, who created it, and who last updated it. This is available in beta for Claude Enterprise, excluding HIPAA-ready organizations.

Getting started

Label blocking is generally available for Claude Enterprise, while file checks, label IDs in the Compliance API, and connector visibility are in beta, with availability varying by organization.

Transform how your organization operates with Claude

Get the developer newsletter

Product updates, how-tos, community spotlights, and more. Delivered monthly to your inbox.

Please provide your email address if you'd like to receive our monthly developer newsletter. You can unsubscribe at any time.