Millennium and Anthropic are building a digital risk analyst with Claude

  • Category Enterprise
  • Product Claude Enterprise
  • Date August 6, 2026
  • Reading time 4 min
  • Share

Anthropic is working with Millennium, one of the world's largest alternative investment management firms, to co-develop a digital risk analyst: an AI teammate to work alongside and under the supervision of the firm's risk managers to surface new risk insights and form opinions on risk exposure across asset classes.

Claude and Claude Code are already used broadly across Millennium today - from trading desks and engineering to core business functions. Millennium’s digital risk analyst extends their use of Claude by helping risk managers expedite and enrich analysis of risk positions.

Evaluating financial risk with Claude

Investment firms have spent decades using technology to improve risk measurement, moving from traditional assessments to more complex real-time scenario analysis. Millennium’s digital risk analyst is designed to tackle critical workflows, powered by Millennium’s proprietary data and Claude’s frontier intelligence.

The digital risk analyst retains and recalls information over time, applying new reasoning capabilities to help explain daily risk changes. These findings are then validated and enriched by Millennium’s human risk managers.

“At Millennium, we believe AI can help set a new bar for what our people can achieve,” said Vlad Torgovnik, Chief Information Officer, at Millennium. “Our work with Anthropic is a great example of this and shows how AI is driving innovation in core parts of our business while keeping human judgment at the center of decision making. We are excited to continue our work with an industry leader finding new ways AI can add value to our business.”

How Millennium employees use Claude

Millennium was an early adopter of Claude and Claude Code. Employees use Claude Code to write software, build products, and improve workflows, including across many of Millennium's 340+ investment teams.

The digital risk analyst provides secure, auditable analysis by logging its reasoning, testing its actions in sandboxed environments, and requiring human experts to evaluate and approve its decisions. Millennium's risk experts are building it with Anthropic's research and applied AI teams working alongside them in Millennium’s AI lab.

Millennium is using its internal AI lab to continue pushing the frontier, pressure testing Anthropic's latest Claude models against ambitious use cases, and putting Claude to work innovating in a fast-paced environment.

"Financial services requires AI that people can trust in complex, demanding environments,” said Belinda Neal, Managing Director, Financial Services, at Anthropic. “Millennium has been an early adopter of Claude and Claude Code, and our work with its risk teams will show how AI can inform the analysis that risk managers at Millennium make every day.”

"Claude can reason through risk positions, explain daily changes, and carry what it learned into the next question,” said Peter Nolan, Head of Asset and Wealth Management, at Anthropic. “Millennium’s risk managers will use frontier intelligence to deliver automated recommendations with the goal of saving valuable time.”

Learn more about Claude for financial services, or contact our team to talk about what Claude can do inside your firm.

Transform how your organization operates with Claude

Get the developer newsletter

Product updates, how-tos, community spotlights, and more. Delivered monthly to your inbox.

Please provide your email address if you'd like to receive our monthly developer newsletter. You can unsubscribe at any time.