More ways to work with Claude: Sheets, Whiteboards, and Interactive Connectors
Work at the speed of thought
We've seen Claude Code change how developers work. Engineers went from manually coding line by line, to describing ideas and reviewing what Claude built. It reconnected them with the joy of building. Our goal is to bring that magic to every team, and today we're expanding what Claude makes possible. We're introducing new artifact types with Claude Sheets, Claude Whiteboards, and Claude Data. We're also making it easier to work in your most-used apps with an upgrade to interactive connectors. Claude Meetings is coming soon.
All your connectors and context
In Claude Code, the context Claude needs is already in the codebase. For other teams, context sprawls across emails, apps, and drives. Claude reaches it through connectors built on the Model Context Protocol (opens in new tab) (MCP), the open standard we introduced for connecting AI to the tools you use. Claude Marketplace lists more than 9,000 connectors and plugins, including community-built ones.
Interactive connectors (opens in new tab) take this further. Starting today, partners can embed their apps directly in Claude, so you can work in Adobe, Atlassian, and others without switching tabs. Plugins from Salesforce (beta), NetSuite, and Workday (beta) come with built-in skills, so sellers can prep for a call, accountants can analyze financial data, and HR teams can handle time off and expenses.
Bring ideas to life faster, together
Starting today, Claude can build spreadsheets, whiteboards, and dashboards with your team. These work with its existing abilities to create documents, slide decks, and designs (opens in new tab), and with Claude Motion (opens in new tab) (beta), which helps you turn content into short animations. In each one, Claude quickly picks up what you need, so your thinking sets the pace of work:
- New artifact types (opens in new tab):
- In Claude Sheets, your team and Claude build spreadsheets together, collaboratively organize data, create and edit formulas, and work across multiple tabs.
- Claude Whiteboards is a digital whiteboard that your team can use to lay out and organize ideas together in a meeting, then ask Claude to summarize the findings.
- Claude Data (formerly Dashboards) connects to tools like Snowflake and Salesforce and can use definitions your data team certifies (beta) to create dashboards, visual data stories, or narrated short videos.
You can also ask Claude to build custom artifacts for the way your team works, like an account tracker, a daily briefing, a project status board, or a contract review table. Since Claude carries the same context through every step, an idea can carry over from a whiteboard to a spreadsheet to a dashboard, without the need to reiterate the details.
Coming soon, Claude Meetings will let you add Claude to a call to take notes and update the documents your team is working on during the conversation.
Teams already working this way
Inside Anthropic, non-technical teams are starting to get as much out of Claude as our engineers. Our legal team worked with Claude to build a Slack-based legal review tool that automatically draws redlines from the teamās own playbook. This brought marketing reviews from three days down to 24 hours, and easy fixes are made before a lawyer reviews the draft. Our finance team turned a long business update document for executives into an interactive page, and now the whole team updates it together with Claude.
Neither of these teams writes code, but they're experts in their fields. They used Claude to turn that knowledge into tools that saved them time, and that others can use. Our customers are working this way too:
āAt Accenture, Claude is helping us transform the way our legal teams work. We're excited about the opportunity to reimagine legal workflows and unlock new ways for our legal professionals to support our business.ā
āOur FP&A team used to spend about 10 hours every forecast cycle on slides, commentary, and validation. We automated that assembly work in Claude and brought it down to under 30 minutes. Claude took all of that off our plate. Now we're doing what finance is supposed to do: finding the insight and driving the decision. That's a meaningful shift for a team supporting a business of this size.ā
āAt Datadog, Claude has extended from coding to knowledge work. Our product managers are using Claude to move from an idea to a feature brief, PRD, and testable prototype much faster, giving them more time to focus on customer needs, product judgment, and the right problems to solve. When someone builds something good with Claude at Datadog, it spreads fast.ā
At Gusto, one member of the commercial legal team built a tool in a few hours that turns negotiated terms into signature-ready contracts. Turnaround went from over a week to hours, with that person still reviewing anything negotiated.
āClaude and HubSpot work seamlessly together, so our CSMs have all the context they need to walk in prepared for every call. Live dashboards in Claude pull from HubSpot to show what matters for each call and which customers to reach out to next, and follow-up emails are drafted within 30 minutes of a call ending. Work that used to take hours every week now runs in the background, so our team can focus on helping customers build better solutions, prove value, and grow better.ā
Built for and with enterprises
As Claude starts to connect to more tools, businesses need better ways to oversee its access and actions. We build in security and compliance controls to help enterprises meet their own requirements, and we use the same Claude for our own most sensitive work. On Enterprise plans, admins decide who can use which products and connectors, and set spend limits for the organization at a granular level.
That control applies to the tools Claude connects to. With Claude auto-connect (opens in new tab), now in beta on eligible Team and Enterprise plans, connecting an app like Notion, Atlassian, or Dropbox is a one-time setup. Employees are then connected to the tool the first time they use it in Claude, instead of connecting each one individually.
Whichever way a tool is connected, Claude works within your existing permissions. Admins can also limit what each connector does, meaning that Claude might be able to read Slack but not send messages on your behalf.
Protecting sensitive business data is core to how we build, and we're continuing to harden those protections as Claude takes on longer, more complex work:
- Data from Enterprise organizations (opens in new tab) is encrypted in transit and at rest.
- On Enterprise plans, security teams can see how Claude is being used (opens in new tab), through audit logs and a Compliance API that works with more than 100 security and compliance tools, including Splunk and CrowdStrike.
- In the new Claude experience on Enterprise, each cloud session runs in its own isolated virtual machine (opens in new tab), with connector credentials kept outside it.
Work that keeps up with your ideas
Modern work is set up around software, but Claude works around you. It knows your team's work through the tools you connect, helps you bring ideas to life in the formats you need, and runs within the controls your admins set. That leaves you more time to focus and make progress on big goals.