Morgan Stanley works with Claude to investigate financial differences and help fund administration

Morgan Stanley worked with Anthropic to create agents that trace information and investigate exceptions, giving finance and fund specialists more time for work that requires their judgment.

  • Category Enterprise
  • Date December 18, 2026
  • Reading time 4 min
  • Share

When Morgan Stanley (opens in new tab) closes its books each month, finance staff known as controllers trace information across multiple systems to find out why some records don’t match. Morgan Stanley worked with Anthropic to build an AI agent that helps them investigate. The first month it was used, the agent processed 18,000 differences, or breaks as they’re known in finance, across multiple systems to investigate and identify their causes.

Morgan Stanley Fund Services (MSFS), which provides key back-office operations for hedge funds, is also working with Claude. Client-specific rules and exceptions add steps to workflows that teams must navigate each day. Claude-powered agents (opens in new tab) can help handle those rules, investigate exceptions, and work through complex processes. In both businesses, the agents give Morgan Stanley’s people more time for analysis and judgment.

Investigating breaks in finance

In under five months, Morgan Stanley worked with Anthropic to develop an agent​​ using Claude Sonnet 4.6. Now in production, the agent builds on controllers’ expertise to help them investigate breaks and suggests actions for their review, so they can spend more time on analysis, judgment, and strategic decisions. Morgan Stanley plans to move the agent to a more powerful model, Claude Opus 5.5.

Morgan Stanley is now building more of the controllers’ expertise into agents across products, processes, and financial controls, while maintaining rigorous oversight.

"We're no longer talking about what AI might do. We're seeing it work in production, tackling some of the most time-consuming work in Finance," said Sharon Yeshaya, Chief Financial Officer of Morgan Stanley. "Together with Anthropic, we're putting the expertise of our controllers to work in an entirely new way—solving problems faster, strengthening our controls, and giving our people more time to focus on judgment and insights that matter most. And we're just getting started."

Applying agents across fund administration

Morgan Stanley Fund Services runs critical operations for more than 350 hedge fund clients globally, from keeping their books and records to calculating what their funds are worth and serving their investors. It has nearly $1 trillion in assets under administration. The business is embedding agents powered by Opus 5.5 across daily reconciliations, monthly net asset value (NAV) processes, investor servicing, financial reporting, and tax.

As hedge funds become more complex, administering them typically requires more manual work. MSFS is using agents to take on that work and serve clients faster as they grow.

"AI agents have the potential to fundamentally change the economics of fund administration," said Jessica Zoob, Chief Executive Officer of Morgan Stanley Fund Services. "Every new client and layer of complexity has historically meant more manual work. With Claude, we can start to break that link—absorbing complexity into our workflows so we can grow with our clients and serve them better and faster. Our ambition is to agentify the business, not just automate individual tasks."

Across both businesses, Morgan Stanley professionals remain accountable for oversight, controls, and outcomes. Shared technology, testing, and monitoring will let teams build on existing agents rather than start from scratch each time.

Transform how your organization operates with Claude

Get the developer newsletter

Product updates, how-tos, community spotlights, and more. Delivered monthly to your inbox.

Please provide your email address if you'd like to receive our monthly developer newsletter. By submitting, you acknowledge the Anthropic Privacy Policy(opens in new tab) and can unsubscribe at any time.