Multi-agent coordination patterns: Five approaches and when to use them

Five multi-agent coordination patterns, their trade-offs, and when to evolve from one to another.

  • ProductClaude Platform
  • DateApril 10, 2026
  • Reading time19 min
  • Share

In an earlier post, we explored when multi-agent systems provide value and when a single agent is the better choice. This post is for teams that have made that call and now need to decide which coordination pattern fits their problem.

We've seen teams choose patterns based on what sounds sophisticated rather than what fits the problem at hand. We recommend starting with the simplest pattern that could work, watching where it struggles, and evolving from there. This post examines the mechanics and limitations of five patterns:

  • Generator-verifier, for quality-critical output with explicit evaluation criteria
  • Orchestrator-subagent, for clear task decomposition with bounded subtasks
  • Agent teams, for parallel, independent, long-running subtasks
  • Message bus, for event-driven pipelines with a growing agent ecosystem
  • Shared-state, for collaborative work where agents build on each other's findings

Pattern 1: Generator-verifier

This is the simplest multi-agent pattern and among the most deployed. We introduced it as the verification subagent pattern in our previous post, and here we use the broader generator-verifier framing because the generator need not be an orchestrator.

How it works

‍

A generator receives a task and produces an initial output, which it passes to a verifier for evaluation. The verifier checks whether the output meets the required criteria and either accepts it as complete or rejects it with feedback. If rejected, that feedback is routed back to the generator, which uses it to produce a revised attempt. This loop continues until the verifier accepts the output or the maximum number of iterations is reached.

Where it works well

Consider a support system that generates email responses to customer tickets. The generator produces an initial response using product documentation and ticket context. The verifier checks accuracy against the knowledge base, evaluates tone against brand guidelines, and confirms the response addresses each issue raised. Failed checks return to the generator with feedback that names the exact problem, such as a feature misattributed to the wrong pricing tier or a ticket issue left unanswered.

Use this pattern when output quality is critical and evaluation criteria can be made explicit. It’s effective for code generation (one agent writes code, another writes and runs tests), fact-checking, rubric-based grading, compliance verification, and any domain where an incorrect output costs more than an additional generation cycle.

Where it struggles

The verifier is only as good as its criteria. A verifier told only to check whether output is good, with no further criteria, will rubber-stamp the generator's output. Teams most often fail by implementing the loop without defining what verification means, which creates the illusion of quality control without the substance. (We discussed this early victory problem in the previous post.)

The pattern also assumes generation and verification are separable skills. If evaluating a creative approach is as hard as generating one, the verifier may not reliably catch problems.

Finally, iterative loops can stall. If the generator can't address the verifier's feedback, the system oscillates without converging. A maximum iteration limit with a fallback strategy (escalate to a human, return the best attempt with caveats) prevents this from becoming an infinite loop.

Pattern 2: Orchestrator-subagent

Hierarchy defines this pattern. One agent acts as a team lead that plans work, delegates tasks, and synthesizes results. Subagents handle specific responsibilities and report back.

How it works

A lead agent receives a task and determines how to approach it. It may handle some subtasks directly while dispatching others to subagents. Subagents complete their work and return results, which the orchestrator synthesizes into a final output.

Claude Code uses this pattern. The main agent writes code, edits files, and runs commands itself, dispatching subagents in the background when it needs to search a large codebase or investigate independent questions so work continues while results stream back. Each subagent operates in its own context window and returns distilled findings. This keeps the orchestrator's context focused on the primary task while exploration happens in parallel.

Where it works well

Consider an automated code review system. When a pull request arrives, the system needs to check for security vulnerabilities, verify test coverage, assess code style, and evaluate architectural consistency. Each check is distinct, requires different context, and produces a clear output. An orchestrator dispatches each check to a specialized subagent, collects the results, and synthesizes a unified review.

Use this pattern when task decomposition is clear and subtasks have minimal interdependence. The orchestrator maintains a coherent view of the overall goal while subagents stay focused on specific responsibilities.

Where it struggles

The orchestrator becomes an information bottleneck. See when to fold subagents back into the main agent loop. When a subagent discovers something relevant to another subagent's work, that information has to travel back through the orchestrator. If the security subagent finds an authentication flaw that affects the architecture subagent's analysis, the orchestrator must recognize this dependency and route the information appropriately. After several such handoffs, critical details are often lost or summarized away.

Sequential execution also limits throughput. Unless explicitly parallelized, subagents run one after another, meaning the system incurs multi-agent token costs without the speed benefit.

Pattern 3: Agent teams

When work decomposes into parallel subtasks that can proceed independently for extended periods, orchestrator-subagent can become unnecessarily constraining.

How it works

A coordinator spawns multiple worker agents as independent processes. Teammates claim tasks from a shared queue, work on them autonomously across multiple steps, and signal completion.

The difference from orchestrator-subagent is worker persistence. The orchestrator spawns a subagent for one bounded subtask, and the subagent terminates after returning a result. Teammates stay alive across many assignments, accumulating context and domain specialization that improve their performance over time. The coordinator assigns work and collects outcomes but doesn’t reset workers between tasks.

Where it works well

Consider migrating a large codebase from one framework to another. A teammate can migrate each service independently, with its own dependencies, test suite, and deployment configuration. A coordinator assigns each service to a teammate, and each teammate works through the migration autonomously: dependency updates, code changes, test fixes, validation. The coordinator collects completed migrations and runs integration tests across the full system.

Use this pattern when subtasks are independent and benefit from sustained, multi-step work. Each teammate builds up context about its domain rather than starting fresh with each dispatch.

Where it struggles

Independence is the critical requirement. Unlike orchestrator-subagent, where the orchestrator can mediate between subagents and route information, teammates operate autonomously and can't easily share intermediate findings. If one teammate's work affects another's, neither is aware, and their outputs may conflict.

Completion detection is also harder. Since teammates work autonomously for variable durations, the coordinator must handle partial completion where one teammate finishes in two minutes and another takes twenty.

Shared resources compound both problems. When multiple teammates operate on the same codebase, database, or file system, two teammates may edit the same file or make incompatible changes. The pattern requires careful task partitioning and conflict resolution mechanisms.

Pattern 4: Message bus

As agent count increases and interaction patterns grow complex, direct coordination becomes difficult to manage. A message bus introduces a shared communication layer where agents publish and subscribe to events.

How it works

Agents interact through two primitives: publish and subscribe. Agents subscribe to the topics they care about, and a router delivers matching messages. New agents with new capabilities can start receiving relevant work without rewiring existing connections.

Where it works well

A security operations automation system demonstrates where this pattern excels. Alerts arrive from multiple sources, and a triage agent classifies each by severity and type, routing high-severity network alerts to a network investigation agent and credential-related alerts to an identity analysis agent. Each investigation agent may publish enrichment requests that a context-gathering agent fulfills. Findings flow to a response coordination agent that determines the appropriate action.

This pipeline suits the message bus because events flow from one stage to the next, teams can add new agent types as threat categories evolve, and teams can develop and deploy agents independently.

Use this pattern for event-driven pipelines where the workflow emerges from events rather than a predetermined sequence, and where the agent ecosystem is likely to grow.

Where it struggles

The flexibility of event-driven communication makes tracing harder. When an alert triggers a cascade of events across five agents, understanding what happened requires careful logging and correlation. Debugging is harder than following an orchestrator's sequential decisions.

Routing accuracy is also critical. If the router misclassifies or drops an event, the system fails silently, handling nothing but never crashing. LLM-based routers provide semantic flexibility but introduce their own failure modes.

Pattern 5: Shared state

Orchestrators, team leads, and message routers in the previous patterns all centrally manage information flow. Shared state removes the intermediary by letting agents coordinate through a persistent store that all can read and write directly.

How it works

Agents operate autonomously, reading from and writing to a shared database, file system, or document. There's no central coordinator. Agents check the store for relevant information, act on what they find, and write their findings back. Work typically begins when an initialization step seeds the store with a question or dataset, and ends when a termination condition is met: a time limit, a convergence threshold, or a designated agent determining the store contains a sufficient answer.

Where it works well

Consider a research synthesis system where multiple agents investigate different aspects of a complex question. One explores academic literature, another analyzes industry reports, a third examines patent filings, a fourth monitors news coverage. Each agent's findings may inform the others' investigations. The academic literature agent might discover a key researcher whose company the industry agent should examine more closely.

With shared state, findings go directly into the store. The industry agent can see the academic agent's discoveries immediately, without waiting for a coordinator to route the information. Agents build on each other’s work, and the shared store becomes an evolving knowledge base.

Shared state also removes the coordinator as a single point of failure. If any one agent stops, the others continue reading and writing. In orchestrator and message-bus systems, a coordinator or router failure halts everything.

Where it struggles

Without explicit coordination, agents may duplicate work or pursue contradictory approaches. Two agents might independently investigate the same lead. Agent interactions produce system behavior rather than top-down design, which makes outcomes less predictable.

The harder failure mode is reactive loops. For example, Agent A writes a finding, Agent B reads it and writes a follow-up, Agent A sees the follow-up and responds. The system keeps burning tokens on work that isn’t converging. Duplicate work and concurrent writes have known engineering fixes (locking, versioning, partitioning). Reactive loops are a behavioral problem and need first-class termination conditions: a time budget, a convergence threshold (no new findings for N cycles), or a designated agent whose job is to decide when the store contains a sufficient answer. Systems that treat termination as an afterthought tend to cycle indefinitely or stop arbitrarily when one agent's context fills.

Choosing and evolving between patterns

The right pattern depends on a handful of structural questions about the system. In our previous post, we argued for context-centric decomposition, which divides work by what context each agent needs rather than by what type of work it does. That principle applies here too. The patterns differ in how they manage context boundaries and information flow.

Orchestrator-subagent vs. agent teams

Both involve a coordinator dispatching work to other agents. The question is how long workers need to maintain their context.

  • Choose orchestrator-subagent when subtasks are short, focused, and produce clear outputs. The code review system works well here because each check runs its analysis, generates a report, and returns within a single bounded invocation. The subagent doesn't need to carry context across multiple cycles.
  • Choose agent teams when subtasks benefit from sustained, multi-step work. The codebase migration fits here because each teammate develops real familiarity with its assigned service: the dependency graph, test patterns, deployment configuration. That accumulated context improves performance in ways one-shot dispatch can't replicate.

When subagents need to retain state across invocations, agent teams are the better fit.

Orchestrator-subagent vs. message bus

Both can handle multi-step workflows. The question is how predictable the workflow structure is.

  • Choose orchestrator-subagent when the sequence of steps is known in advance. The code review system follows a fixed pipeline: receive a PR, run checks, synthesize results.
  • Choose message bus when the workflow emerges from events and may vary based on what's discovered. The security operations system can't predict what alerts will arrive or what investigation paths they'll require. New alert types may emerge that need new handling. The message bus accommodates that variability by routing events to capable agents rather than following a predetermined sequence.

As conditional logic accumulates in the orchestrator to handle an expanding variety of cases, the message bus makes that routing explicit and extensible.

Agent teams vs. shared state

Both involve agents working autonomously. The question is whether agents need each other's findings.

  • Choose agent teams when agents work on separate partitions that don't interact. The codebase migration fits here because each teammate handles its service and the coordinator combines results at the end.
  • Choose shared state when agents' work is collaborative and findings should flow between them in real time. The research synthesis system is a better match because the academic agent's discovery of a key researcher immediately becomes relevant to the industry agent's investigation.

Once teammates need to communicate with each other rather than only share final results, shared state makes that more natural.

Message bus vs. shared state

Both support complex multi-agent coordination. The question is whether work flows as discrete events or accumulates into a shared knowledge base.

  • Choose message bus when agents react to events in a pipeline. The security operations system processes alerts stage by stage, with each event triggering the next before completing. The pattern is efficient at routing events to capable agents.
  • Choose shared state when agents build on accumulated findings over time. The research synthesis system gathers knowledge continuously. Agents return to the store repeatedly, seeing what others have discovered and adjusting their investigations.

The message bus still has a router, which means a central component decides where events go. Shared state is decentralized. If eliminating single points of failure is a priority, shared state provides that more completely.

If agents in a message bus system are publishing events to share findings rather than trigger actions, shared state is a better fit.

Getting started

Production systems often combine patterns. A common hybrid uses orchestrator-subagent for the overall workflow with shared state for a collaboration-heavy subtask. Another uses message bus for event routing with agent team-style workers handling each event type. These patterns are building blocks, not mutually exclusive choices.

The following table summarizes when each pattern is appropriate.

SituationPattern
Quality-critical output, explicit evaluation criteriaGenerator-Verifier
Clear task decomposition, bounded subtasksOrchestrator-Subagent
Parallel workload, independent long-running subtasksAgent Teams
Event-driven pipeline, growing agent ecosystemMessage Bus
Collaborative research, agents share discoveriesShared State
No single point of failure requiredShared State

For most use cases, we recommend starting with orchestrator-subagent. It handles the widest range of problems with the least coordination overhead. Observe where it struggles, then evolve toward other patterns as specific needs become clear.

‍In upcoming posts, we will examine each pattern in depth with production implementations and case studies. For background on when multi-agent systems are worth the investment, see Building multi-agent systems: when and how to use them.

Acknowledgements

Written by Cara Phillips, with contributions from Eugene Yan, Jiri De Jonghe, Samuel Weller, and Erik S.

Transform how your organization operates with Claude

Get the developer newsletter

Product updates, how-tos, community spotlights, and more. Delivered monthly to your inbox.

Please provide your email address if you'd like to receive our monthly developer newsletter. You can unsubscribe at any time.

Multi-agent coordination patterns: Five approaches and when to use them | Claude by Anthropic