New agents and products for security, productivity, and creative work on Claude Marketplace

  • Date November 4, 2026
  • Reading time 5 min
  • Share

We’ve added new agents and products to Claude Marketplace, where teams find partner tools and services to help them get more from Claude. The additions cover security, developer infrastructure, creative, and productivity.

Eligible enterprise customers can apply a portion of their committed Anthropic spend toward these solutions. This lets them use one commitment across Claude and partner products, whether they’re buying something new or expanding with a platform they already use.

There are now over 25 partner agents and products on the marketplace. Here are the latest additions and what teams can do with them.

Products and agents for securing code and systems

Chainguard: Chainguard Harness builds applications from source in an isolated microVM and probes the live app for exploitable vulnerabilities. It helps teams fix what Claude finds, with custom remediation recommendations for reproducible vulnerabilities.

Checkmarx: Checkmarx One pairs rules-based analysis with AI reasoning to find vulnerabilities in code. It helps teams prioritize findings and fix them before code ships.

Cyera: Cyera Agent Guardian inventories Claude deployments, governs permissions before Claude runs, and enforces policy on prompts, files, and tool calls. It helps teams test those controls through red teaming.

Rubrik: Rubrik Code Guardian uses frontier AI models from Anthropic to review a secure copy of GitHub or Azure DevOps repositories for multi-step attack paths. It helps security and engineering teams rank issues by severity and turn confirmed critical ones into tracked tickets.

Tanium: Tanium Cloud gives teams real-time visibility and control across their endpoints. It helps IT and security teams find and fix vulnerabilities, misconfigurations, and missing patches.

Development infrastructure for engineering teams

Datadog: Datadog Agent Observability traces agent execution through tools and services. It helps teams improve agent quality, performance, and cost efficiency by surfacing production patterns and recommending fixes.

Netlify: Netlify Enterprise deploys apps, sites, and agents to a global edge network, with preview URLs on every change. It helps teams take what they build with Claude from prototype to production with no infrastructure to configure, and includes SSO, role-based access, and audit logs.

Tools for marketing and creative work

AirOps: AirOps provides an agentic platform for AI search strategy, content, and multichannel execution. It helps marketing teams analyze brand performance in AI search and tie results to pipeline and revenue.

Runway: Runway generates and edits video, images, and audio. It helps creative and marketing teams turn a brief into finished assets and edit footage with natural language.

Webflow: Webflow provides built-in tools to build, manage, and optimize websites. It helps marketers, designers, developers, and agents make changes, with controls and governance built in.

Productivity apps for every team

Asana: Asana AI Teammates are prebuilt agents that use context from the Asana Work Graph, each with its own identity, scoped permissions, and audit trail. They help teams handle multi-step work, routing decisions that need judgment to the owner.

Glean: Glean connects company knowledge and workflows across systems. It helps employees find answers and complete multi-step tasks across connected apps.

monday: monday agents work inside projects, boards, docs, and meetings, using their owners and deadlines as context. They help PMO, IT, marketing, finance, and operations teams control what AI can access, approve, and spend.

Zoom: Zoom Agentic Search answers questions inside Claude using the latest meeting summaries, work conversations, documents, and connected third-party sources. Teams get permission-aware results without analyzing raw transcripts or chaining tools together.

Get started

You can browse all agents and products on Claude Marketplace and request to buy from any listing. If you’re building on Claude and want to join the marketplace, see the ways to join.

Transform how your organization operates with Claude

Get the developer newsletter

Product updates, how-tos, community spotlights, and more. Delivered monthly to your inbox.

Please provide your email address if you'd like to receive our monthly developer newsletter. By submitting, you acknowledge the Anthropic Privacy Policy(opens in new tab) and can unsubscribe at any time.