New in Claude Managed Agents: dreaming, outcomes, and multiagent orchestration

  • ProductClaude Platform
  • DateMay 19, 2026
  • Reading time6 min
  • Share

Today we're launching dreaming in Claude Managed Agents as a research preview. Dreaming extends memory by reviewing past sessions to find patterns and help agents self-improve. We're also making outcomes, multiagent orchestration, and webhooks available to developers building with Managed Agents. Together, these updates make agents more capable at handling complex tasks with minimal steering.

Build self-improving agents with dreaming

Dreaming is a scheduled process in Claude Managed Agents that reviews agent sessions and memory stores, extracts patterns, and curates memories so agents improve over time. You decide how much control you want: dreaming can update memory automatically, or you can review changes before they land.

Dreaming surfaces patterns that a single agent can’t see on its own, including recurring mistakes, workflows that agents converge on, and preferences shared across a team. It also restructures memory so it stays high-signal as it evolves. This is especially useful for long-running work and multiagent orchestration.

Together, memory and dreaming form a robust memory system for self-improving agents. Memory lets each agent capture what it learns as it works. Dreaming refines that memory between sessions, pulling shared learnings across agents and keeping it up-to-date.

Dreaming is available in Managed Agents on the Claude Platform; developers can request access here.

Outcomes: define the quality bar for agent work

With outcomes, you write a rubric describing what success looks like and the agent works toward it. A separate grader evaluates the output against your criteria in its own context window, so it isn't influenced by the agent's reasoning. When something isn't right, the grader pinpoints what needs to change and the agent takes another pass.

Agents do their best work when they know what "good" looks like. For example, a structural framework, a presentation standard, or a set of requirements that need to be met. With outcomes, agents can check their work against that bar and self-correct until the output is good enough, without a human needing to review each attempt.

Outcomes is particularly useful for tasks that require attention to detail and exhaustive coverage. It also works for subjective quality, like whether copy matches a brand voice or a design follows visual guidelines. In testing, outcomes improved task success by up to 10 points over a standard prompting loop, with the largest gains on the hardest problems. Outcomes also improved file generation quality, with +8.4% task success on docx and +10.1% on pptx in our internal benchmarks.

You can also now define an outcome, let the agent run, and get notified by a webhook when it's done.

Multiagent orchestration: Handle complex tasks with multiple agents

When there is too much work for a single agent to do well, multiagent orchestration lets a lead agent break the job into pieces and delegate each one to a specialist with its own model, prompt, and tools. For example, a lead agent can run an investigation while subagents fan out through deploy history, error logs, metrics, and support tickets.

These specialists work in parallel on a shared filesystem and contribute to the lead agent's overall context. The lead agent can check back in with other agents mid-workflow because events are persistent and every agent remembers what it's done. You can also trace every step in the Claude Console: which agent did what, in what order, and why, giving you full visibility into how your task was delegated and executed.

What teams are building

Teams are using dreaming, outcomes, and multiagent orchestration to ship agents that verify their own work, learn across sessions, and parallelize complex jobs:

  • Harvey uses Managed Agents to coordinate complex legal work like long-form drafting and document creation. With dreaming, their agents remember what they learned between sessions, including filetype workarounds and tool-specific patterns. Completion rates went up ~6x in their tests.
  • Netflix's platform team built an analysis agent that processes logs from hundreds of builds across different sources. With changes that affect thousands of applications, what matters is finding the issues that recur across many of them. Multiagent orchestration lets the agent analyze batches in parallel and surface only the patterns worth acting on.
  • Spiral by Every is using multiagent orchestration and outcomes to power the writing agent behind their new API and CLI. The lead agent runs on Haiku: it fields incoming requests, poses quick follow-up questions when needed, then delegates the drafting to subagents running on Opus. When a user asks for multiple drafts, the subagents run in parallel. Writing quality is Spiral's core value, so they use outcomes to enforce it. Each draft is scored against a rubric of Every's editorial principles and the user's voice, both pulled from memory. Only drafts that clear the bar are returned.
  • Wisedocs built a document quality check agent on Managed Agents, using outcomes to grade each review against their internal guidelines. Reviews now run 50% faster, while staying aligned with their team's standards.

Getting started

Dreaming is available in research preview, outcomes, multiagent orchestration, and memory are available in public beta as part of Managed Agents. To get started with dreaming, request access here. Explore our documentation to learn more or visit the Claude Console to deploy your first agent.

Transform how your organization operates with Claude

Get the developer newsletter

Product updates, how-tos, community spotlights, and more. Delivered monthly to your inbox.

Please provide your email address if you'd like to receive our monthly developer newsletter. You can unsubscribe at any time.

New in Claude Managed Agents: dreaming, outcomes, and multiagent orchestration | Claude by Anthropic