New ways to build with Claude on AWS
Claude Managed Agents for Amazon Bedrock and Claude via AWS AI Factories give customers more choice in how they build agents and where they deploy Claude.
This week at re:Invent, we’re announcing two new ways to build with Claude on AWS: Claude Managed Agents for Amazon Bedrock and Claude via AWS AI Factories.
Claude Managed Agents for Amazon Bedrock (opens in new tab) lets teams build and run agents that can work for hours at a time, with AWS operating the service and processing the data.
Claude via AWS AI Factories (opens in new tab) brings Claude models into a customer’s own data center, on infrastructure that AWS deploys and operates.
New: Claude Managed Agents for Amazon Bedrock
Running an agent for hours usually means building an environment to run it and a way to save its progress. With Claude Managed Agents for Amazon Bedrock, now in public preview, AWS operates the service that handles both. Teams can build with Claude Managed Agents under the AWS governance controls they already use, including IAM to manage agent access and CloudTrail to log activity.
Claude Managed Agents is ideal for long-running complex work that spans many systems. A manufacturer, for example, could build an agent to move a decades-old system to a modern language while its engineers review the changes. A financial services firm could use an agent to test controls ahead of an audit and report what needs fixing. Software companies could build agents into their own products for their customers, like a project management tool where an agent drafts a campaign brief based on a project’s tasks and files, and then returns it for review.
New: Claude via AWS AI Factories
Regulation and sovereignty rules require some organizations to keep their most sensitive data in their own data centers, where Claude hasn't been available until now. With Claude via AWS AI Factories, AWS and Anthropic are bringing Claude models on premises for the first time.
Customers will have access to Claude Opus, Claude Sonnet, and Claude Haiku models. Access to Claude Fable will vary by geography. With AWS AI Factories, inference runs entirely in the customer’s own data center, so prompts and outputs stay on premises by default.
For example, a bank operating in a country where regulations require account records to remain in its own data centers could work with Claude for critical work, like fraud prevention or anti-money laundering investigations that need to correlate sensitive financial activity across millions of transactions.
Enterprise Frontier Safeguards for AWS customers
As customers decide how to build with Claude on AWS, many in regulated industries like financial services and healthcare need to prevent misuse of AI, without giving up control over where their data is stored or who has access to it. Enterprise Frontier Safeguards (EFS), developed with more than 100 customers and with cloud partners including AWS, provides state-of-the-art detection of sophisticated misuse while remaining compatible with zero data retention (ZDR). With EFS, automated safety monitoring analyzes data stored directly on infrastructure controlled by the customer.
EFS is in public beta for eligible customers and will also be available in AWS AI Factories. On Amazon Bedrock, AWS operates the safeguards. Once the customer connects its own Amazon S3 bucket, prompts and responses stay within the AWS boundary, in storage the customer controls, and findings go to the customer’s own team. Neither Anthropic nor AWS retains the customer’s data. EFS doesn't currently cover Claude Managed Agents sessions.
Other ways to build with Claude and AWS
Many companies choose based on who will work with Claude, whether that’s developers building products or employees doing everyday work. They also consider whether they want AWS or Anthropic to operate the service. Customers can combine options as their needs change.
- Claude on Amazon Bedrock: Developers build with Claude models through AWS’s own service. This option suits customers that want AWS as their data processor or inference kept in a supported geography, and it includes select models in AWS GovCloud (US).
- Claude Platform on AWS: Developers can access the full Claude Platform, operated by Anthropic. New features and betas typically arrive the same day as on the native Claude Platform.
- Claude Enterprise in AWS Marketplace: Companies can give employees Chat, Claude Cowork, and Claude Code in a single seat, with enterprise admin controls.
- Claude Desktop on Amazon Bedrock: Employees work in the Claude desktop app, including Chat, Claude Cowork, and Claude Code, with requests running through Amazon Bedrock in the company’s own AWS account.
To get started, contact your AWS or Anthropic account team.