Observability for developers building connectors

Developers can now monitor their connectors' performance across Claude products and submit connectors to the directory in-app.

  • ProductClaude apps
  • DateJune 8, 2026
  • Reading time2 min
  • Share

Monitor, debug, and improve connectors

Published connectors in the directory now have a dashboard showing how they’re performing across Claude product surfaces. Connector owners can use it to:

  • Track adoption. Monitor active users, total tool calls, and directory rank over time.
  • Diagnose errors and latency. See health score, error rates, and latency at a glance, with per-tool error breakdowns to pinpoint what's failing.‍
  • Break down usage by product. Compare tool calls across Claude, Claude Code, Cowork, and more to understand where users are engaging.
Stylized view of observability for connectors. Data is illustrative.

Available today in public beta. Find it in Claude under Directory in Organization settings. Requires Admin or Owner access on a Team or Enterprise plan. On Enterprise, Owners can also delegate access with a custom role that has the Directory management or Libraries permission.

Joining the directory

Connectors are built on the Model Context Protocol (MCP). There are over 300 third-party connectors in the directory, used by millions of people every day. If you wish to submit your MCP server to the directory, you can now do so directly in Claude. Learn more.

Transform how your organization operates with Claude

Get the developer newsletter

Product updates, how-tos, community spotlights, and more. Delivered monthly to your inbox.

Please provide your email address if you'd like to receive our monthly developer newsletter. You can unsubscribe at any time.