Offer zero data retention with Enterprise Frontier Safeguards to your eligible customers

  • Product Claude Platform
  • Date December 17, 2026
  • Reading time 2 min
  • Share

Companies building products on Claude can now offer their eligible customers zero data retention (ZDR) with Enterprise Frontier Safeguards (EFS), available today in public beta. Your customers can get access to our most capable models, like Claude Fable 5.2, in your products with ZDR and automated safety monitoring to help detect sophisticated misuse.

We've been developing EFS with over 100 customers, including a quarter of the Fortune 100. Previously, EFS ZDR only covered a company's internal use of Claude. Customers like Blitzy, Grok Build, and Harvey have been working to bring it to their customers in private beta. Now you can offer it to your customers in the products you build on the Claude Platform, whether that's a coding agent, an analytics tool, a contract review tool for legal teams, or a research tool for financial teams.

Offer ZDR to your customers

To offer legacy ZDR safely, we've historically relied on classifiers that screen individual requests for misuse. But sophisticated attacks generally span multiple queries, so any single request might look harmless on its own. To catch attacks like these, we use an additional defensive layer called automated safety monitoring. This layer looks for patterns of misuse across many requests. Through EFS, Anthropic can provide automated safety monitoring without storing any customer data. Instead, automated safety monitoring analyzes data stored entirely on infrastructure controlled by your customers or your company.

Comparison of legacy ZDR and EFS ZDR. Both use Claude alignment and real-time classifiers; only EFS ZDR adds automated safety monitoring, which detects an attack split across requests and creates a case for review.

Automated safety monitoring can help businesses detect intentional misuse that could lead to serious harm (like offensive cyber operations). It can also help detect agents that take actions beyond a user's intentions.

With EFS, your customer or your company brings the storage for inputs and outputs, and neither Anthropic nor your cloud provider keeps a copy once it's delivered there. This provides the following guarantees:

  • Zero data retention. Neither Anthropic nor your cloud provider retains your customers' data. The storage owner (your customer or your company) configures access policies and audit logging, and encrypts safety data with its own keys.
  • No human review by Anthropic or your cloud provider. Only automated safety monitoring and the storage owner access stored inputs and outputs.
  • We never train on your data. Inputs and outputs are used only for automated safety monitoring, never for model or classifier training.

To offer EFS ZDR, both your company and your customers need to be eligible. See the documentation for details on eligibility.

If you or your customers aren't eligible yet, you can register interest or talk to your account team. In the meantime, those customers can use Claude's most capable models in your product under the default data retention policy.

How it works

With EFS ZDR, you control who manages the storage and assign each customer a User Profile. Automated safety monitoring then looks for misuse and flags potential risks as Safety Cases for the storage owner to review.

Choose who manages the storage and the reviews

You have two options for who manages the storage and responds to Safety Cases:

  • Your customer manages. Your customer stores safety data in its own cloud account, and its team reviews cases. This takes more setup and gives the customer more control. Your team can only see the Safety Cases, which don't include your customer's inputs and outputs. With this option, your customer has EFS ZDR.
  • You manage. Your team stores safety data and reviews cases on your customers' behalf, which means less setup for each customer. Your team can access the flagged inputs and outputs. With this option, your company has EFS ZDR.

With either option, the storage owner can use Amazon S3 or Google Cloud Storage in its own account, billed by its cloud provider as usual for storage, reads, writes, key operations, and any network transfer.

EFS ZDR architecture for products built on Claude. Automated safety systems write safety data to storage in your customer's or your own cloud account and read it for monitoring. The storage owner reviews Safety Cases. Anthropic receives safety correspondence and monitoring metadata, never inputs, outputs, or excerpts.

Assign each customer a User Profile

A User Profile is an ID for each customer that you send with every request you make on their behalf, so we can tell your customers' traffic apart. It doesn't need to include the customer's name, and you don't need to send us one. You mark which customers are eligible, then route their requests to an EFS workspace. If we ever need to act on misuse under our Usage Policy, User Profiles let us restrict a single customer instead of your whole organization. You don't need User Profiles for your company's internal use of Claude.

Review Safety Cases

When automated safety monitoring finds a risk, it creates a Safety Case for your customer or your team to review, depending on your implementation. Customers who manage the storage can access cases from their cloud storage. You can read them through an API (where supported) or, if you manage the storage, from your cloud storage. Safety Cases can also be integrated with security information and event management systems. Only the team that manages the storage can access flagged inputs and outputs. No one at Anthropic or the cloud provider sees inputs and outputs.

Get started

You can offer EFS ZDR to your eligible customers in public beta on the native Claude Platform, Claude Platform on AWS, Amazon Bedrock, and Claude on Google Cloud. Support for Microsoft Foundry is coming soon.

Companies eligible to offer EFS ZDR will be notified with instructions on how to get started. Read the developer docs to learn how to set up EFS and the security whitepaper for how the architecture works. You can also deploy EFS through consulting partners like Accenture, KPMG, and PwC.

Transform how your organization operates with Claude

Get the developer newsletter

Product updates, how-tos, community spotlights, and more. Delivered monthly to your inbox.

Please provide your email address if you'd like to receive our monthly developer newsletter. By submitting, you acknowledge the Anthropic Privacy Policy(opens in new tab) and can unsubscribe at any time.