Onboarding Claude Code like a new developer: Lessons from 17 years of development

The methodology that onboards new developers to MacCoss Lab's 700,000-line codebase works on Claude Code, too. Here's how Brendan MacLean, a Claude Developer Ambassador whose lab is part of our Claude for Open Source program, did it.

Skyline, the open source protein analysis software maintained by principal developer Brendan MacLean at the University of Washington's MacCoss Lab, has been in active development since 2008. Skyline helps researchers detect and quantify proteins in things like blood plasma and tissue, which is vital for biomarker discovery, disease research, and drug development. The MacCoss Lab codebase contains 700,000+ lines of C#, maintained for 17 years by a small team running 200,000+ automated nightly tests.

A 3D illustration of the Seattle skyline created in Blender, representing the home of the University of Washington's MacCoss Lab, where Brendan MacLean and his team have developed and maintained Skyline since 2008. Claude helped Brendan add the Claude logo in the back. Image courtesy of MacCoss lab.

For nearly three decades, Brendan has been Skyline’s connective tissue, onboarding dozens of undergrads, grad students, and postdocs to the lab.*

As developers joined and left, the codebase absorbed their contributions. By 2024, it carried the usual burdens of a long-lived project. Certain areas had grown untouchable as developers turned over.

After decades of training lab members, Brendan knew how to bring researchers up to speed on the lab’s massive codebase. What he didn't expect was that the same methodology, applied to an AI tool, would make Skyline’s codebase manageable again.

The same onboarding problem, a different kind of developer

Brendan was skeptical modern AI coding tools could understand lines of C# the way a tool purpose-built for exactly this language and environment already did.

Early experiments with Claude.ai in the browser confirmed the pattern. He'd describe a problem, get a response, and copy a whole C# file back into his project, limiting scope to contained problems he could describe without any reference to project code.

"It became very laborious once changes became more incremental," Brendan says.

Every session with Claude.ai felt like starting from scratch as it had no understanding of what Skyline was, how its components related, or what 17 years of development had established.

That was the same experience Brendan faced onboarding new developers, which gave him an idea.

"I could introduce Claude through Claude Code to my large project as I would a trainee developer: by explaining enough to achieve a successful limited project and produce improved context for the next iteration," Brendan says.

He moved all AI context into its own repository, pwiz-ai, kept separate from the codebase so it applies across all branches and time points. The CLAUDE.md file at the root handles environment setup and points Claude to the relevant documentation: think of it as the ‘lay of the land,’ not the expertise itself.

The expertise lives in skills, an open format for giving agents capabilities and expertise. His debugging skill, for example, is designed to pull Claude out of what he calls "guess and test" mode, pushing it toward root cause analysis before attempting any fix. Skills can be triggered manually or automatically; Brendan tunes his most critical ones with explicit conditions—the debugging skill description reads "ALWAYS load when investigating bugs, failures, or unexpected behavior."

The pwiz-ai repository structure, showing how context, skills, and MCP integrations connect to Skyline's codebase. Image courtesy of MacCoss lab.

With context established, the overhead of teaching Claude the ins and outs of debugging the codebase becomes significantly less steep. Claude already knows what the code does. The interaction starts from understanding rather than from zero.

“What seemed like a major concern—'Claude can't truly learn about my large project'—grows ever clearer: context is just another artifact to maintain and grow,” Brendan says.

Reducing tech debt and accelerating development

A year-long project to build a Files View panel in Skyline—a new interface showing all document-related files, with file system monitoring and drag-and-drop organization— sat unfinished after the developer who owned it left. Brendan picked it up with Claude Code.

Two weeks later it was done, with all final commits co-authored by Claude.

"Prior efforts left in that shape have typically ended up being discarded," says Brendan. In an academic lab, developers rotate often—grad students finish degrees, postdocs move on, interns leave at the end of summer. In the past, any work-in-progress would have remained forever shelved.

Three years ago, Brendan stopped adding features to Skyline's nightly test management module after losing the developer who maintained it. The module was coded in Java as part of the LabKey Server scientific data web portal. Recently, after having a skilled LabKey developer create setup documentation using Claude Code, Brendan spent less than a day adding features he'd wanted for years and updating the page layout with CSS he had only ever employed designers to produce in the past.

New infrastructure followed.

Screenshot reproduction for Skyline's 2,000+ tutorial images is now fully automated and nearly 100% reproducible, extended with Claude Code to add diff-only views and pixel change amplification, and an MCP server written in C# by Claude so that it can “see” these diffs. Claude Code generates a daily summary each morning, showing test failures, exceptions, and open support threads pulled from Skyline's nightly test infrastructure that lands in Brendan's inbox before he sits down to work.

Claude also wrote the MCP server in Python to make this capability possible, drawing from three separate relational data streams on a LabKey Server, team email, and code with release tags on GitHub.

A daily summary email generated automatically by Claude Code, pulling from Skyline's nightly test infrastructure. Image courtesy of MacCoss lab.

Brendan's developers are now barely writing code themselves, largely instructing Claude Code instead, and use the tool to autonomously generate automation scripts and MCP implementations. For instance, a developer in the lab who had been skeptical of agentic coding tools built and shipped a new plotting extension—a mobilogram pane for visualizing ion mobility data—and credited Claude Code.

The mobilogram pane was built with Claude Code, visualizing ion mobility data alongside mass spectrometry results. Image courtesy of MacCoss lab.

"I am seeing almost everyone taking on fun new features that they might have felt too buried in other work to attempt," says Brendan.

Advice for developers working on legacy codebases

Based on 17 years of onboarding developers and more than a year of applying the same methodology to Claude Code, here's what Brendan would tell developers working on legacy codebases.

Context is your best friend

The to-do lists and plans Claude generates don't persist across sessions. Context is what persists, and it has to be maintained deliberately. This is the part most developers skip, and it's why most developer success plateaus.

"Understand that Claude can't learn without you recording ‘context.’ Don't expect magic,” says Brendan. “Invest in building and maintaining your context layer. And treat it like any other project artifact: version it, grow it, maintain it.”

Brendan keeps the AI context in a separate repository because it grows at a different speed than the code and applies to all branches and time points—keeping it inside the code repository was becoming limiting. Keeping context in the same repo is a valid alternative; what matters is that it's versioned, maintained, and available when needed.

Invest in building your skill library

Use skills to encode domain knowledge any Claude instance can load. Brendan's skills follow a "reference do not embed" principle: each skill points into a central documentation knowledgebase rather than duplicating content, keeping them lightweight and easy to maintain.

His most-used include: a skyline-development skill that orients Claude to the project and its documentation; a version-control skill that encodes project-specific commit and PR conventions; and a debugging skill designed to pull Claude out of "guess and test" mode, pushing it toward root cause analysis before attempting any fix.

Use MCP integrations when data access is key

Build MCP integrations where Claude needs access to real data: test results, exception reports, support threads.

For open source projects, building and maintaining a context layer carries particular weight. There's no onboarding budget, no institutional memory beyond what gets written down, no guarantee that any contributor will still be around next year. Context, once built, is available to every contributor and persists across the project's lifetime in a way that human institutional knowledge never does. The pwiz-ai repository is itself an open source artifact—context that belongs to the project, not any one contributor, and outlasts everyone who built it.

Seventeen years of onboarding, one conclusion

You wouldn't hand a new hire a 700,000-line codebase and expect results on day one. You'd find them a contained project, walk them through it, and expand their scope as their understanding grew.

As Brendan learned, the context you build with Claude works the same way.

Once knowledgeable enough about a codebase, engineers can work across branches and time points. Claude, given sufficient context and direction, can do the same.

*Dario Amodei, co-founder of Anthropic, was previously a member of the MacCoss Lab.

Transform how your organization operates with Claude

Get the developer newsletter

Product updates, how-tos, community spotlights, and more. Delivered monthly to your inbox.

Please provide your email address if you'd like to receive our monthly developer newsletter. You can unsubscribe at any time.

Onboarding Claude Code like a new developer: Lessons from 17 years of development | Claude by Anthropic