Advancing finance with Claude Opus 4.6

With Claude Opus 4.6, finance teams get better reasoning on complex analyses, cleaner first-pass deliverables, and new tools built for where analysts actually spend their time.

  • ProductClaude apps
  • DateFebruary 5, 2026
  • Reading time7 min
  • Share

Claude Opus 4.6 marks a step forward in AI for finance. It can be used to help professionals make decisions based on accurate information and clear analysis, and it produces deliverables with real polish. The model is substantially better than others in the market at financial reasoning, multitasking, and maintaining focus over longer multi-step tasks.

Alongside Claude Opus 4.6, we’re updating some of our existing products—and introducing a new one—to put these capabilities where analysts spend the majority of their time. Cowork now delivers more polished outputs, such as financial models and presentations, on the first pass. Claude in Excel is now better at handling long-running tasks, with Claude Opus 4.6 staying focused and accurate as financial models become more complex. And we’re releasing Claude in PowerPoint as a research preview in beta for natively building and iterating on decks and presentations.

Our internal Real-World Finance evaluation measures Claude’s performance on ~50 investment and financial analysis use cases spanning spreadsheets, slide decks, and word document generation and review. These are tasks commonly performed by analysts across investment banking, private equity, public investing, and corporate finance. Claude Opus 4.6 improves by over 23 percentage points on Claude Sonnet 4.5, our state-of-the-art model just a few months ago.

This eval tests a combination of code execution and tool use agentic harnesses, and was scored based on a combination of rubrics and preferences that gauge finance domain knowledge, task completeness and accuracy, and presentation quality.

Together, these updates make Claude a much stronger partner for those across financial services and corporate finance.

Research, analyze, create

Financial professionals use AI to research effectively across multiple data sources, support financial analyses, and create deliverables that their teams and customers can act on. Claude Opus 4.6 is best in class across all three dimensions.

On research, Claude Opus 4.6 improves on both BrowseComp and DeepSearchQA, two benchmarks that test a model’s ability to extract specific information from large, unstructured data sources. In practice, this means that users can hand Claude a dense set of documents and receive a specific, focused answer, rather than a simple summary.

On analysis, Claude Opus 4.6 is state-of-the-art at 60.7% (achieving a 5.47% improvement from Opus 4.5) on Finance Agent, an external benchmark from Vals AI that evaluates models on research of SEC filings of public companies. Opus 4.6 is also state-of-the-art on the TaxEval by Vals AI at 76.0%.

On creation, we use GDPval-AA to measure Claude’s performance on complex knowledge work, in addition to our Real-World Finance evaluation. With Claude Opus 4.6, structured outputs like spreadsheets and presentations come out right more often on the first pass. The side-by-side outputs below show how output quality has improved from Claude Opus 4.5 to Opus 4.6. These are examples of Claude’s first-pass performance on a commercial due diligence task (evaluating a potential acquisition)—the kind of work that would typically take a senior analyst two to three weeks to complete.

““With Claude Opus 4.6, creating financial PowerPoints that used to take hours now takes minutes. We're seeing tangible improvements in attention to detail, spatial layout, and content structuring.” - Aabhas Sharma, CTO, Hebbia”
““The performance jump with Claude Opus 4.6 feels almost unbelievable. Real-world tasks that were challenging for Opus [4.5] suddenly became easy. This feels like a watershed moment for spreadsheet agents on Shortcut.” - Nico Christie, Co-Founder & CTO, Shortcut AI”

Better multitasking and first drafts

The finance capabilities of Claude Opus 4.6 are easy to access with Cowork, a new way to use Claude in our desktop app.

In Cowork, you give Claude access to a desktop folder of your choosing. Claude is able to read, edit, and create new files directly in that folder. For finance teams, this means you can kick off several analyses at once, while steering Claude’s thought process as it creates each deliverable to meet your standard.

Cowork can also be customized with plugins—bundles of skills (which specify how to complete a task) and connectors to data on other platforms. With our corporate finance plugin, for example, Claude immediately knows how to complete common workflows like journal entries, variance analyses, and reconciliation. You can also build your own plugins to match how you like to work.

Cowork is available as a desktop-only research preview in beta on all paid Claude plans1.

Go deeper without leaving your spreadsheet

Claude in Excel brings Claude Opus 4.6 directly to your spreadsheets. We’ve now made it better at planning and clarifying assumptions with users, especially as the task becomes more complex. It also now supports pivot table editing, chart modifications, conditional formatting, sorting and filtering, data validation, and finance-grade formatting.

Finally, we’ve added usability improvements, including auto-compaction for long conversations and drag-and-drop multi-file support. This means you’ll need to do much less copying and pasting between tabs. You can work with Claude on everything from financial models to client-ready workbooks, all in one place.

““Claude in Excel powered by Claude Opus 4.6 represents a significant leap forward. From due diligence to financial modeling, it’s proving to be a remarkably powerful tool for our team - taking unstructured data and intelligently working with minimal prompting to meaningfully automate complex analysis. It’s an excellent example of AI augmenting investment professionals’ capabilities in tangible, time-saving ways.” - Lloyd Hilton, Head of Hg Catalyst”
““As one of Canada’s largest institutional investors, we’re constantly innovating and see AI at the forefront of shaping our future. Claude Opus 4.6's enhanced speed, precision, and capacity for complex tasks, like multi-tab analysis in Claude in Excel, unlock exciting possibilities for how we work.” - Ben Letalik, Sr. Director, Digital Transformation & Innovation, BCI”

Refine your presentations directly with Claude

We’re also launching Claude in PowerPoint as a research preview in beta. Just like Claude in Excel, this brings Claude into your PowerPoint sidebar, letting it read your existing layouts, fonts, and masters before then creating new work in-line. Claude can build decks from client templates, make targeted edits to existing slides, and generate a great first-pass presentation from scratch.

Claude in PowerPoint is now available as a research preview for all users on a Max, Team, or Enterprise plan.

Getting started

Claude Opus 4.6 and our latest product updates make a whole range of new tasks possible. But AI for finance remains an active frontier. Users should continue to review Claude’s outputs to ensure it meets their specifications; particularly for high-stakes work, human judgment remains essential. As we continue to improve Claude’s capabilities, our aim is to equip finance industry professionals with ever-more powerful tools for research and analysis, and to help them focus on their most important work.

Claude Opus 4.6, Cowork, and Claude in Excel are available on all paid Claude plans. To learn more about Claude in Excel, explore our guide and video tutorial, and get started here. Claude in PowerPoint is available in research preview for all Max, Team, and Enterprise users, and you can get started here.

To see how organizations are using these new features in action, register for our webinar.

‍

Cowork is available as a desktop-only research preview on all paid Claude plans, starting with Mac (Windows coming soon).

‍

‍

‍

Transform how your organization operates with Claude

Get the developer newsletter

Product updates, how-tos, community spotlights, and more. Delivered monthly to your inbox.

Please provide your email address if you'd like to receive our monthly developer newsletter. You can unsubscribe at any time.