Skills for organizations, partners, the ecosystem

  • Product Claude apps, Claude Enterprise
  • Date December 18, 2025
  • Reading time 2 min
  • Share

In October, we introduced skills—a way to teach Claude repeatable workflows tailored to how you work. Today we're making skills easier to deploy, discover, and build: organization-wide management for admins; a directory of partner-built skills from Notion, Canva, Figma, Atlassian, and others; and an open standard so skills work across AI platforms.

Manage skills across your organization

Claude Team and Enterprise plan admins can now provision skills centrally from admin settings. Admin-provisioned skills are enabled by default for all users. Users can still toggle individual skills off if they choose. This gives organizations consistent, approved workflows across teams while letting individual users customize their experience.

Discover, create, and edit new skills

Creating skills is now simpler. Describe what you want and Claude helps build it, or write instructions directly. For complex workflows, upload skill folders or use the skill-creator. Claude can also help you edit existing skills, and new previews show full contents so you can understand exactly what a skill does before enabling it.

Skills directory

A growing collection of partner-built skills is now available at claude.com/connectors.

Admins can provision these partner skills across their organization, giving teams immediate access to workflows for tools they already use without any custom development.

An open standard

We're also publishing Agent Skills as an open standard. Like MCP, we believe skills should be portable across tools and platforms—the same skill should work whether you're using Claude or other AI platforms. We've been collaborating with members of the ecosystem, and we're excited to see early adoption of the standard.

Getting started

  • Claude Apps: Browse the skills directory and enable in Settings > Capabilities > Skills.
  • Claude Code: Install from the plugin directory or check skills into your repository.
  • Claude Developer Platform (API): Use skills via the /v1/skills endpoint. See documentation.

Admins can provision skills org-wide through Admin Settings. Skills require Code Execution and File Creation to be enabled.

Transform how your organization operates with Claude

Get the developer newsletter

Product updates, how-tos, community spotlights, and more. Delivered monthly to your inbox.

Please provide your email address if you'd like to receive our monthly developer newsletter. You can unsubscribe at any time.