Preparing your security program for AI-accelerated offense
AI is changing the speed at which vulnerabilities are found and exploited. We're publishing an initial set of recommendations to shore up your defenses based on our own findings and security practices.
Earlier this week, we announced Project Glasswing—our urgent attempt to put the strong cybersecurity capabilities of our newest frontier model, Claude Mythos Preview, to use for defensive purposes. In the announcement—and the accompanying technical blog post—we described how AI models are rapidly reducing the required resources, time, and skill required to find and exploit vulnerabilities in software.
With an eye on the lightning-fast progress of AI, we also noted that it will not be long before models of similar capability levels are widely available. Within the next 24 months, vast numbers of bugs that sat unnoticed in code, possibly for years, will be found by AI models and chained into working exploits. Indeed, it is already the case that publicly available, sub-Mythos-level models can find serious vulnerabilities that traditional reviews have missed for long periods of time.
Thankfully, this works both ways: although attackers can use AI to move faster, so can defenders who adopt AI tools to secure themselves. In this post, we offer security recommendations and practical tips based on what our security teams and researchers have observed and learned from using frontier AI models to secure real codebases and systems. We hope security teams and others will find this advice useful as we enter the age of AI-driven cybersecurity.
Many of the pieces of advice below are already part of the existing security consensus; we have prioritized them according to which controls we have seen hold and which we have seen degrade. If your organization reports against SOC 2 and ISO 27001, these will map directly onto controls you are already tracking.
We’ll update this guidance as we and our Project Glasswing partners continue our cybersecurity work.
What to do now
1. Close your patch gap
AI models are very effective at recognizing the signatures of known, already-patched vulnerabilities in unpatched systems. Reversing a patch into a working exploit is exactly the kind of mechanical analysis at which these models excel. This means that the window between a patch being published and an exploit becoming available is shrinking.
- Patch everything on the CISA Known Exploited Vulnerabilities (KEV) catalog immediately. This catalog contains vulnerabilities that are confirmed to be under active exploitation. Anything on this list which is reachable from a network should be treated as an emergency.
- Use EPSS to prioritize the rest. Exploit Prediction Scoring System (EPSS) provides a daily-updated probability that a given Common Vulnerability and Exposure (CVE) will be exploited in the next 30 days. Patching the KEV list first and then everything above a chosen EPSS threshold will help you turn thousands of open CVEs into a manageable queue.
- Reduce time-to-patch on internet-exposed systems. We recommend patching internet-facing applications within 24 hours of an exploit becoming available, and within days for other vulnerabilities.
- Automate patch deployment and reboots where the risk of an automated update causing an outage is acceptable. Manual approval steps add delay, and delay is now the primary risk.
Practical tip: Most cloud and OS vendors already ship patch automation; enabling it is often a simple configuration change. For container images and dependency manifests, several open-source scanners run as a single continuous integration step and annotate CVEs with data from the KEV catalogue and EPSS, so prioritization is built in.
2. Prepare to handle a much higher volume of vulnerability reports
Over approximately the next two years, the processes you use to receive, prioritize, and fix vulnerabilities (both in your own code and in the software you buy from vendors) will be under far more pressure than they are today. Your Vulnerability Management process should plan for many more patches, from vendors and upstream.
- Plan for an order-of-magnitude increase in finding volume. Aspects like intake, triage, and remediation tracking need to keep pace with the increasing numbers of vulnerabilities being exposed. If your security meetings are still built around a spreadsheet and a weekly meeting, it’s unlikely that you’ll keep up. It’s worth considering some amount of automation—with, of course, humans in the loop, to assist with the sheer volume here.
- Check the security of your open-source dependencies. Most software supply chains are mostly open source. Most open-source projects have no service-level agreement or commitment to maintain a high level of security. OpenSSF Scorecard automatically scores every dependency on signals like branch protection, fuzzing coverage, signed releases, and maintainer activity. It runs in CI and helps to identify unmaintained packages.
- Apply the same expectations to your vendors. Your third-party risk management process should ask suppliers how they are themselves preparing for accelerated exploit timelines and whether they are scanning their own code.
Practical tip: Look into open source software and third-party services that evaluate the reachability of vulnerable code. Build automated processes that continuously deliver new software updates to your IT and production infrastructure, by doing regression testing on updates to gain confidence that you can deploy them quickly.
Above we mentioned automation of these processes. There are a number of important ways that AI can assist:
- Speeding up triage. Triage is a bottleneck, because it requires expert review and classification. A frontier model can deduplicate findings against an existing backlog, use its knowledge of your assets to estimate exposure, and draft remediation tickets where the affected code paths are pre-identified.
- Check your dependencies for redundancy. Most large codebases accumulate multiple libraries doing the same job (several HTTP clients; several JSON parsers). This gives attackers more opportunity, all for no functional gain on your part. Pointing an LLM at a lockfile and asking which dependencies overlap (and what migration and consolidation would look like) is a one-hour exercise that often pays off.
- AI upgrade automation. Frontier models are increasingly capable of generating patches to include alongside vulnerability reports. When the report is clear and thorough, maybe even with a proof-of-concept, the model can directly test the patch to confirm that the exploit path is closed. It can also directly automate the process of accepting the upstream patch, validating that the upgrade doesn’t break tests or internal systems.
- AI vendoring. Some small dependencies will score poorly on the OpenSSF Scorecard—perhaps because they’re not actively maintained. You shouldn’t continue to rely on these; instead, you should consider having an LLM write its own code to reimplement the functionality you actually use.
3. Find bugs before you ship them
Prevention is always better than cure. You should assume that bugs that reach production will eventually be found, so your security testing needs to happen well before.
- Add static analysis and AI-assisted code review to your continuous integration pipeline, and block merges on high-confidence findings. If false positives make this impractical, you should keep the check, but address the tooling. The OWASP Application Security Verification Standard defines what “passing” a test looks like at three different levels of rigor.
- Add automated penetration testing to your continuous delivery pipeline. You can run the same scanning for staging that attackers will run against your production systems.
- Secure the build pipeline. An attacker who can inject code between commit and deployment does not need to find a vulnerability. The SLSA security framework provides a graded path: lower levels establish which commit produced which artifact, and higher levels make the build itself verifiable.
- Adopt Secure by Design practices. CISA’s pledge commitments (multi-factor authentication by default; no default passwords; transparent vulnerability reporting) are a reasonable minimum bar.
- Prefer memory-safe languages for new code. A large share of severe vulnerabilities are memory-safety bugs that do not occur in Rust, Go, or managed runtimes. CISA, the NSA, and the NCSC have published useful roadmaps. Existing C/C++ code does not need to be rewritten, but new C/C++ code should require a justification. AI assisted rewrites are increasingly viable, as well.
Practical tip: Static application security testing (SAST) tooling that runs as a CI action with OWASP Top 10 and language-specific rule sets is widely available, both open-source and built into code hosting platforms (CodeQL on GitHub being the most common starting point). To assess build provenance, OpenSSF publishes a reusable workflow that produces SLSA Level 3 attestations from GitHub Actions; adopting it is significantly less work than the SLSA spec suggests.
As before, there are some clear opportunities for accelerating this work with AI:
- AI vulnerability scanning. The logic here is straightforward: you should scan your own code and systems with the same kind of model an attacker would use, before they do. This approach just requires an isolated agent, a verification step to filter noise, and a path into your existing triage process. You can do this with an LLM today. If you implement one thing from this section, implement this.
- Patch generation. When SAST or a scanner produces a finding, a frontier model can usually propose a patch for it. This does not remove the need for review, but it changes the developer’s job from “understand the bug and write a fix” to “verify a proposed fix is correct.” The latter is faster. The same approach applies to memory-safe migration: LLMs can port a self-contained C module to Rust with tests; a reviewer can validate the equivalence rather than writing the whole thing from scratch.
4. Find the vulnerabilities already in your code
Patching addresses known vulnerabilities in software you depend on. But your own codebase contains unknown ones. Most long-running production code has been reviewed by humans many times, but has never been examined by a frontier model, and that kind of analysis tends to surface new, previously-overlooked issues. Proactively scanning can identify vulnerabilities that are within the reach of modern LLMs before attackers discover them themselves.
- Prioritize by exposure. Start with code that parses untrusted input, enforces an authentication or authorization decision, or is reachable from the internet. These are the paths where a finding is most likely to matter.
- Include legacy code. Code that predates current review practices, or whose original authors have moved on, often has the least recent scrutiny. That’s where you have the most to gain from a fresh pass.
- Budget for remediation. A well-structured model scan of older code typically produces fewer findings than a SAST rollout, but a higher share of them are real. Plan engineering time to fix the bugs.
Practical tip: Pick one internet-facing service with few current owners and scan its input handling and auth logic. Run the agent in isolation and add a verification step so you’re acting on confirmed findings. One service done properly is a reasonable basis for estimating what a broader program will cost.
5. Design for breach
Attackers will try to get a foothold somewhere. You need to limit what they can reach from there.
Mitigations whose value comes from friction—making an attack tedious—rather than a hard barrier (extra pivot hops, rate limits, non-standard ports, SMS-based MFA) are much less effective against an adversary that can grind through those tedious steps. Our recommendations below favor controls that hold even when the attacker has unlimited patience: hardware-bound credentials, expiring tokens, and network paths that do not exist rather than paths that are merely inconvenient.
- Adopt zero trust architecture. Authenticate and authorize every request between services as if it came from the internet. CISA's Zero Trust Maturity Model and the NCSC's zero trust principles both provide staged adoption paths.
- Tie access to verified hardware rather than credentials. Production systems and sensitive internal tools should only be reachable from managed employee devices with attested hardware identity, paired with phishing-resistant 2FA (FIDO2 or passkeys). Stolen credentials alone should never be sufficient to gain access. Even calls between production services should be rooted in hardware identity.
- Isolate services by identity. A compromised build server should not be able to query production databases. A compromised laptop should not be able to reach build infrastructure. Enforce this at the receiving end: every workload should carry its own cryptographic identity, and each service should accept connections only from the specific callers of its policy names. Network segmentation can still reduce blast radius and noise, but it is a backstop.
- Replace long-lived secrets with short-lived tokens. Static API keys, embedded credentials, and shared service-account passwords are among the first things an attacker with model-assisted code analysis will find. Use short-lived, narrowly-scoped tokens issued by an identity provider.
Practical tip: Full zero-trust is a multi-year program, but an identity-aware access proxy puts device-verified, MFA-gated access in front of internal services without having to fundamentally change their architecture. Each major cloud provider offers a native option, and several open-source and commercial alternatives exist for on-premises or multi-cloud environments. For secrets, every major cloud has a managed secrets store; moving the single most widely-shared credential into one and rotating it is a useful forcing function for the rest.
6. Reduce and inventory what you expose
This section is based on two important principles. First, you cannot defend systems you don’t know about. Second, the smaller the exposed surface, the less there is to attack.
- Maintain a current inventory of every internet-facing host, service, and API endpoint in your systems. Attackers can run automated reconnaissance; your inventory should be at least as accurate. Include these systems in your pentests and red-teaming.
- Decommission unused systems. Legacy services with no clear owner are typically also unpatched.
- Minimize what each service exposes. Default-deny network ingress and limit API surface area to what is actually required.
Practical tip: Internet-wide scan indexes are publicly searchable; querying one for your own IP ranges and domains shows you what an attacker’s reconnaissance sees. For cloud assets, native inventory tools (AWS Config, Azure Resource Graph, GCP Asset Inventory) already exist; the work is in querying them.
AI can help directly here, too:
- Pruning stale code and systems. Identifying unused code is tedious—but as noted above, AI models are good at tedious tasks. A model with read access to a codebase and traffic logs can list endpoints that have no callers and have not received traffic; from there, it can explain what removing each one would affect.
- Autonomous external red-teaming. Point an AI offensive agent at your own perimeter from the outside, with no credentials and no source access. Then, let it do what an attacker would: work out what is reachable, fingerprint it, and attempt to chain what it finds into a foothold. This kind of automated red-teaming can catch things source scanning doesn’t see: forgotten hosts, exposed management interfaces, default credentials, and misconfigured storage. Run it on the same cadence as your inventory refresh.
7. Shorten your incident response time
Exploits can appear within hours of a patch. Response processes that take days are too slow. Here are some ideas for how to reduce your incident response time:
- Put a model at the front of your alert queue. Every inbound alert should get an automated first-pass investigation before a human sees it. This kind of “triage agent” with read-only access to your Security Information and Event Management (SIEM) platform and a well-scoped set of query tools can direct your attention to the alerts that need human judgement most.
- Put instrument dwell time and coverage before anything else. These are the two metrics that AI automation has the greatest ability to move; both matter most when exploit windows shorten.
- Automate the bookkeeping around incidents. During an active incident, models should be taking notes, capturing artifacts, pursuing parallel investigation tracks, and drafting the postmortem and root-cause analysis. On the other hand, humans should be making the containment calls, disclosure calls, and customer-comms calls. Human decision speed during an incident should never be rate-limited on aspects that would be better handed to an AI, like evidence collection or write-ups.
- Let models drive the detection flywheel. Ingesting threat intelligence, generating candidate detections, hunting for matches, and tuning what fires are all now within reach of frontier models, who can run the process end-to-end.
- Run a tabletop for five simultaneous incidents. The standard exercise assumes one critical CVE with a working exploit hits on a Monday. Given the improved AI capabilities we’re seeing, this might be unwise. To truly stress-test your responses, you should run the version where five incidents hit in the same week.
- Map detection coverage against MITRE ATT&CK. ATT&CK provides a standard vocabulary of attacker techniques that most detection tools already use. Knowing which techniques you can detect (and which you can’t), is more useful than a general goal to “improve detection.” You should prioritize coverage for lateral movement and credential access.
- Establish emergency change procedures in advance. A two-week change-approval cycle for production patches is itself a security risk. The same applies to emergency containment actions (like taking a service offline, rotating a credential, or blocking a network path). You should decide in advance who can authorize these and how fast.
Practical tip: Pick one noisy rule with a known-high false positive rate. Wire a frontier model into its alert stream with read-only access to the underlying data, and have it produce a structured disposition for every firing. Measure agreement against a human reviewer for two weeks. If the agreement rate is tolerable, expand to the next rule. It’s not worth trying to automate the whole queue at once. Separately, Atomic Red Team is an open-source library of small, safe tests mapped to ATT&CK techniques; running a handful and checking which ones your existing logging actually detected is a one-afternoon exercise that produces a concrete coverage map.
Here are some ways AI can assist with response times:
- First-pass triage at 100% coverage. A well-scoped triage agent can investigate every alert (where humans might look only at those above a given severity threshold), and produce a structured disposition a human can accept, reject, or escalate. The mechanism that makes this work is giving your model a minimal tool set (query, think, report), letting it choose its own investigation strategy, and measuring the output against operational metrics.
- Incident scribe and parallel investigator. During an active incident, a model can take contemporaneous notes, timestamp artifacts as they are collected, pursue independent investigation tracks the responder has not gotten to yet, and draft the postmortem from the transcript once the incident closes. This is the least glamorous application of frontier models to security work—but it’s probably the highest-impact one.
- Proactive hunting against your own environment. The same kind of agent that can find vulnerabilities in source code can hunt for misconfigurations and indicators of compromise across your telemetry. You can run it on the same cadence as your external attack-surface scan.
Advice for submitting vulnerability reports to others
If you are scanning code—your own dependencies, open-source projects, or vendor products—and reporting findings upstream, the quality of those reports determines whether anyone acts on them. Open-source maintainers are already receiving large volumes of low-quality automated reports, and many have started ignoring anything that looks AI-generated. Adding to that volume without adding signal makes the problem worse for everyone, including you.
A report should be sent only when a human has verified it and is willing to put their name on it. Concretely:
- State the bug and its impact in plain language. A maintainer should be able to understand what is wrong and why it matters from the first paragraph, without running anything.
- Walk through the code path. Show where the input enters, where it is mishandled, and where the consequence occurs. This is the part that distinguishes a real finding from a pattern match.
- Provide a working reproduction. A proof-of-concept the maintainer can run, or a test case that fails, is more credible than any amount of explanation.
- Include a proposed patch you would accept if you were the maintainer. A patch demonstrates that the reporter understands the codebase well enough to fix the problem in a way that fits the project’s conventions.
- Disclose AI involvement upfront. If a model found the bug or drafted the report, say so in the first line. Maintainers will find out anyway; concealing it costs more credibility than disclosing it.
- Defer to the maintainer's judgment. If they decline the report, you should make peace with that. The goodwill from being easy to work with is worth more than winning an argument over one bug.
Practical tip: A useful self-check before sending a vulnerability report is to close the editor and explain the bug from memory. If you cannot describe what goes wrong without referring back to the model output, you do not understand it well enough to report it.
If you don’t have a security team
Most of the above advice assumes that your organization has a dedicated security function. If you are a small organization, a solo developer, or an open-source maintainer, the same risks apply but the actions are simpler:
- Turn on automatic updates for your operating system, browser, and every application that offers it. This is the single most effective action available and requires no ongoing effort.
- Prefer managed services over self-hosting. Letting a provider with a security team run the database, authentication, and email shifts the patching burden to them. The cost of a managed service like this is almost always lower than the cost of one incident.
- Use passkeys or hardware security keys on every account that supports them. SMS codes can be intercepted and passwords get reused; a hardware key cannot be phished.
- Enable the free security tooling on your code host. GitHub's Dependabot, secret scanning, and CodeQL are free for public repositories and catch a meaningful share of what enterprise tools catch. Enabling them takes minutes.
If you maintain an open-source project, publish a SECURITY.md stating who to contact and what to expect when they’re contacted. AI-assisted scanning means you will receive more vulnerability reports than before. Some will be valuable; some will be automated noise. A clear intake process helps you tell them apart, and signals to good-faith reporters that their effort will not be wasted.
| Topic | Reference |
|---|---|
| Patch prioritization | CISA KEV Catalog, FIRST EPSS, CISA BOD 22-01 |
| Baseline controls | ACSC Essential Eight, CISA CPGs, CIS Controls v8, NCSC 10 Steps |
| Secure development | NIST SSDF (SP 800-218), OWASP ASVS, OWASP SAMM, CISA Secure by Design |
| Memory safety | CISA/NSA Memory Safe Roadmaps |
| Supply chain & build integrity | SLSA, OpenSSF Scorecards, CISA SBOM resources, NIST SP 800-161 |
| Zero trust | CISA Zero Trust Maturity Model, NIST SP 800-207, NCSC Zero Trust Principles |
| Detection & response | MITRE ATT&CK, MITRE D3FEND |
| Program framework | NIST Cybersecurity Framework 2.0, NCSC Cyber Assessment Framework |
Acknowledgements
This article was written by members of Anthropic’s Security Engineering and Research teams, including Donny Greenberg, Jason Clinton, Michael Moore, Abel Ribbink, and Jackie Bow, with contributions from Jannet Park, Gabby Curtis, and Stuart Ritchie.