Bringing automated preview, review, and merge to Claude Code on desktop

Updates to Claude Code on desktop help you close the development loop, so you can go from writing code to merging PRs in one place.

  • ProductClaude Code
  • DateFebruary 20, 2026
  • Reading time4 min
  • Share

Today, we're shipping Claude Code improvements that let you preview running apps, auto-review code, auto-fix and merge PRs, and seamlessly switch between desktop, mobile, and CLI. Together these updates help you spend less time on the toil around code and more time on the parts you enjoy.

Write code and see it run

Claude Code on desktop can now start dev servers and preview your running app directly in the desktop interface. Claude views the webapp UI, reads console logs, catches errors, and keeps iterating, so you don’t have to switch to a browser and manually describe what you’re seeing to Claude. You can also select visual elements in the preview and pass feedback directly to Claude to iterate.

Review code before you push

Once your changes look right, ask Claude to review them using the new “Review code” button. Claude examines your local diffs and leaves comments directly in the desktop diff view, highlighting bugs, making suggestions, and spotting potential issues inline.

You immediately get a second set of eyes to catch obvious issues before anything leaves your machine, and you can ask Claude to address the inline comments and make changes.

Monitor PRs without leaving the app

For code hosted on GitHub, you can also monitor pull request status directly in the desktop app. After you open a PR, Claude Code will track its status, including CI check passes and failures, using the GitHub CLI under the hood.

You can also enable auto-fix so Claude automatically attempts to fix any CI failures it detects. If you enable auto-merge, Claude will also attempt to merge PRs once all checks pass.

You can work on one task in a Claude Code session and open a PR, then move on to a new task. In the background, Claude Code will be monitoring the PR for the original task, and will attempt to fix CI failures so that the PR is ready to merge (or is automatically merged) by the time you switch back to that task.

Pick up where you left off

Sessions now move with you. When you start a session from Claude Code in the CLI, run /desktop to bring your full session context into the desktop app.

You can also move local desktop app sessions to the cloud using the “Continue with Claude Code on the web” button. Start a task on the desktop app, then pick it up from the web or your phone with the Claude mobile app.

Getting started

These updates are available now to all users. Update or download Claude Code on desktop to get started. Explore the documentation to learn more.

Transform how your organization operates with Claude

Get the developer newsletter

Product updates, how-tos, community spotlights, and more. Delivered monthly to your inbox.

Please provide your email address if you'd like to receive our monthly developer newsletter. You can unsubscribe at any time.