Product development in the agentic era

Jess Yan, Claude Managed Agents product manager, shares how she uses the product to unblock herself and free up time to hone her craft.

One of the ironies of being a product manager in the age of AI is that my work feels more human than ever.

The job of product management has always been a mix of craft and alignment. For most of my career, my week was occupied by the latter: meetings with cross-functional stakeholders and teammates, status reports, and ticket backlogs with my engineering team. I got used to making instinctive, quick decisions followed by uphill battles advocating, convincing, and resourcing; shipping impactful products often felt more transactional than generative.

With Claude, I can pressure test ideas, automate workflows, and get unstuck. I'm finally spending real time with our users and my team on the part of the job that always mattered most: the craft. While these new workflows changed my day-to-day, the most meaningful shifts happened when we started developing Claude Managed Agents (currently in beta), a suite of composable APIs for building and deploying cloud-hosted agents at scale.

In this post, I'll share how Managed Agents has changed the way I work as a product manager, and a few patterns you can borrow for your own workflows.

Product development, then and now

API design used to live in documents and comment threads; on the AI exponential, we build with what we ship. A spec that reads elegantly in a doc can fall apart the first time you try to build against it. With Claude Code, I can sketch out an agent against pre-production versions of our API specs, and within an afternoon be running a real prototype end-to-end.

We reshaped API abstractions and Claude Console UX several times based on what we learned building with our own primitives–changes that even a multi-week doc review would never have surfaced, and otherwise would've come up too late via user feedback. We still litigate shapes and run raw curl requests to make sure we're happy with the bare-metal experience, but Claude Code gets me from the basic "hello world" test to a functional agent in the same sitting. As I build these agents, I'm able to more concretely anticipate ways our harness and API can flex for the next wave of model and task evolution.

Initially, these prototypes were just for shaping the product, but they now are evolving my day-to-day work as well. My workflow as a PM now splits cleanly across our products. I use Claude and Claude Cowork for open-ended research and discovery–the murky, early-stage exploration where I want an ongoing conversation. Once I have greater clarity on the job to be done, I use Claude Code to write and ship a custom agent for it, built atop of Managed Agents.

The two-pronged payoff has been the biggest unlock. On one side, being able to build against my own product easily raises the ceiling on what I can imagine shipping next. On the other, once the product is live, the same development muscle lets me automate the long tail of operational work that used to stall in my backlog.

Managed Agents use cases for product managers

Now I spin up bespoke agents for any "job to be done." Building one is simple: I load the Managed Agents skill in Claude Code and outline a quick sketch of what I'm looking for. Developers can also use the latest version of Claude Code and built-in claude-api skill to build with Managed Agents–just prompt Claude with “start onboarding for managed agents in Claude API” to get started. After invoking this skill, Claude builds the agent, explaining its integration steps along the way, so I can easily shift direction as needed.

Examples of these agents include:

  • Adoption analytics. An agent with persistent access to our internal databases and skills for understanding our data schemas runs queries to surface interesting outliers and patterns. With memory of prior runs, it can build on prior findings and continuously advance its perspective.
  • Developer sentiment monitoring. An agent with the pre-built web search tool and guidance on focus areas scans a specific list of domains for the latest developer feedback, reporting back on common themes. Since there is so much content to analyze, it fans out research to multiple agents in parallel, waits for results, and synthesizes findings.
  • Demo building. An agent with access to demo GitHub repos, branding assets, and an event deck turns prebuilt templates into a polished demo tailored to the relevant audience, such as a conference or customer meeting.

Managed Agents sessions run in the cloud, so I can walk away and come back to find the work done. Processes that could never scale because every launch has its own quirks are now easy to automate using Managed Agents, and every agent run feels energizing instead of tedious.

Freeing up space to hone my craft

A year ago, all of this kind of work would've crawled along in cross-functional staffing requests, chaotic spreadsheets, or half-baked concepts I just never got to try out. Now, with Claude and Managed Agents, I can scale myself, using my time to partner with my team on developing the most impactful products. My day now spans generating innovative ideas with customers, digging into murky and ambiguous problems with my engineering counterparts, and investing real creative energy in frontier product work.

If you're a product manager and you haven't built an agent yet, that's where I'd start this week. The experiments and tools you've always wished existed are a single prompt and a few API calls away.

Learn more in our docs.

Transform how your organization operates with Claude

Get the developer newsletter

Product updates, how-tos, community spotlights, and more. Delivered monthly to your inbox.

Please provide your email address if you'd like to receive our monthly developer newsletter. You can unsubscribe at any time.