Projects redesigned: from folder to conversation

A new experience for Claude projects, now available in beta in Claude Code

  • Product Claude Code
  • Date September 17, 2026
  • Reading time 5 min
  • Share

Managing multiple sessions across a build used to require you to divide the work, juggle handoffs, and stitch the results back together. Now in a Claude Code project, you describe what needs to get done and Claude manages the work.

Claude scopes the request, delegates the work, coordinates parallel threads, reviews the outputs, and assembles the finished result. You can steer progress throughout, even from your phone, and it keeps working after you step away from your computer.

For example, configure a project and set a goal to reduce your app's checkout p75 latency. Then ask Claude to profile each endpoint, test optimizations, and open PRs in parallel threads. Or connect your API, web, and mobile repos and set a goal to retire a deprecated v1 endpoint. Claude creates a thread per repo to migrate the callers, run the tests, open PRs, and then tells you which ones need to merge first.

Starting today, updated projects are available in beta to select Claude Pro and Max subscribers who use cloud sessions in Claude Code and don’t have any existing projects on the web or desktop.

Over the coming week, we'll expand access to more Claude Code users on those plans. Updated projects across all of Claude and Team and Enterprise plans come after that. If you're on Pro or Max and don't have access yet, you can join the waitlist.

Existing projects on Pro and Max plans keep working as they do today. We'll upgrade them as the rollout expands to chat and Cowork.

Threads do the work, Claude directs it

Projects have threads that do the work and a coordinator that directs them.

When you start a project, you select a goal as well as the repo or context. Claude starts by suggesting work it can pick up right away. You can configure the project’s cloud environment, connectors, plugins, instructions, and model.

You can monitor and guide progress in the main project chat, or dive into each individual thread to examine and steer the details. Brief Claude in the project the way you'd brief a chief of staff and it routes work to new or pre-existing threads.

Claude also checks in and follows through on work. With repositories connected, a thread opens pull requests and runs your tests; with documents, it reads them and drafts.

Under the hood, each thread is a Claude Code cloud session working on its own branch and copy of the repo. The coordinator keeps work organized, but if any threads work on the same code, the overlap is resolved as a merge conflict just like any other PR.

Each thread can further split its delegated work into pieces using subagents, loops, and workflows when needed so large assignments finish faster.

Context builds over time

Projects are designed for long-running or agentic workflows: work that takes longer than one reply and has more than one part.

Over time, Claude learns more about the project details and applies them to its work. Every thread now adds to and draws from a shared memory, reducing the need for complex prompt engineering.

For example, Claude can remember the release moved to Friday, why the export was dropped, or who to check in with before touching the billing service.

One project across a week. Each request opens a thread on the right; the memory, the decisions, and the results build underneath.

Claude also remembers your working and communication style. You can ask it to adjust how often it checks in, how frequently it starts new threads, or how detailed to make each update.

Alongside memory, projects now include a library that collects the files you add and the artifacts produced by Claude. This makes it easier to find relevant materials and for new work to build on past efforts.

What's next

Projects can run several threads at once, and each one is a full Claude Code session. Because of this, projects can reach usage limits faster. You can check project specific usage and select the model and effort levels used by the coordinator chat as well as the worker threads.

Threads run in the cloud today; running on your machine alongside your local tools and code and behind your network is coming very soon.

Start using projects.

Transform how your organization operates with Claude

Get the developer newsletter

Product updates, how-tos, community spotlights, and more. Delivered monthly to your inbox.

Please provide your email address if you'd like to receive our monthly developer newsletter. You can unsubscribe at any time.