Prompt caching with Claude

Claude caches frequently used context between API calls, reducing costs and latency for long prompts.

  • Product Claude Platform
  • Date August 14, 2025
  • Reading time 4 min
  • Share

Update: Prompt caching is Generally Available on the Anthropic API. Prompt caching is also available in preview in Amazon Bedrock and on Google Cloud’s Vertex AI. (December 17, 2024)


Prompt caching, which enables developers to cache frequently used context between API calls, is now available on the Anthropic API. With prompt caching, customers can provide Claude with more background knowledge and example outputs—all while reducing costs by up to 90% and latency by up to 85% for long prompts. Prompt caching is available today in public beta for Claude 3.5 Sonnet, Claude 3 Opus, and Claude 3 Haiku.

When to use prompt caching

Prompt caching can be effective in situations where you want to send a large amount of prompt context once and then refer to that information repeatedly in subsequent requests, including:

  • Conversational agents: Reduce cost and latency for extended conversations, especially those with long instructions or uploaded documents.
  • Coding assistants: Improve autocomplete and codebase Q&A by keeping a summarized version of the codebase in the prompt.
  • Large document processing: Incorporate complete long-form material including images in your prompt without increasing response latency.
  • Detailed instruction sets: Share extensive lists of instructions, procedures, and examples to fine-tune Claude's responses. Developers often include a few examples in their prompt, but with prompt caching you can get even better performance by including dozens of diverse examples of high quality outputs.
  • Agentic search and tool use: Enhance performance for scenarios involving multiple rounds of tool calls and iterative changes, where each step typically requires a new API call.
  • Talk to books, papers, documentation, podcast transcripts, and other long-form content: Bring any knowledge base alive by embedding the entire document(s) into the prompt, and letting users ask it questions.

Early customers have seen substantial speed and cost improvements with prompt caching for a variety of use cases—from including a full knowledge base to 100-shot examples to including each turn of a conversation in their prompt.

Prompt caching
Use caseLatency w/o caching (time to first token)Latency w/ caching (time to first token)Cost reduction
Chat with a book (100,000 token cached prompt) [1]11.5s2.4s (-79%)-90%
Many-shot prompting (10,000 token prompt) [1]1.6s1.1s (-31%)-86%
Multi-turn conversation (10-turn convo with a long system prompt) [2]~10s~2.5s (-75%)-53%

How we price cached prompts

Cached prompts are priced based on the number of input tokens you cache and how frequently you use that content. Writing to the cache costs 25% more than our base input token price for any given model, while using cached content is significantly cheaper, costing only 10% of the base input token price.

Pricing
Claude 3.5 Sonnet
  • Our most intelligent model to date
  • 200K context window
Input
  • $3 / MTok

Prompt caching
  • $3.75 / MTok - Cache write
  • $0.30 / MTok - Cache read
Output
  • $15 / MTok
Claude 3 Opus
  • Powerful model for complex tasks
  • 200K context window
Input
  • $15 / MTok

Prompt caching
  • $18.75 / MTok - Cache write
  • $1.50 / MTok - Cache read
Output
  • $75 / MTok
Claude 3 Haiku
  • Fastest, most cost-effective model
  • 200K context window
Input
  • $0.25 / MTok
Prompt caching
  • $0.30 / MTok - Cache write
  • $0.03 / MTok - Cache read
Output
  • $1.25 / MTok

Customer spotlight: Notion

Notion is adding prompt caching to Claude-powered features for its AI assistant, Notion AI. With reduced costs and increased speed, Notion is able to optimize internal operations and create a more elevated and responsive user experience for their customers.

“We're excited to use prompt caching to make Notion AI faster and cheaper, all while maintaining state-of-the-art quality.”

— Simon Last, Co-founder at Notion

Get started

To start using the prompt caching public beta on the Anthropic API, explore our documentation and pricing page.

Transform how your organization operates with Claude

Get the developer newsletter

Product updates, how-tos, community spotlights, and more. Delivered monthly to your inbox.

Please provide your email address if you'd like to receive our monthly developer newsletter. You can unsubscribe at any time.