Generate better prompts in the developer console

Claude now generates production-ready prompt templates, helping developers create effective prompts faster.

  • ProductClaude Platform
  • DateMay 20, 2024
  • Reading time5 min
  • Share

You can now generate production-ready prompt templates in the Anthropic Console. Describe what you want to achieve, and Claude will use prompt engineering techniques such as chain-of-thought reasoning to create an effective, precise, and reliable prompt.

This feature is designed to help users who are new to prompt engineering, as well as save time for experienced prompt engineers. You will get the best results by providing the prompt generator with detailed information about your task and desired output formatting.

Although the generated prompts do not always produce perfect results, they often outperform hand-written prompts created by those who are new to prompt engineering. The generated prompt templates are also editable, allowing you to quickly tweak them for optimal performance.

Prompting best practices

The prompt templates generated by this new feature make use of many of our prompt engineering best practices. One such practice is role setting, where Claude is encouraged to take on the characteristics of an expert at the chosen task. In our content moderation example, the role setting looks like this:

You will be acting as a content moderator to classify chat transcripts as either approved or rejected based on a provided content moderation policy.

Another practice is chain of thought reasoning, in which Claude is given time and space to collect its thoughts before answering. This allows for more thorough and well-reasoned responses to complex queries. When asked to generate a prompt for product recommendations based on a customer's previous transactions, this is implemented as follows:

In a <scratchpad>, brainstorm 3 different product recommendations you could make to this customer based on their transaction history. For each potential recommendation, provide a brief rationale explaining why you think it would be a good fit for this customer.

Additionally, the templates often place the “variables”—input fields where custom data can be inserted—between XML tags. This follows another key best practice by clearly delineating different parts of the prompt by providing a clear structure. When asked for a prompt that translates code to Python, we see that the longer and more ambiguous {{CODE}} variable is marked by XML tags, while the simple {{LANGUAGE}} variable is positioned inline.

Your task is to translate a piece of code from another programming language into Python.

Here is the code to translate:

<code>
{{CODE}}
</code>

The code is written in {{LANGUAGE}}.

In some cases, you’ll see Claude writing example inputs and outputs to give itself clear direction around the types of answers it thinks you want. You can edit these examples to match your desired output formatting.

Behind the scenes

The prompt generator is based on a long prompt that itself uses many of the techniques already mentioned.

  • It contains numerous examples of task descriptions and prompt templates to show Claude how to go from a task description to a prompt template.
  • It encourages Claude to plan out the structure of the template it will produce before writing that template, allowing Claude time to collect its thoughts.
  • It has a strong “spine” composed of XML tags that mark the beginning and end of each section to enhance legibility.

You can see the full prompt in this Colab notebook.

Prompt templates as an evaluation tool

Variables in the templates you’ll get from the prompt generator will be in handlebars notation, as shown in the earlier content moderation example:

Unknown block type "codeBlock", specify a component for it in the `components.types` option

In this example, you could then upload your content policy and a range of different chat transcripts to see how Claude behaves. This process allows you to ensure that your application will respond appropriately across a variety of situations.

Customer spotlight: ZoomInfo

Go-to-market platform ZoomInfo uses Claude to make actionable recommendations and drive value for their customers. Their use of prompt generation helped significantly reduce the time it took to build an MVP of their RAG application, all while improving output quality.

“Anthropic’s new prompt generator feature enabled us to reach production-ready outputs much faster. It highlighted techniques I hadn't been using to boost performance, and significantly reduced the time spent tuning our app," said Spencer Fox, Principal Data Scientist at ZoomInfo. "We built a new RAG application and reached MVP in just a few days, reducing the time it took to refine prompts by 80%.”

Get started

To get started building production-ready prompts with Claude, visit the Anthropic API.

Transform how your organization operates with Claude

Get the developer newsletter

Product updates, how-tos, community spotlights, and more. Delivered monthly to your inbox.

Please provide your email address if you'd like to receive our monthly developer newsletter. You can unsubscribe at any time.