Improve your prompts in the developer console

Claude can now automatically refine prompts in the developer console using techniques like chain-of-thought reasoning and example enrichment.

‍

  • ProductClaude Platform
  • DateOctober 14, 2024
  • Reading time5 min
  • Share

Today, we're introducing the ability to improve prompts and manage examples directly in the Anthropic Console. These features make it easier to leverage prompt engineering best practices and build more reliable AI applications.

Better prompts for better completions

Prompt quality plays a significant role in how successful a model's responses are for a given task. However, prompting best practices take time to implement and often vary across model providers.

The prompt improver allows developers to take existing prompts and leverage Claude to automatically refine them using advanced prompt engineering techniques. This is ideal for adapting prompts that were originally written for other AI models, as well as for optimizing hand-written prompts.

The prompt improver strengthens existing prompts via the following methods:

  1. Chain-of-thought reasoning: Adds a dedicated section for Claude to think through problems systematically before responding to improve accuracy and reliability.
  2. Example standardization: Converts examples into a consistent XML format for improved clarity and processing.
  3. Example enrichment: Augments existing examples with chain-of-thought reasoning that aligns with the newly structured prompt.
  4. Rewriting: Rewrites the prompt to clarify structure and correct any minor grammatical or spelling issues.
  5. Prefill addition: Prefills the Assistant message to direct Claude’s actions and enforce output formats.

Once the new prompt is generated, you can provide feedback for Claude about what is and isn’t working to further improve the prompt.

Our testing shows that the prompt improver increased accuracy by 30% for a multilabel classification test1 and brought word count adherence up to 100% for a summarization task.2

Manage multi-shot examples

Adding examples to prompts is one of the most effective ways to improve model response quality, especially when it comes to getting Claude to precisely follow a specific format in the output. You can now manage examples in a structured format directly in the Workbench. This makes it easier to add new examples with clear input/output pairs or edit existing examples to refine response quality.

A visual of the Anthropic Console showing examples for a prompt.

If your prompt doesn’t have examples, you can add them with Claude-driven example generation. Claude can automatically create synthetic example inputs and draft outputs for you to streamline this process.

Adding examples contributes to increased:

  • Accuracy: Reduces misinterpretation of instructions.
  • Consistency: Ensures desired output formatting.
  • Performance: Boosts Claude’s ability to handle complex tasks.

Evaluate prompts with ideal outputs

Our prompt evaluator allows you to test your prompts under various scenarios. To help benchmark and improve prompt performance, we've added an optional "ideal output" column in the Evaluations tab. This column helps users effectively and consistently grade model outputs on a 5-point scale.

After testing your new prompt, you can give Claude additional feedback in the prompt improver on what’s still not working and repeat this process until you’re satisfied with the result. The prompt improver can also modify the prompt and examples based on arbitrary requests. For example you can ask Claude to change the prompt and examples to have JSON-formatted outputs instead of XML-formatted outputs.

Customer spotlight: Kapa.ai

Kapa.ai, a technology company that turns your technical knowledge base into a production-ready AI assistant, used the prompt improver to migrate multiple critical AI workflows to Claude.

"Anthropic's prompt improver streamlined our migration to Claude 3.5 Sonnet and enabled us to get to production faster," said Finn Bauer, Co-Founder at Kapa.ai.

Getting started

The prompt improver, example management, and ideal outputs are available to all users in the Anthropic Console.

To learn more about how to improve and evaluate prompts with Claude, check out our docs.

Footnotes

[1] Given 500 Wikipedia articles and titles, we tested Claude 3 Haiku’s ability to match article titles to a sentence pulled from an article at random. Claude 3 Haiku’s accuracy increased by 30% in comparison to the original prompt.

[2] Given ten Wikipedia articles, Claude’s adherence to an instruction to write summaries within a specific word count range was 100% after running through the prompt improver.

Transform how your organization operates with Claude

Get the developer newsletter

Product updates, how-tos, community spotlights, and more. Delivered monthly to your inbox.

Please provide your email address if you'd like to receive our monthly developer newsletter. You can unsubscribe at any time.