Reducing cost and improving performance with Claude Platform

Tuning prompt caching, instructions, and effort can reduce Claude's cost without sacrificing application performance.

  • ProductClaude Platform
  • AuthorLance Martin
  • DateSeptember 8, 2026
  • Reading time16 min
  • Share

Update: This blog article was originally published on September 8, 2026, including benchmarks reflecting the cost and performance of using Opus 5 and Sonnet 5. We’ve since re-run several of these benchmarks to incorporate or highlight Opus 5.5, which launched on September 22, 2026.

Performance and cost are often viewed as a trade-off: to spend less, you accept worse results. In practice, we've found that many applications using Claude Platform can cut costs without giving up performance with three fixes: maximize the prompt cache hit rate, remove anti-patterns from your prompts when upgrading to frontier Claude models, and calibrate effort to the task. We've put this guidance into the claude-api skill. In this article, we show how Claude Code with the claude-api can often find ways to reduce cost while maintaining or improving performance.

Prompt cache

Before Claude generates a response, it first processes your prompt into an internal working state. This step, called prefill, is the expensive part of handling input. Prompt caching saves that state (the key–value, or KV, cache): when a request starts with the same prefix, Claude reads it back instead of recomputing it. Cache reads are billed at a fraction of the full input price.

There are a few practical considerations to ensure effective use of the prompt cache. First, the prompt cache is pinned to a specific model. Second, prompt cache reads must be byte-exact across the full span of the prompt. Finally, the prompt cache has a limited time-to-live (TTL).

With these points in mind, there are a few practical tips:

  • Avoid changing effort or thinking settings mid-conversation. These settings render into the prompt ahead of your content, so they are part of the cached prefix. With Claude Opus 5 and Fable 5.1 specifically, you can update effort mid-conversation without breaking the cache.
  • Keep volatile values out of the prefix. A dynamic timestamp or ID in the system prompt can change across model calls, and break the cache.
  • Avoid tool definitions that reorder themselves. When using the Claude Messages API, the prompt is assembled in a fixed order with tool definitions rendered at the top. Any change to the tool definition will break the cache.
  • Be careful when forking conversations. Subagents and branches only share the parent’s cache when the fork’s prefix is byte-identical, on the same model, and using the same effort.
  • Avoid synchronous tool calls and subagents that outlive the cache TTL. If an agent blocks on a long-running tool call or sub-agent, the cache can expire before the results come back. The next turn has to rewrite the cache, at 1.25× the normal input price (2× for a 1-hour cache) instead of the cheap read price.

How to fix it

We’ve accumulated a few lessons for prompt cache management:

  • Monitor your prompt cache hit rate carefully. Claude Console provides prompt cache diagnostics, including reasoning for prompt cache misses (Figure 1). If hits drop unexpectedly, the cache diagnostics API tells you exactly where two requests diverged.
Figure 1. Claude Console can diagnose unexpected prompt cache misses by comparing consecutive requests and identifying exactly where the prompt prefix diverged.
  • Defer rarely used tools. Declare all your tools up front but mark the rarely used ones defer_loading: they stay out of the cached prefix and are appended into the conversation only when Claude looks them up with tool search, so the cache is preserved.
  • Apply system prompt updates as messages. Claude Platform lets you add a system instruction as a message mid-conversation instead of editing the system prompt, which preserves the cache.
  • Lay out the request so the stable part stays stable. Add static context (tool definitions and the system prompt) first and the growing conversation behind them (Figure 2).
Figure 2. Organize prompts to ensure dynamic content is appended to the end of a stable prefix.
  • Make changes to model or effort when the prompt cache will already be broken. Certain operations, like compaction, already rewrite much of the cache (the conversation). That is a good moment to switch model or effort, since you are paying for a miss anyway.
  • Move the cache breakpoint as the conversation grows. With Claude Platform, you can set automatic caching to automatically apply the cache breakpoint to the last cacheable block.
  • Pre-warm the cache. To reduce latency, send a request with max_tokens: 0 and an explicit cache breakpoint. This processes the prompt and writes it to the cache without generating anything. If you run it at session start (for example, while a user is typing), the first real request hits a warm cache.
  • Don’t exceed the prompt cache TTL. The 5-minute cache TTL counts from the start of the request. If an agent blocks on tool calls or sub-agent requests that run longer than 5 minutes, the parent's cache expires before the result comes back. In cases like this, consider setting a 1-hour TTL on the prefix instead.

Instructions

Prompts can accumulate instructions that patch model weaknesses. These instructions can drift relative to the capabilities of the latest Claude models. Here are common prompting “anti-patterns” that hobble frontier Claude models and can inadvertently increase costs:

  • Verification rituals. Instructions like "double-check your work” or "verify twice before responding” are often taken literally by frontier models and can waste tokens.
  • Thoroughness and emphasis boosters. "Be maximally thorough," "CRITICAL: YOU MUST ALWAYS…" can lead to verbosity and extra tool calls when working with frontier models.
  • Mandatory procedures and scratchpad scaffolds. Fixed step processes (e.g., "think step by step in a scratchpad") or reasoning templates are rituals that frontier models don't need. This scaffolding can stack on top of native reasoning and use unnecessary tokens.
  • Stale examples. Few-shot examples tuned to an older model's failure modes can teach a frontier model to imitate long reasoning chains on requests that don't need them.
  • Contradictory rules. Frontier models are better at instruction following. Contradictory instructions ("always refund within policy" vs. "never issue refunds without escalation") can be followed more literally by frontier models, resulting in degraded performance.
  • Dated configuration. Settings written for an older Claude generation (e.g., manual thinking budgets) can be rejected by the Claude Platform when upgrading to frontier models.

How to fix it

We've updated the claude-api skill with a new command that watches out for these anti-patterns. In Claude Code, run /claude-api prompt-audit against your prompts, skills, or tool descriptions. The audit covers anything in your working directory, including application code that calls the Claude API and Claude Code's own configuration (e.g., CLAUDE.md or skills).

For example, we tested a model migration from Opus 4.8 to Opus 5.5 on a customer support benchmark. We started from a clean prompt and planted one anti-pattern at a time (a retired thinking setting, a pair of contradictory refund rules, a manual scratchpad, "verify twice", "be maximally thorough", and a mandatory six-step procedure), giving six legacy prompts.

We ran each on Opus 4.8, on Opus 5.5 with only the model ID changed, and on Opus 5.5 after running /claude-api prompt-audit once per prompt (Figure 3 shows the average across the six).

Figure 3 | The effect of prompting anti-patterns during model migration from Opus 4.8 to Opus 5.5.

The migration from Opus 4.8 to Opus 5.5 reduces cost by around 18%. This is because the Opus 5.5 input tokens and prompt cache reads are cheaper than Opus 4.8.

With Opus 5, verification rituals ("verify twice") use unnecessary tokens by duplicating order lookup on every refund. Emphasis boosters ("be maximally thorough") became dozens of unneeded knowledge-base searches.

Running /claude-api prompt-audit removed the anti-patterns, decreasing costs by an additional 9%. Cost dropped because extra tool calls and duplicated reasoning were eliminated. Accuracy rose by around 2 percentage points for three reasons. The retired thinking setting made the API reject every routing request outright. The contradictory refund rules led Opus 5.5 to withhold four refunds it owed while it asked the customer to confirm. And the manual scratchpad collided with Opus 5.5's built-in thinking: on three tickets it wrote the tool call inside its reasoning and never executed it.

Effort

Effort tells Claude “how hard to work.” At low effort Claude generally reaches conclusions faster. At high effort, Claude deliberates, verifies, and explores alternatives before answering.

Cost-versus-performance across effort levels on a single model can vary. For example, Claude Fable 5 scores 11.5% at low effort for $5.35 per task on FrontierCode Diamond (the hardest 50 tasks). At max effort, Fable 5 gets 30.9% for $19.00 per task; changing effort raises the score about 2.7x (+19 points) for about 3.5x the cost (Figure 4).

On Claude Fable 5.1, Humanity's Last Exam (without tools) shows a steep curve with a diminishing last step. It scores about 53% at low effort for about $0.30 per question and about 61% at max effort for about $2.23; the last step up to max adds about half a point for 46% more cost. The gain inside the benchmark's run-to-run noise, so you pay more for no measurable gain.

Figure 4. Fable 5 performance vs cost across effort levels on FrontierCode Diamond.

Effort can be miscalibrated in either direction:

  • Assuming higher is always better. High effort can cause over-thinking. Claude spends more time deliberating than the task warrants, which adds cost / latency and can degrade answer quality. Deliberation only helps while there's still evidence to find.
  • Biasing to low effort. Set too low, Claude stops before it has enough evidence. It makes fewer tool calls, so it may answer from the first search result instead of the third. It thinks less on hard steps and skips the check it would normally run on its own. The answer looks finished, but it's built on partial information.

How to fix it

There are some useful ways to calibrate effort:

  • Test stronger models at lower effort. A stronger model at low effort can be cheaper than a weaker model working hard (high effort). For example, on CursorBench 3.2, Claude Fable 5.1 at low effort matches the performance of Fable 5 at high effort at a third of the cost (Figure 5). Two things make the newer model cheaper: at low effort it does less work per task, and Fable 5.1's prompt-cache reads are priced at $0.25 per million tokens versus $1.00 for Fable 5. Even at Fable 5's prices, Fable 5.1 at low effort would cost about 40% less.
Figure 5. Fable 5 vs. Fable 5.1 across effort levels on CursorBench 3.2.
  • Understand your task shape. Measuring application performance across a sweep of effort levels is a useful way to understand the cost-performance tradeoff for your particular task. On a non-saturated evaluation, a flat performance-cost curve across effort levels suggests that the task is not bound by thinking compute; increasing effort is not beneficial.

This calibration often involves running an evaluation across models and effort levels. In Claude Code, /claude-api hillclimb performs this search for you: it splits your evaluation into train and test sets, proposes configuration changes, and reads failing train examples to fix what it finds.

We ran it on a customer support benchmark, starting from Opus 4.8 at its default (high) effort. The hillclimber first tried Opus 5 at low effort, applying prompt-audit to remove mandatory tool-call rituals, scratchpad steps, and contradictory rules. That cleared the Opus 4.8 baseline at 98.9% train accuracy and cut cost to 2.6 cents per ticket.

Figure 6. Hillclimbing improves cost and performance by updating model choice, effort, and prompt.

It then stepped down to Sonnet 5 at low effort, which was cheaper still at 1 cent per ticket, but accuracy fell to 88.9%. Reading the failing train tickets, Claude added routing rules and a refund-cap cross-reference to the prompt, bringing Sonnet 5 back to 98.9% at the same cost.

On the 14 held-out tickets the search never saw, the final configuration scored 90.5% against the original setup's 78.6%, at about one fifth the cost.

Automating cost reduction

Prompt caching, instructions, and effort are common levers for reducing cost. Our documentation covers even more. To run a holistic cost audit of application code that uses the Claude API, we've added /claude-api cost-optimize: it profiles where your spend goes, applies cost reductions, and, if you provide an evaluation, shows how savings trade off with performance.

cost-optimize starts by finding where your tokens go: from your organization's usage and cost reports if you have a Claude Admin API key, from the usage object on each API response if your application logs it, or, failing both, by reading your request-building code and estimating.

It then ranks the available savings, starting with prompt caching, trimming what each request carries (including a prompt-audit), bounding output, and batching unattended work. If you supply an evaluation, it goes further and computes cost and performance across effort levels and model choices.

We ran this on four public benchmarks, starting with Opus 5.5 as a baseline (Figure 7):

  • LegalBench (~67% lower cost): cost-optimize finds an opportunity to cache part of the prompt, sets low effort, and processes tasks via the lower cost Batch API. Thinking tokens dropped by ~84%, accuracy moved by less than a point, and cost dropped by ~67%.
  • tau2-bench retail (~73% lower cost): cost-optimize found that ~93% of the prompt could be cached, reducing spend by ~73% with no change in the pass rate.
  • OfficeQA Pro (~72% lower cost): cost-optimize applied the Batch API and trimmed oversized documents to their most relevant sections, reducing cost by ~72% with no significant change in the score.
  • SWE-bench Verified (~24% lower cost): cost-optimize found that prompt caching was already applied, so savings came from setting effort to medium and constraining the agent's output to a few concise sentences. Together, these reduced cost ~24%.
Figure 7 | Cost and performance change across benchmarks with /claude-api cost-optimize.

Getting started

Start with /claude-api prompt-audit when you've migrated to a frontier Claude model and want to check your existing prompts against it. It scans the prompts, skills, and tool descriptions in your working directory. This can be application code that calls the Claude API or Claude Code's configuration (CLAUDE.md, skills). It removes common anti-patterns that hobble frontier models.

Reach for /claude-api cost-optimize when your application uses the Claude API and you want a cost audit. It profiles token spend and then tests different levers: it applies prompt-audit, but also checks for ways to lower cost via prompt caching, batching unattended work, or bounding output. If you provide an evaluation, it measures the effort and model selection trade-offs.

Finally, use /claude-api hillclimb for an iterative search over cost and performance. Given an evaluation, Claude splits it into train and test sets, then proposes updates to your application that aim to reduce cost while maintaining baseline performance. Claude reads the failing train cases to guide the search, and the final configuration is scored on the held-out test set.

To learn more:

  • See our documentation, here
  • See our cookbook, here

Transform how your organization operates with Claude

Get the developer newsletter

Product updates, how-tos, community spotlights, and more. Delivered monthly to your inbox.

Please provide your email address if you'd like to receive our monthly developer newsletter. You can unsubscribe at any time.