Claude takes research to new places

Claude can now conduct in-depth Research by searching across the web and your Google Workspace to deliver comprehensive answers in minutes.

  • Product Claude apps
  • Date April 15, 2025
  • Reading time 6 min
  • Share

Editor's note: Mentions of Max in this post from before October 30, 2026 include what are now the Max and Ultra plans.

Earlier this year, we introduced our vision for Claude as your collaborative partner that delivers hours of work in minutes. In line with this vision, we’re continuing to expand the context that Claude has access to, as well as the kinds of outputs you can generate with Claude to support your personal and professional work.

Today, we’re introducing two new capabilities that make Claude a more informed and capable collaborator — Research and a Google Workspace integration that connects your email, calendar, and documents to Claude. With Research, Claude can search across both your internal work context and the web to help you make decisions and take action faster than before.

Research

Research transforms how Claude finds and reasons with information. Claude operates agentically, conducting multiple searches that build on each other while determining exactly what to investigate next. It explores different angles of your question automatically and works through open questions systematically. This approach delivers thorough answers, complete with easy-to-check citations so you can trust Claude's findings.

Research delivers high-quality, comprehensive answers in minutes, making it practical for the multiple research tasks you tackle throughout your workday. It's this balance of speed and quality that sets it apart.

Google Workspace

Claude now integrates with Gmail and Calendar, in addition to Google Docs – helping it gain deeper insight into your work context. By connecting Google Workspace, Claude can securely search emails, review documents, and see your calendar commitments – eliminating the need to manually upload files or repeatedly provide context about your work and schedule.

A product screenshot of Claude interacting with Google Workspace

Ask Claude to pull together meeting notes from last week, identify action items from follow-up email threads, and search relevant documents for additional context. Claude brings these insights directly to you, eliminating hours of manual work and letting you focus on strategic planning instead of information gathering. Claude will provide inline citations that you can use to verify the source, so that you can trust Claude is working from the most recent context.

Google Drive suggestion chips on the Claude home page

Using Research with Google Workspace:

  • Marketing teams can plan for product launches faster by having Claude gather competitive intelligence from the web while pulling relevant product specs, positioning, and strategy documents to create comprehensive launch plans.
  • Sales teams can prepare for client meetings more efficiently by having Claude search through correspondence history, calendar invitations with meeting notes, and the latest updates about the prospect's company to create detailed briefing documents.
  • Engineers can create technical solutions that integrate with existing systems by having Claude analyze design documents and system specifications alongside external API documentation, implementation patterns, and security best practices.
  • University students can learn new topics by working with Claude to analyze learning materials and notes from past courses, while searching for the latest academic research, interactive learning resources, and expert explanations to create personalized study plans.
  • Parents can streamline personal organization by having Claude scan emails and calendar events to highlight important commitments, while searching the web for updated school calendars, local community events, and weather forecasts that might affect family plans.

Google Docs cataloging

In addition to Research and Google Workspace, Claude Enterprise administrators can activate cataloging to improve Claude’s retrieval quality and accuracy. When cataloging is enabled, Claude leverages a specialized index of your organization’s documents to find the information you need—even when it's buried in lengthy documents or scattered across multiple files.

This technology utilizes secure retrieval augmented generation techniques to enable Claude to search across your document ecosystem, without requiring you to specify exact files. With enterprise-grade security that keeps your data within your control, Claude maintains the confidentiality of your organization's knowledge while delivering precise answers.

Getting started

This is just the beginning of updates to make Claude an even better collaborator. In the coming weeks, we'll expand the range of content sources available and the ability for Claude to do research in more depth.

Research is now available in early beta for Max, Team, and Enterprise plans in the United States, Japan, and Brazil. Simply toggle on the Research setting in chat.

Web search, which launched in the United States in March, is now available in Brazil and Japan and is automatically enabled for paid plans in these regions. Claude for Work administrators must enable web search for your organization in settings.

The Google Workspace integration is available in beta to all paid users in profile settings. Team and Enterprise plan admins must enable Google Workspace access domain-wide before individual users connect their accounts. Claude Enterprise plan admins can enable Google Docs cataloging for the entire organization.

Transform how your organization operates with Claude

Get the developer newsletter

Product updates, how-tos, community spotlights, and more. Delivered monthly to your inbox.

Please provide your email address if you'd like to receive our monthly developer newsletter. By submitting, you acknowledge the Anthropic Privacy Policy(opens in new tab) and can unsubscribe at any time.