Run Claude Code sessions on your own compute

  • ProductClaude Code
  • DateAugust 6, 2026
  • Reading time2 min
  • Share

Now in public beta, self-hosted environments let you run Claude Code sessions on your own infrastructure. Start a session from the web, mobile, desktop, or a routine, and it runs inside your network, next to your internal services, toolchains, and security controls, rather than on Anthropic-hosted infrastructure.

For most enterprises, we strongly recommend our hosted offering for operational simplicity with no infrastructure to run or maintain. Self-hosted environments are for teams whose network, tooling, or compliance requirements call for keeping agent execution on infrastructure they control. If you go this route, plan to staff engineering to own setup and ongoing maintenance.

Why self-host

We saw organizations in our preview program adopt self-hosted environments for a few key reasons:

  • Network access: sessions run inside your network and can reach internal services, databases, and registries without exposing them to the public internet
  • Customizability: pre-install compilers, SDKs, and internal CLIs in your environment so every session starts ready to build
  • Compliance: source code and build artifacts stay on infrastructure you control

Data stays on your infrastructure

Repository checkouts, build artifacts, secrets, and any files a session creates or modifies all stay on infrastructure you provision.

The conversation itself, including prompts, responses, and tool results (which can include code that Claude reads), is sent to Anthropic for inference, and the session transcript is stored so a session can be picked up from any surface.

How it works

When using self-hosted environments, you deploy a set of runners. These long-lived processes pick up sessions and start a Claude Code process for each session. Runners come in two modes.

  1. Fixed: you keep a set number running and sessions are distributed across them.
  2. On-demand: an orchestrator watches for queued sessions, starts a runner as sessions arrive, and stops them when work finishes so capacity tracks demand.

Runners can serve more than one session, but each session runs in its own checkout, so work stays isolated between developers and accounts. Sessions from every supported surface route to the same environment, so you set it up once and it works wherever your team starts a session.

Note: Self-hosted environments differ from Remote Control, which lets developers continue sessions running on their own machines from a phone or browser. Sessions using Remote Control end when that machine stops running the session and are tied to the user who ran claude, whereas self-hosted environments run sessions on shared infrastructure your platform team operates and can be used by any user.

Getting started

Self-hosted environments are available in public beta to organizations on Claude Team and Enterprise plans. They are off by default and not available for organizations using ZDR.

Plan on a platform, developer experience, or developer productivity team owning setup and ongoing operation, including building and maintaining the runner image, updating runners, and running the orchestrator if you use on-demand mode.

See the documentation to learn more. Share feedback via GitHub or through your Anthropic account team.

Transform how your organization operates with Claude

Get the developer newsletter

Product updates, how-tos, community spotlights, and more. Delivered monthly to your inbox.

Please provide your email address if you'd like to receive our monthly developer newsletter. You can unsubscribe at any time.

Self-hosted environments for Claude Code | Claude by Anthropic