Run Claude on premises via AWS AI Factories
Access Claude’s family of models in your own data center, on infrastructure built and operated by AWS.
Claude via AWS AI Factories is now available, allowing enterprises to run Claude in their own data center, on a dedicated deployment that AWS builds and operates.* With AWS AI Factories, customers provide the data center space, power, and cooling, and AWS holds the deployment to the same security and operational standards as any AWS Region. Claude is served through Amazon Bedrock inside the AWS AI Factory, with inference running entirely on AI infrastructure in the customer's own data center, so inputs and outputs stay on premises.
Built for regulated and sovereign workloads
Customers across industries want to run the most capable AI models in their own data centers. Some need dedicated compute, while others are working in a highly regulated industry or under strict data sovereignty laws that require keeping data on premises. Chip makers protecting sensitive IP, trading firms running a proprietary strategy, and national agencies that need sovereign infrastructure for cyber defense could all benefit from running Claude on critical workloads. But standing up the required AI infrastructure requires specialized expertise, years of effort, and adds ongoing operational complexity.
Claude via AWS AI Factories removes these barriers, so you can:
- Access Claude's latest models: Build agents and applications with Claude Opus, Claude Sonnet, and Claude Haiku models. Access to Claude Fable models will vary by geography. New models will be available in your AI Factory when they launch in AWS Regions, with the same Bedrock capabilities and APIs.
- Keep sensitive data on premises: Inference runs entirely on infrastructure in your data center, with prompts and outputs staying in your own environment. Anthropic’s Enterprise Frontier Safeguards (in public beta) will be available.
- Let AWS handle the infrastructure: AWS deploys and operates your AI infrastructure, and you and AWS jointly agree on operator nationality and security clearance. Once live, your AI Factory connects to the AWS services, tools, and data pipelines you already use.
“At Akbank, we see significant potential for Claude running on AWS in our data centers to create value across our business by helping our teams resolve customer requests faster and better manage risk. Like other banks in Türkiye, Akbank operates under strict local regulations on where its systems and data must reside. We see AWS AI Factories as an important opportunity to build the sovereign infrastructure we need in Türkiye to help shape the future of AI-powered banking in our region.”
“Law firms in Brazil face strict professional confidentiality obligations and data protection rules, so many need sensitive client data to stay within their own data centers. At Forlex, we build AI for the legal sector, where our customers’ most confidential information has to stay under strict control. AWS’s expertise in deploying and operating AI Factories makes it a natural next step in our partnership, letting us scale with confidence and bring frontier AI like Claude to high-stakes legal work without compromising data sovereignty.”
Get started
Claude via AWS AI Factories is available in approved geographies. Contact your Anthropic account team about using Claude via AWS AI Factories for workloads where regulatory, security, or data sovereignty rules require data to stay in your data center.
*Amazon is an investor in Anthropic.