Running an AI-native engineering org

At Code w/ Claude SF 2026, Director of Engineering for Claude Code and Claude Cowork Fiona Fung walked through how the team’s processes and structure changed once agentic coding became the default way of working.

For years, engineering bandwidth was the expensive part of building applications. Every process we used to have around software planning and shipping, first waterfall and then agile, was built around that cost.

I started my career in the early 2000s working on Visual Studio. In those days we shipped software on CD-ROMs with hard manufacturing deadlines. Once we could distribute software online, we began increasing to shipping updates continuously. Now we’re changing the way we work again, this time around the time and people it takes to write software.

On the Claude Code team, writing code, writing tests, and refactoring rarely slows us down anymore. But the bottlenecks didn’t go away when agentic coding took away the actual need to type code. Verification, code review, and security took their place.

We can all generate a lot of code really fast now, but this also brings up new questions: Is this code correct? How is it maintained? And one of the top questions I get from fellow engineering leaders: “How are humans keeping up with how you’re doing code reviews?”

The processes that quietly stopped working

We all put processes in place for a reason, to close a gap or make something work better. But when that gap no longer exists and those processes become obsolete, they rarely go away on their own. When the Claude Code team began using agentic coding as our default way of working, a lot of our existing processes stopped working. Here are the norms we rewrote, and why.

Planning: shift roadmaps to just in time

The old norm was to spend a lot more time pre-planning because coding time was expensive. When I first joined the Claude Code team, we wrote a pretty good six month roadmap, and then because of Claude Code, so many things changed that it was out of date by month three.

Engineering speed and throughput is different now, so the way we plan sprints has changed. I call it just-in-time (JIT) planning, almost like JIT compiling: how do you do just the right amount at the right time? Our planning ritual shifted away from design docs toward discussions in PRs or prototypes. The space moves fast so we don’t do a lot of product reviews. Our process now is let's prototype, get a lot of internal users on it, and start acting on their feedback.

Context gathering: ask Claude, not the author

When engineers wrote code, the first step to getting an answer to most questions was to find the person who wrote the code. Now, since all our PRs are assisted by Claude, "Who made this change?" is no longer sufficient. Our new norm is to go a level deeper: what do you actually need to know? For instance: Are you looking for who caused a regression? An expert to answer a customer question? Or context on a decision? You ask Claude that question, and consider whether Claude can answer it directly, also with more data and context.

On the Claude Code team, no matter what that question is, our process is to also ask “Is there a way to automate it?” For example, having Claude summarize customer feedback channels every morning went from a ritual I did manually with my coffee to something I just have running automatically in the background.

Code review: trust but verify

We use Code Review heavily. Claude handles all the style and linting, PR feedback requests, catching bugs and fixing them before a full commit, and adding tests. Where we still definitely want a human is expertise.

The new norm is human review where it matters: for legal review, I always want my legal partner involved in risk tolerance. For trust boundaries and security-sensitive code, I want the domain experts. Product managers and designers also need to be involved with product sense and taste.

It’s important to continually evaluate, though, because the right balance of trust vs. verify will keep changing as the models improve. What you need humans for today might look different with the next model.

Team makeup: blurring roles

Claude and AI have reshaped roles across the team. Our PMs code a lot now, which is fun to see. With Claude, you have nontraditional coders now being able to do more engineering, and you have engineers who take on things like content and design, work that were traditionally not on the technical side.

On the Claude Code engineering team, I’ve indexed heavily on two profiles. One is creative builders with product sense: the dreamers who are deeply curious and passionate about shipping products that solve problems. The other one is engineers with deep systems expertise. For example, when I joined the team, I noticed we were missing experts with systems backgrounds and we needed that when building Claude Code on the Web, to ensure we can run Claude everywhere.

What I index on less, on the other hand, is raw throughput; the models handle that. The more important question is where you still need human expertise, and that’s where I’d focus.

BeforeAfter
PlanningSix-month product roadmaps.Just-in-time (JIT) planning: prototype, put internal users on it, and act on their feedback.
Context gatheringFind the person who wrote the code and ask them.Ask Claude first. Then ask whether what you are asking about can be automated.
Code reviewHumans review everything.Claude handles style, bugs, and tests. Humans review where domain expertise is important.
Team makeupFixed roles: engineers write code, PMs plan, designers design.Roles blur: PMs prototype, engineers take on design and context. Hire for creative builders and deep systems expertise.

How we rolled out our new norms

As these norms changed, some aspects were mandated as team principles and others we let small sub-teams (pods) figure out on their own. There is a set of the Claude Code core team principles that are non-negotiable “must dos”:

  • Relentlessly dogfood your product: Every Claude Code team member, including cross-functional partners, uses Claude Code (and also Claude Cowork). We’re always thinking of ways to get Claude to help us do our work faster, and more efficiently.
  • Keep the team flat as possible. When I joined Claude Code I wanted every manager to start out as an IC first, learn how to be an effective engineer on the team by shipping, and really live through and understand what it’s like to be an engineer at Anthropic. We have one overall team mission on Claude Code and Claude Cowork. Managers support pods of work while keeping the team agile so people can move to where the work is.
  • Don’t hesitate to kill processes that no longer work: Finally, we relentlessly question why we do things the way we do. When something doesn’t make sense anymore, team members have explicit permission to question and kill old processes.

Within these few rules, though, each pod has a lot of agency. They have room to adapt how they use Claude to do triage, how they run any planning rituals or standups, and which workflows get “Claudified” first.

How to know your new processes are sticking

Here are three numbers every engineering leader should start tracking now as they roll out changes.

  • Onboarding ramp time goes down: How soon can an engineer, a designer, or a PM start being effective? On our team this is much faster than a year ago, and engineers ship real code now within their first week.
  • PR cycle time goes down: This one's interesting to dig into because it might help you identify where your pipeline is struggling to scale. As we’re generating so much more code, sometimes build systems and continuous integration (CI) may struggle to keep up.
  • Claude-assisted commits going up: For us, by default, every commit is Claude-assisted. I don't think I've seen a non-Claude-assisted commit in the last four months.

On the third bullet, don't confuse throughput with success. Throughput is one metric, but the real metric is measuring the thing you're trying to solve. With the right alignment, throughput can help you solve problems faster.

Getting started

If I were to leave you with one thing: pick your noisiest workflow. That could be your most expensive workflow, the one you might be dreading, or that your team doesn't look forward to. And ask: is it still serving its purpose? If so, can you automate it?

I was once on a team that had an expensive weekly review, with a large number of people in a meeting room. I noticed everybody was on their laptops except when it was their time to give a status report. They would pop their head up, say the status, and go back down to their laptops. I asked one simple question: “Why are we having this meeting again? It seems like an expensive use of our time.” And just that one question made everyone realize it wasn’t needed. So we canceled it.

So, ask yourself: what's one piece of your engineering workflow that you might consider automating or even dropping altogether?

‍

Transform how your organization operates with Claude

Get the developer newsletter

Product updates, how-tos, community spotlights, and more. Delivered monthly to your inbox.

Please provide your email address if you'd like to receive our monthly developer newsletter. By submitting, you acknowledge the Anthropic Privacy Policy(opens in new tab) and can unsubscribe at any time.