Bringing Salesforce into Claude

Sellers can now research companies, prep for calls, review pipeline, and draft CRM updates with our new Salesforce in Claude plugin.

Today we are releasing Salesforce in Claude in beta, a plugin built with Salesforce that brings a seller’s accounts, opportunities, and pipeline into Claude under their existing Salesforce permissions. It includes 37 skills for the work account executives do daily, including account research, call prep, pipeline review, and CRM updates.

Sellers often spend hours of their day on meeting prep or follow-up work from customer meetings by manually assembling information scattered across Salesforce, email, call recordings, and Slack. With the new plugin, Claude does that administrative work and updates Salesforce once the seller approves.

The plugin also has two connectors that enable sellers to begin using it once an admin connects Salesforce and they sign in. With the Salesforce connector, Claude can read Salesforce data and act on it: summarize an account’s history, update opportunities, log calls or create follow-up tasks. The Slack connector covers deal-channel summaries and account-team threads that the skills can read and write. When sellers use the plugin for the first time, a setup skill identifies their tools and connectors and creates a Claude Artifact tailored to their role and book of business.

How sellers can use Salesforce in Claude today

Start the day with a brief. Each morning Claude delivers a personalized brief that includes the day’s meetings, deals closing soon, at-risk opportunities, and unread threads that need a reply. Once scheduled, it runs in the background and can be accessed anywhere with Claude, including on the go with the Claude app. From the brief, sellers can tell Claude to push a close date, change a stage or add a follow-up task, and Claude will make the update in Salesforce. On Fridays, the brief wraps the week and drafts an update for the seller’s manager.

Prep for a call. A seller can ask Claude to prep for their next meeting and it pulls the brief from Salesforce, Slack, and email: open opportunities and where each stands, what the account team discussed this week, unanswered threads, and questions still open from previous calls. If it finds stakeholders in those threads who aren’t in Salesforce yet, Claude adds them as contacts on the account.

Review a deal and build the close plan. Pointed at an opportunity, Claude scores the deal against the team’s methodology, considering qualification gaps, stakeholders they haven't met, and factors putting the close date at risk. Ask it to keep going and it drafts the business case and a dated mutual close plan, fills in the qualification fields, and adds the missing stakeholders as contact roles. All this is saved to the opportunity once it’s been approved.

End every meeting with Salesforce updated. After each call, Claude turns the transcript or the seller’s notes into a follow-up email, a summary for the deal channel in Slack, and drafts opportunity updates like next steps, stage, and close date, for the seller to review.

Review pipeline and share forecasts. A seller can ask for a pipeline view and Claude builds an interactive dashboard showing coverage by stage, deals most likely to slip and why, and drill-down by account. From the dashboard, a seller can tell Claude to move a close date or change a stage, and Claude updates the record in Salesforce. Dashboards can be shared with leadership or the team, and Claude can draft the forecast narrative in the format leadership expects. Sales leaders can run the same views across the team.

Built on an organization’s existing permissions
Salesforce remains as the system of record. Sellers sign in with their Salesforce credentials and Claude reads only what their permissions allow. By default, Claude asks the seller to approve each proposed change before it’s written. On Team and Enterprise plans, we don’t train our models on your data by default.

Admins connect Salesforce once for the organization and choose which groups get the plugin.

How sales teams use Salesforce in Claude

Anthropic customers GitLab, Siemens, and Legora have deployed Salesforce in Claude to their organizations, and 14,000 Salesforce sellers use it in their work. Here’s what they’ve told us about using Salesforce in Claude:

ā€œWith Salesforce in Claude, our sellers turn live data into meeting briefings in seconds instead of hours. As our sales team grows, every new rep starts with a full picture of the law firms we serve.ā€
David EcksteinChief Financial Officer, Legora
ā€œWith Salesforce in Claude, sellers can start the day with the pipeline review already done and the account history already there. That time goes straight back into customer conversations.ā€
Alexa VignonePresident and Chief Revenue Officer, Salesforce

Getting started

Salesforce in Claude is available in beta on all paid Claude plans. The Salesforce MCP is available to install directly through the marketplace today. To install the plugin, admins can request access through AgentExchange and connect Salesforce once for their entire organization. For admins, we have a setup guide with instructions on how to turn this on for your org. For sales leaders, we have a guide on running an effective sales organization with Claude.

Transform how your organization operates with Claude

Get the developer newsletter

Product updates, how-tos, community spotlights, and more. Delivered monthly to your inbox.

Please provide your email address if you'd like to receive our monthly developer newsletter. You can unsubscribe at any time.