Salesforce’s Meir Amiel on why safeguards belong in architecture

Salesforce's Chief Trust and Infrastructure Officer on protecting more than two decades of customer trust, and the questions security leaders should ask before running frontier AI.

  • Category Perspectives
  • Date December 18, 2026
  • Reading time 6 min
  • Share

Salesforce connects companies to their customers across sales, service, marketing, commerce, and more. Meir Amiel, the company’s President and Chief Trust and Infrastructure Officer, is responsible for the trust and infrastructure foundations those customers rely on every day: availability, security, governance, and compliance. Salesforce and Anthropic’s security teams have worked closely together on new security and privacy capabilities intended to make frontier AI more practical for enterprise use.

We spoke with Amiel about what Salesforce needed from safeguards for frontier models, how automated review in Claude’s Enterprise Frontier Safeguards (opens in new tab) will handle customer data, and the questions he'd ask any AI provider.

How do more capable models change what you need from the systems around them?

These models have become more capable. But as their capabilities increase, the bar for the surrounding system has to rise too. Security, privacy, and controls need to be built into the architecture from the beginning.

Why did Salesforce work with Anthropic on safeguards for frontier models?

Our customers have trusted us with their data for more than two decades. That experience is exactly why we wanted to help think this through with Anthropic rather than wait on the sidelines.

We need safeguards against the most serious risks that come with frontier models. But we also have to protect what our customers are accountable for every day: the privacy of their data, their regulatory obligations, and their ability to run, audit, and attest to their own controls. We didn't want to solve one problem by creating another. The architecture has to deliver both at equal weight.

What’s different about Enterprise Frontier Safeguards?

We're part of the Enterprise Frontier Safeguards private beta, and what's encouraging to me is that we’ve been able to work together on security and privacy capabilities at the architecture level, not just the policy level.

One good example is automated review. The review is designed to be machine-only and ephemeral. Customer content is analyzed in memory for the task and isn’t retained by the review system. What comes out is intentionally limited to defined findings and operational signals, not customer content.

That's meaningful progress toward the kind of architecture enterprises need: advancing safety while preserving customer privacy and control. There's still more work to do to meet the full trust expectations of some organizations, but this is an important step forward.

Why prioritize safeguards right now?

Everyone sees the generational potential of AI and the value it can create for their organizations, so they're going to find ways to use it. If we don't give customers a trusted path, they'll find their own. And that's where mistakes can introduce real security, privacy, and compliance risks.

That’s why trust has to be built in at the foundational layer, not added after the fact. We need to give organizations a secure, governed way to use AI from the start, so they can capture the upside without introducing unnecessary risk.

What would you tell other security leaders weighing frontier AI right now?

Don't stop at the policy level. Dig into the architecture and ask the hard questions. Ask who holds the keys, where the data actually lives, whether an operator can get into a running system without you knowing, and what happens if the software itself fails or is compromised.

Safety monitoring matters, but how you build it matters just as much. You have to ask what data is being analyzed, who can access it, what gets retained, what comes out of that review, and where those signals ultimately live. The goal should be to strengthen safeguards without giving up the privacy and control enterprises expect.

What do you want to make possible next?

What excites me is what this will make possible for customers. There are still workloads organizations are understandably hesitant to bring to frontier AI because the data is highly sensitive, the environment is regulated, or their trust requirements are especially high. The opportunity now is to keep raising the trust bar across security, privacy, governance, and customer control, so more organizations can use these capabilities safely and with confidence.

There’s still more work to do, but this is the direction we need to keep pushing: raising the bar across security, privacy, governance, and customer control so organizations can use these capabilities with confidence. Our customers have trusted us with their data for more than two decades. As the stakes get higher, our responsibility is to keep earning that trust.

Learn more about Enterprise Frontier Safeguards (opens in new tab), now in public beta.

Salesforce Ventures is an investor in Anthropic.

Transform how your organization operates with Claude

Get the developer newsletter

Product updates, how-tos, community spotlights, and more. Delivered monthly to your inbox.

Please provide your email address if you'd like to receive our monthly developer newsletter. By submitting, you acknowledge the Anthropic Privacy Policy(opens in new tab) and can unsubscribe at any time.