Operate Claude Managed Agents inside your security perimeter

Introducing self-hosted Claude Managed Agents. Now you can run agents in your own environment, whether that’s in your own cloud or on-premise. You host the agents, credentials, and session history, and choose where requests to Claude are sent.

  • Product Claude Platform, Claude Managed Agents
  • Date November 12, 2026
  • Reading time 5 min
  • Share

Self-hosted Claude Managed Agents is now available in private beta. Developers can build agents that work directly in their company's code and internal systems, and run those agents in their own environment.

Self-hosting is a new way to run Managed Agents, a suite of composable APIs for building and deploying autonomous agents. Managed Agents provides the agent harness, sandboxes, credential handling, and session history to get long-running agents into production.

Run your agent control plane in your own environment

We first launched Managed Agents as a hosted service on the Claude Platform, where Anthropic runs the infrastructure for you. For teams who needed their code to stay in their own environment, we added self-hosted sandboxes.

Since then, agents have become more capable and are taking on more critical work, like fixing broken builds, testing releases, triaging alerts, and working through your bug backlog. They run unattended on your code and need access to your internal systems. For agents with that level of access, some teams want the whole service in their own environment, not just the sandbox. Until now, that meant building the platform themselves.

With self-hosted Managed Agents, every part of the service runs in your own cloud or on-premise, including the harness, sandboxes, credentials, and session history. You operate the Managed Agents server, its database, and the workers where agents run their shell and file tools. Model requests go where you choose, whether that's Anthropic directly, your cloud provider (Amazon Bedrock, Google's Agent Platform, or Microsoft Foundry), or your own gateway. Your developers still build agents with the same core APIs as the hosted Managed Agents service.

Session history is stored in your own database. If your organization has zero data retention (ZDR) in place with Anthropic, it applies to the requests sent to Claude in the same way as any other Messages API call.

Diagram 1: self-hosted Claude Managed Agents

Designed for agent security

When an agent runs unattended inside your code and systems, you can't rely on a person checking every step, so the limits have to be built into the system itself. That's why agent security starts with architecture, and why we designed Managed Agents around four principles. These principles apply whether Anthropic hosts everything, you host just the sandbox, or you host the whole service.

The brain and the hands are split

The harness (the brain) calls Claude, and the sandbox (the hands) is where the agent's code runs. They are kept separate by design. The agent's code runs in the sandbox, while the agent loop, session history, and vault secrets stay outside it. Separating them also means an agent doesn't depend on one sandbox surviving its whole run, sandboxes start only when a tool needs them, and session history lives outside the sandbox as an event log.

Credentials stay out of the sandbox

Vaults are designed to keep credentials out of the sandbox. For MCP tools and supported API calls, a proxy outside the sandbox adds the credential to the request. With self-hosted Managed Agents, you can also store credentials in your own secrets manager.

Network access can be limited

You can limit each environment to a list of allowed hosts, and requests to any other host are blocked. For an agent that fixes broken builds, that list might be just your git host and your package registry. When you host the sandbox yourself, you set the same limits in your own firewall.

Every session leaves a full record

Managed Agents keeps a record of every step an agent took, including the tool calls it made and what came back. The record exports over OpenTelemetry, so you can send it to the monitoring tools you already use and review agent activity alongside the rest of your systems.

Get started

Self-hosted Claude Managed Agents is now available in private beta. Contact your Anthropic account team to request access, or read the docs to learn more.

Transform how your organization operates with Claude

Get the developer newsletter

Product updates, how-tos, community spotlights, and more. Delivered monthly to your inbox.

Please provide your email address if you'd like to receive our monthly developer newsletter. You can unsubscribe at any time.