Self-service data analytics in Slack: how Anthropic deploys Claude Tag for ad-hoc questions

  • ProductClaude Tag
  • AuthorsClement Peng , Lily Zhao
  • DateAugust 13, 2026
  • Reading time2 min
  • Share

In our previous post, we described how we enabled Claude to answer data analytics questions with ~95% accuracy through three primary artifacts:

  • A governed semantic layer;
  • A set of skill files that encode our analytical conventions; and
  • An evaluation suite to measure performance.

That post focused on Claude Code (the primary development surface for our data scientists and data engineers), and best practices for improving agentic accuracy.

This post discusses how the data team at Anthropic applies that foundation to where the rest of the company works using Claude Tag (public beta), which is the foundation for our data analytics agent in Slack. Anyone can ask it data-related questions and receive answers backed by the same governed definitions analysts use.

Fictional recreation of a Claude Tag conversation for illustrative purposes. Details, names, and tools are not real.

Best practices for deploying a data analytics agent in Slack

Getting an agent to be accurate and getting it deployed where non-analysts can use it turned out to be quite different motions. We won’t rehash our recommendations on accuracy from our prior post as they’re still applicable here.

Rather, we’ll cover our five most important learnings over the past year for how to deploy a data analytics agent in Slack and how you should think about distribution, permissions, freshness, and observability.

Refresh skills as often as you refresh your data models

You can teach Claude how to do a task aligned with your style and requirements using a skill, which is a markdown file with natural language instructions and files Claude can reference when needed.

The single most important architectural decision we made was to treat skill files as served content, refreshed continuously, rather than something shipped once and forgotten.

Data models can change several times a day. For example, a column gets renamed, a metric definition is corrected, or a table is deprecated. Every one of those changes needs to land in a skill file in relatively short order. If Claude is reading last Tuesday's copy of the skill, it gives last Tuesday's wrong answer with full confidence.

This tendency can be especially damaging since the data consumer is now completely separated from the context they need to judge the accuracy of the response. They aren’t looking at a dashboard with trend lines or associated metrics that can guide their “sniff test.” They may receive just a single data point or two in Slack, and if it's not data they look at regularly, they are likely to accept that confidently wrong answer.

To control this ever-changing environment, Claude Tag's runtime mounts our data repo's skills/ directory and re-reads it on every conversation. The skill files are just markdown on disk; the agent reads them the same way it would read any project file.

Give the agent skills beyond knowing what to query

Our initial instinct for deploying our data analytics agent using Claude Tag was to create a “knowledge skill,” which teaches Claude which tables to use and how our semantic layer is organized, and call it a day. We quickly determined that approach would provide correct numbers, but stop short of useful insights.

Most data consumers tend to ask open-ended and ambiguous questions like "what's driving this dip?" or "can you forecast where this lands at month-end?" or "show me this data as a funnel." Answering those requires the agent to know not just where the data is but how an analyst would work with it.

So alongside this knowledge skill, we mounted Claude Tag with additional analytics or runbook skills, including:

  • Forecasting: when and how to fit a simple trend, seasonality assumptions, and when to refuse because a series is too short or too noisy.
  • Cohort and retention analysis: standard cohort definitions, the retention curve template reported to leadership, and any gotchas (left-censoring, survivorship) that trip up naive implementations.
  • Funnel analysis: the canonical stage definitions for key product funnels, so "where are users dropping off in onboarding?" is consistent across responses.
  • Charting: visualization conventions like which chart type to use for which question, color palettes, and when a table is clearer than a plot.
  • Analytical writing: how to structure a finding (TL;DR first, number, mechanism, caveat), and the level of hedging that’s appropriate given the degree of confidence.

Every data team likely already has these conventions; they just usually live in someone's head and are only occasionally documented. Writing them down as skills ensures Claude applies them as consistently as your data scientist would.

Connect to business context, not just the warehouse

Even this combination of knowledge skills and runbook skills is not always enough to answer a question. When someone asks "why did sign-ups drop on Tuesday?", the answer often isn’t in the data model, but rather is frequently spread across Slack threads, incident trackers, release notes, and docs.

To account for these gaps, we wire Claude Tag into our internal knowledge index, which catalogs documents, discussions, and events across the company. When the agent sees a metric move, it can search that index for contemporaneous context: an incident opened that morning, a feature flag flipped, a competitor announcement someone shared in a channel.

The answer now would look like "sign-ups dropped 12% Tuesday: there was a payment-service incident open 9-11am that morning, and the dip is concentrated in the affected region."

If your organization has a knowledge graph, internal search, or even just well-organized incident and changelog feeds, connecting Claude Tag to them is the highest-leverage information you can add after the warehouse itself. You can also connect Claude Tag so it can read and get context from key channels across Slack.

Permission the service account deliberately

Claude Tag queries your warehouse as a service account, not as the human who asked the question. While that's the right design (since you don't want every Slack user requiring direct warehouse credentials), everyone who can mention the bot has the bot's data access. There is no per-user row-level security: what the service account can read, anyone in the channel can ask about.

We approach this in five ways (and we recommend taking this seriously as it’s easy to get wrong and hard to undo):

1. Scope the service account to governed data only. At Anthropic, Claude Tag's service account can read the semantic layer's output tables and the curated marts that feed them. It cannot read raw event streams, staging schemas, or anything in a personal sandbox. If a question requires data outside that boundary, the agent says so rather than guessing. That is also the right user experience because data outside the governed layer hasn't been validated.

2. Classify PII at the column level and deny the service account clearance. Governed data isn’t automatically PII safe data (e.g., a curated table can still carry an email address). We maintain a data catalog with column-level lineage, so every column’s origin and downstream flow is known. When new columns land, Claude scans them and flags likely PII candidates for human review. A human then applies the classification in the column’s metadata, and lineage propagates that label to derived tables. Given Claude Tag’s service account holds no PII clearance, the warehouse’s column-level access controls make any PII columns invisible to the agent. It can query the table, but the sensitive columns simply aren’t readable.

3. Document the connection path in the skill itself. Our warehouse skill has a dedicated section on how the agent connects (whether via CLI, direct API, or an MCP server) and exactly how authentication works for each path. This prosaic feature allows us to differentiate between the agent failing cleanly ("I can't reach the warehouse from this surface; here's why") versus failing confusingly (a query that silently runs against the wrong project, or an auth prompt relayed somewhere it shouldn't be). When the connection mechanics are in the skill, the agent can explain its own constraints.

4. Treat Claude’s channel membership as an access grant. Adding Claude Tag to a Slack channel is, in effect, granting that channel's members read access to whatever the agent can query. We made this explicit: Claude is added to a channel by a data-team member, and the data team owns the list of channels.

5. Label every query. For every warehouse query, Claude Tag carries labels identifying the surface, the conversation, and the requesting user (where Slack provides it). This doesn't enforce anything at query time, but it provides cost attribution and audit trails (you can determine who asked the question that scanned 4 TB after the fact).

Our general posture is that a data analytics agent in Slack is a shared read replica of your governed warehouse, and we try to scope it as such.

Instrument every answer

Determining whether the agent gave a sufficient answer is not something you can eyeball.

We log a structured event for every question Claude Tag handles. This includes:

  • Which skill files were loaded and at what version;
  • Whether the user reacted with 👍/ 👎 or replied with a correction; and
  • Any open data quality warnings on the tables it touched. We also surface any data quality warnings in the answer's footer, so a stale-data alert appears next to the number rather than being invisible.

This telemetry feeds two views. One tracks adoption or what fraction of agent queries route through the governed layer rather than ad hoc SQL by surface and domain. The other tracks correctness measured by the rate of 👎 reactions and corrections by domain. This is the online proxy for accuracy between eval runs.

The adoption metric turned out to be the single most actionable number we tracked. When it dips for a domain, it almost always means either a skill file has drifted or a new class of questions has appeared that the semantic layer doesn't cover.

How this accelerates self-service analytics adoption

Claude Tag threads become the new meeting

Our favorite, most effective Claude Tag threads usually have multiple people in them. In these cases we see people contributing ideas and context while Claude handles the legwork.

For example, a data team member asked Claude why a revenue dashboard was taking a few minutes longer than usual to load. Claude discovered query results weren't being cached and a bug was slowing down how results reached the page.

Claude notified the dashboard owner who decided to fix the cache immediately while handling the bug in a separate motion.

The owner then asked what other dashboards had slowed, and it turned out dozens were impacted by the same caching error. Claude wrote the caching fix, the data team member reviewed it, and all impacted dashboards were functioning at full capacity in less than an hour.

Fictional recreation of a Claude Tag conversation for illustrative purposes. Incident details, names, and tools are not real.

These threads are open which is helpful for multiple reasons. People reading along pick up context (what broke, why, how it got fixed) without anyone writing a summary for them. More importantly, they don't have to remain passive readers. Anyone who knows something useful can jump in and contribute, the way the team members did in the example above.

So keep the agent in shared channels and keep the work in threads instead of DMs, as the thread can function as a reviewable historical record.

Claude Tag handles repetitive tasks

A lot of data work is recurring: pipeline health checks, KPI monitoring, etc. You can ask Claude to create loops that can handle cyclical tasks on schedule or in response to unusual changes. Some data specific examples we’ve implemented include:

  • Proactive Readouts: Claude provides a summary before a weekly standup: what moved last week, how it compares to the week prior, and what’s worth noting.
  • Test Monitoring: When we’re monitoring a launch or an experiment, Claude provides readouts multiple times a day. During one recent experiment, it noticed the settings had changed partway through and helped us catch and fix it early.
  • Observability: Other loops monitor our pipelines and dashboards. If a pipeline fails, Claude starts investigating, drafts a fix, and pings the person on call. If a KPI moves unexpectedly, Claude provides likely explanations: a holiday effect? an upstream data change? and checks them before anyone opens a dashboard.
  • Triage: Another loop tracks our data questions channel. For each new question, it makes a call: answer it directly, start a deeper investigation, or bring in a human. By the time someone from the data team checks, most of the work is already done.

Claude can also help design the loop. Ask @Claude what repetitive jobs it’s seen in your channels and how it can help.

Stepping in when needed

You can allow Claude to be more proactive in any channel you choose, reading along and stepping in to help when needed. In one of our data channels over the last month, Claude Tag answered more than 75% of questions people posted, typically within a minute or two, even without being called.

For example, an Anthropic team member asked in a public channel whether a dashboard included a new usage category. Within 90 seconds Claude answered how the data was defined, confirmed the new segment was missing, proposed a fix, and drafted a PR. A data scientist reviewed and approved. Claude then merged the PR and refreshed the dashboard.

Fictional recreation of a Claude Tag conversation for illustrative purposes. Incident details, names, and tools are not real.

Getting started

If you've already done the work from our first post, the Slack deployment is mostly plumbing, though the order is important:

  1. Permissions first. Decide what the service account can read before you write a line of agent code. It's much easier to widen access later than to claw it back.
  2. Distribution second. Pick mounted-repo or skills-over-MCP and verify freshness end-to-end: change a skill file, and confirm Claude Tag picks it up within your SLA.
  3. Telemetry from day one. You will not retroactively instrument month-old conversations. Log the structured event on the very first question.
  4. Knowledge index when you can. The warehouse answers what; your internal docs and incident feeds answer why. Wire them in as soon as the data path is stable.
  5. Analytics skills last. Create the data-access skill first and then let real questions inform which analyst skills (forecasting, cohorts, funnels) your co-workers actually need.

This article was written by Clement Peng and Lily Zhao, members of Anthropic's Data Science and Data Engineering team, with contributions from Josh Cherry and Michael Segner.

‍

  • Ready to try it? Add Claude to your Slack workspace and tag @Claude in any channel.
Add Claude to Slack

Transform how your organization operates with Claude

Get the developer newsletter

Product updates, how-tos, community spotlights, and more. Delivered monthly to your inbox.

Please provide your email address if you'd like to receive our monthly developer newsletter. You can unsubscribe at any time.