Seven security projects for defenders to start now

Anthropic Cybersecurity Lead Michael Moore shares seven longer-term projects that security teams should start now to keep hardening against AI-enabled attacks.

  • Product Claude Enterprise
  • Author Michael Moore
  • Date December 18, 2026
  • Reading time 18 min
  • Share

In the first post (opens in new tab) in our series Giving defenders the advantage, we covered six steps defenders can take right away to find and close security gaps. Most of them are within a security team's reach in days or weeks. Now we’re sharing the work that requires more investment.

These projects take time and budget, and many need buy-in from teams beyond security. None of them are new ideas, but what has changed is how much time defenders have when something goes wrong. In our September threat intelligence report (opens in new tab), we described a compromise that went from one stolen developer token to full administrative control of a cloud environment in roughly three hours.

We know most security teams are already deep in fixing vulnerabilities, and a list of multi-quarter projects may feel daunting. In our experience, AI can now take on much of the work that used to stall projects like these, and we point out where in the sections below. Each project has a first step you can take now, and each makes the routine work easier once it's in place.

1. Build observability that agents can use

The first step: Pick the 10 questions you would need answered in the first hour of an incident, and time how long each takes today.

What did this identity touch in the last 30 days? Which hosts talked to this address? Who owns this service, and what breaks if we turn it off?

In our previous post (opens in new tab), we recommended collecting logs centrally, keeping them well beyond 90 days, and giving agents read-only access. The longer project is making that data complete and accessible.

Mandiant reports that attackers deliberately target (opens in new tab) edge and core network devices such as VPNs and routers, which typically lack endpoint detection and response (EDR) telemetry. Bring logs from those devices, along with hypervisors, SaaS applications, build systems, and your own AI agents, into the same pipeline.

Then make the data easy to understand and analyze. When possible, normalize events to a common schema such as OCSF (opens in new tab), synchronize clocks and record events in UTC, and use consistent identifiers for users, hosts, and workloads. Document what each field means. An agent, like a new analyst, may draw the wrong conclusion from an undocumented field.

Logs say what happened, but not whether it matters. Give agents read access to the context analysts carry in their heads: source code, asset inventory, service ownership, network topology, change records, and past incident reports. That combined access would be valuable to an attacker, so give each agent its own identity, limit it to the sources it needs, and treat what it reads in logs as untrusted input. At Anthropic, human analysts can query all security-critical logs (opens in new tab) in natural language, and each investigation can be audited for exactly what Claude examined.

Remember that logs themselves can be compromised or altered. Protect your observability infrastructure at least as strongly as your most critical systems, and have backup plans for what happens if it’s compromised or becomes untrustworthy.

2. Build an evergreen estate map

The first step: Pick 10 hosts, services, or cloud accounts from last week's alerts and look each one up in your asset inventory. Count how many are listed, have a current owner, describe the asset’s function, and show what they connect to.

Many asset inventories are incomplete, out of date, or not easily accessible by an agent. That costs time during an attack, when responders have to work out what a compromised system is and what it can reach before they can act. Responders who already have those answers can act much faster.

To have those answers ready, build a complete, current map of your assets. Include anything an attacker could target, use to get in, or use to move laterally within your organization. Make sure to include network and operational technology (OT) devices as well as servers and workstations. For each asset, record what it is, who owns it, what it does, what data it holds, and how it connects to everything else. For OT, the asset inventory guidance (opens in new tab) from CISA and its partners is a good place to start.

Keep the map evergreen by having agents maintain it, so that it stays accurate as your environment changes. They can reconcile data from cloud accounts, identity providers, EDR, network scans, and code repositories, and update the map with what is learned during investigations.

You don’t need to build or buy a complex system. An agent can create the map and store it on infrastructure you already have, such as a cloud object store, a git repository, or a database. If you already have an inventory system, make sure it covers every asset type in enough detail and is accessible to agents. Keep a versioned backup copy of the map in a place outside your core infrastructure. Secure the map and limit who and what can read it, because it could show an attacker where to go next.

3. Design infrastructure for resilience and flexibility

The first step: Choose one critical service and find out how long it takes to rebuild from scratch, without using your production identity provider or any credential an intruder could hold.

Some attacks will get through, so the goal is to limit how far an intruder can go and how long it takes you to recover.

Attackers understand this, too. Mandiant found ransomware operators actively targeting (opens in new tab) backup infrastructure, identity services, and virtualization management planes. Keep immutable backups in a separate administrative domain, with credentials that don't depend on your production directory, and test full restores on a schedule.

To limit the blast radius, we recommend (opens in new tab) that teams authenticate and authorize every request between services as if it came from the internet. Isolate services by workload identity, with network segmentation as a backstop, and deny egress by default so that a compromised host has few places to send data. Hold the agents you deploy to the same standard, with their own identities, narrow permissions, and a sandbox.

Flexibility matters as much as hardening. If your infrastructure is defined in code and built from known-good images, you can replace a suspect host instead of cleaning it, once you’ve captured the evidence you need to investigate. If credentials are short-lived and rotation is automated, you can rotate quickly. Plan separately for signing keys, CA roots, and secrets held by third parties. Build and test the switches you would want in an emergency, such as cutting off a vendor's access, disabling a feature, or running a service in a degraded mode.

For legacy systems that can't be rebuilt, isolate them, monitor them closely, and put a date on their replacement. Migrations that were once too expensive to justify are worth considering again (opens in new tab), because models are increasingly efficient at reading old code, documenting it, writing the tests it lacks, and ensuring a migration or rewrite passes the tests.

4. Shorten vulnerability and patch timelines

The first step: Take your last 20 critical vulnerabilities and map where the time went between disclosure and a verified fix in production. Separate the hours spent working from the days spent waiting for an owner, an approval, a test environment, or a maintenance window.

In Verizon's latest Data Breach Investigations Report (opens in new tab), organizations fully remediated only 26% of the CISA Known Exploited Vulnerabilities found in their environments in 2025, down from 38% the year before. The median time to full resolution rose from 32 days to 43. We observed the same pressure in Project Glasswing (opens in new tab), where progress was limited by how quickly vulnerabilities could be verified, disclosed, and patched.

Flowchart: 60,727 candidate findings, 5,279 reported to maintainers, and 1,424 patched as of December 5, 2026.

As of December 5, 2026, Claude models had surfaced 60,727 candidate vulnerabilities in open-source software. Anthropic had reported 5,279 of them to maintainers, and 1,424 had been patched. Source (opens in new tab).

We recommend patching critical flaws in internet-facing systems within 24 hours of a patch’s release, and other exploited or reachable vulnerabilities within days. A patch isn't the only way to get there. As we described in our previous post (opens in new tab), a configuration or security posture change can sometimes mitigate a vulnerability on its own.

Few organizations can get there by asking people to work faster. The process has to change:

  • Assign every asset and repository an owner, so that findings route automatically.
  • Prioritize by exploitation and reachability in your environment, using inputs like EPSS (opens in new tab) and SSVC (opens in new tab), rather than by CVSS (opens in new tab) score alone.
  • Agree on classes of change that are pre-approved, such as OS updates, security fixes to dependencies, and base image rebuilds, and let them ship without slow processes like change boards.
  • For routine dependency updates, pin versions and wait a reasonable period of time before adopting a new release, so that you don’t automatically ship a compromised package. Use a Software Composition Analysis (SCA) tool to scan dependencies for known risks before upgrading.
  • Invest in automated tests, canary deployments, and fast rollback. Teams hesitate to patch because they fear an outage, and the way to fix that is to make a bad patch cheap to catch and undo. The resilience work we recommend above is vital here: if you can roll back or rebuild quickly, you can confidently let agents ship more patches.
  • Verify the fix on the running system. A closed ticket is not evidence that the vulnerability is gone.

AI can help at each stage, by deduplicating and validating findings, writing the missing tests, and proposing fixes. Start with low-risk systems, measure how often the fixes hold, and widen the scope as the evidence supports it.

The defender's loop: a threat model and sandbox feed a cycle of discovery, verification, triage, and patching.

A one-time investment in a threat model and a sandbox supports a repeating cycle of discovery, verification, triage, and patching. Source (opens in new tab).

There will also be times when no patch exists. VulnCheck found that nearly 29% (opens in new tab) of the vulnerabilities first known to be exploited in 2025 were under attack on or before the day their CVE was published. Decide ahead of time which mitigations you can apply within hours, whether that is disabling a feature, restricting access, or taking a system offline. Ask your vendors how quickly they ship fixes, and write the answer into your contracts.

5. Require AI security review and threat modeling on every change

The first step: Take the last 10 vulnerabilities found in your own code and run an agent's review against the pull requests that introduced them. The number it catches shows how much of that work a required review could have prevented.

In April, we recommended adding AI code review to CI (opens in new tab) and blocking merges on high-confidence security findings. Make an agent's security review mandatory on every pull request, including the ones other agents write, and include infrastructure as code and pipeline configuration. Run it in advisory mode on a few repositories first and tune it until developers trust the findings, then make it a required check with a logged path for exceptions.

Keep a threat model in each repository, and update it in the same pull request as any change that affects it. Many teams threat model once at design time, and the document goes stale as the code changes. If you don't have one yet, the Claude Security plugin (opens in new tab) (beta) can read your code and draft a version for you to review.

An agent can compare each change against the model and flag a new entry point, data flow, dependency, or trust boundary that it doesn't cover, then draft the update for the author to approve. A current threat model also gives the reviewing agent the context to tell which findings matter.

6. Plan for faster, overlapping incidents

The first step: List the steps in your incident response plan that need a person to act. For each one, ask whether it could be decided in advance, delegated to whoever is on call, or prepared by an agent so that a person only has to approve or reject it.

Many plans assume one incident at a time and a day or two to get organized. In the fastest quarter of cases (opens in new tab) investigated by Palo Alto Networks Unit 42, attackers went from initial access to data exfiltration in 72 minutes. CrowdStrike found that criminal intruders took 29 minutes on average (opens in new tab) in 2025 to move from the first system they compromised to another, and the fastest took 27 seconds. A low-severity alert can become a serious incident before anyone has opened the ticket.

Decide and document which containment actions can run automatically, which the on-call responder can take alone, and which need an escalation. Revoking a session or isolating a laptop is easy to reverse and is a good candidate for automation. Shutting down a revenue system is a business decision, and the business should make it before the incident, with the thresholds recorded.

Do what you can in advance to make sure this is an easy call for an executive, rather than requiring further deliberation. Agents are well suited to gathering evidence, building timelines, and drafting updates. People should still own the major containment calls, disclosure, and what you tell customers.

Plan for losing the tools you respond with. Set up out-of-band communications, break-glass accounts, and offline copies of your runbooks and contact lists. Put retainers in place with an incident response firm and outside counsel, and know your notification deadlines. If AI is part of your response, confirm that it is approved for incident data and apply for Defense Access (opens in new tab) in Anthropic’s Cyber Verification Program now.

Hold a practice exercise with the key personnel involved in incident response. In an earlier guide, we suggested a tabletop with five incidents in the same week (opens in new tab), and we still think it's the right exercise. Include legal, communications, and the executives who would have to make the hard calls, and add a scenario where a key supplier or your identity provider is the one compromised. CISA's tabletop packages (opens in new tab) and NIST SP 800-61 Rev. 3 (opens in new tab) are good places to start.

7. Accelerate the move to post-quantum cryptography

The first step: Name an owner for your post-quantum cryptography (PQC) migration and start the inventory, covering both key exchange and signatures.

Earlier this month, the US government urged organizations to move to NIST's post-quantum standards as soon as possible, and we joined others in the industry in strongly supporting (opens in new tab) that guidance. Our joint statement with OpenAI (opens in new tab) has more background, including our plan to move our own migration up to the first half of 2027, with critical systems finishing earlier.

The NSA's guidance (opens in new tab) is written for National Security Systems, but it is a good starting point for any security team. Start with an inventory of where you use cryptography across your applications, infrastructure, and suppliers, then assess the risk, prioritize, and make changes. Agents can do much of the searching by scanning code and configurations for cryptographic libraries, algorithms, and certificates, and they can keep the inventory current as your systems change.

NIST's paper on crypto agility (opens in new tab) covers how to approach a transition to systems that can swap algorithms without major rework, which is a good idea. Much of your cryptography lives in products you buy, so ask your vendors for their timelines as well.

This work depends on the other projects in this post. A good inventory, automated certificate and key rotation, and a fast, safe path to production all make the migration shorter.

Kick these off now

All of these projects will take time, which is the reason to start them now. Give each one a named owner, a budget line, and a metric to track:

  1. Observability: how long it takes to answer your 10 incident questions.
  2. Estate map: the share of assets with a verified owner and a recent update.
  3. Resilience: how long it takes to rebuild a critical service from scratch.
  4. Patching: the median time from disclosure to a verified fix in production.
  5. Security review: the share of repositories with a required agent review and a current threat model.
  6. Incident response: the time from first alert to containment in your last real incident or live exercise.
  7. PQC: the share of your systems covered by a cryptographic inventory.

Measure where you stand today, even if you won’t like the numbers, and share the results with your leadership and board. Your own baseline is usually the most useful evidence in a budget request.

We remain optimistic that AI will favor defense (opens in new tab) in the long run. How much agents can help depends on the data they can reach and how safely you can ship changes, and these seven projects aim to improve both.

We'd like to hear what you've tried in your organization, what has and hasn't worked, and where you still need support. Reach out to your account team or write to us at cyber-defenders@anthropic.com.

Transform how your organization operates with Claude

Get the developer newsletter

Product updates, how-tos, community spotlights, and more. Delivered monthly to your inbox.

Please provide your email address if you'd like to receive our monthly developer newsletter. By submitting, you acknowledge the Anthropic Privacy Policy(opens in new tab) and can unsubscribe at any time.