Introducing Claude Whiteboards, Claude Sheets, and Claude Data

Now you can brainstorm on whiteboards, build sheets, and share data directly in Claude.

  • Product Claude apps
  • Date November 10, 2026
  • Reading time 6 min
  • Share

Today we’re launching Claude Whiteboards and Claude Sheets in beta, and Claude Dashboards (opens in new tab) becomes generally available as Claude Data. Whiteboards is a shared board where your team brainstorms with Claude, Sheets is a spreadsheet Claude builds and edits with you, and Claude Data adds data stories, certified queries, and live sharing. These are available on all paid plans.

Working with Claude on a project often meant moving the output over to another tool or program, where Claude didn’t have live access to follow progress and changes. Now, your documents, boards, sheets, and dashboards can stay in Claude, with access for your team to continue editing together. When ready, you can bring the outputs directly into tools from our partners and continue working there.

Claude Whiteboards

Many people use Claude as a thought partner, but brainstorming with it has typically meant copy-pasting the results elsewhere so you can then start brainstorming or collaborating with your coworkers. Now, you can talk through a messy plan out loud with Claude, and Claude can turn it into a board with a timeline with owners and dates, so you and your team can collaborate in real time. In a retro meeting (opens in new tab), for example, everyone can add their notes, and Claude can group them by theme and draft the action items for each person. You can focus on any part of the board by dragging a box around it and asking Claude questions. When you’re done brainstorming, Claude can turn the board into a doc or deck, or bring it into tools like Lucid, Miro, or Vani by Zoho, where you can continue working on it with your team.

Claude Sheets

Claude can now generate spreadsheets with tabs, formulas, formatting, and drop-downs, often from just a prompt like asking for a campaign tracker or a hiring budget. It can edit in the cells, outlining each new edit so you can track changes. You can share sheets with your team, so you and Claude can work on them together.

For now, sheets have simple spreadsheet functionality, but we are working on adding more. When you need the full functionality of Excel, you can export your file to .xlsx or CSV, or use Claude for Excel (opens in new tab). You can also continue working in partner tools including Airtable, Asana, monday.com, and Smartsheet.

Claude Data

Claude Dashboards (opens in new tab) launched in beta in October, enabling teams to ask quick questions of their company’s data in tools like Amazon Redshift, BigQuery, and ClickHouse. Starting today, it’s generally available as Claude Data. We changed the name because the way companies use their data is broader than dashboards, and the product now covers how they work more broadly. Certified queries and live sharing are in beta. Here are some ways teams can use Claude Data:

  • Create certified definitions of metrics. Your data team can certify the queries everyone should use, so you don’t end up building or working on dashboards with conflicting data. Charts built on these metrics carry a "certified" badge showing they’re certified.
  • Craft stories from data. You can work with Claude in Claude Data to draft data stories or narrated videos from your metrics, for you to review before sharing.
  • Share current numbers with everyone. With live sharing, your colleagues can see up-to-date numbers when they open a shared dashboard, even if they don’t have access to the connectors that keep that data current. Viewers see the results of the queries you’ve approved, and can’t run others with your access.
  • Match your look-and-feel. Design systems are now supported in Claude Data.
  • Get faster loading with caching. Previously, every dashboard would reload on every load. Now, dashboards support caching, and refresh cadences can be set on a per-dashboard basis.
  • Track changes over time. Claude Data now has tracked changes, so you can see who has made edits and roll back to a specific version if needed.

Our partners for Claude Data include Amplitude, Mixpanel, Omni, PostHog, Sigma, and ThoughtSpot.

Work in your other tools, too

Starting today, interactive connectors (opens in new tab) can open as full apps beside your conversation or in full screen, so you can work in tools like Adobe, Atlassian, Box, and Notion yourself, or ask Claude to make changes with you.

Getting started

Claude Whiteboards, Sheets, and Data work on web, desktop, and mobile. Claude Data needs a data connector, such as a warehouse or CRM.

For admins: On Team plans, all three are on by default. On Enterprise plans, Claude Whiteboards and Sheets are off by default, and Claude Data turns on by default on November 20, 2026. You can change these anytime in Organization settings > Artifacts.

Transform how your organization operates with Claude

Get the developer newsletter

Product updates, how-tos, community spotlights, and more. Delivered monthly to your inbox.

Please provide your email address if you'd like to receive our monthly developer newsletter. You can unsubscribe at any time.