Introducing Agent Skills
Update: We've added organization-wide management for skills, a directory featuring partner-built skills, and published Agent Skills as an open standard for cross-platform portability. (December 18, 2025)
Claude can now use Skills to improve how it performs specific tasks. Skills are folders that include instructions, scripts, and resources that Claude can load when needed.
Claude will only access a skill when it's relevant to the task at hand. When used, skills make Claude better at specialized tasks like working with Excel or following your organization's brand guidelines.
You've already seen Skills at work in Claude apps, where Claude uses them to create files like spreadsheets and presentations. Now, you can build your own skills and use them across Claude apps, Claude Code, and our API.
How Skills work
While working on tasks, Claude scans available skills to find relevant matches. When one matches, it loads only the minimal information and files neededākeeping Claude fast while accessing specialized expertise.
Skills are:
- Composable: Skills stack together. Claude automatically identifies which skills are needed and coordinates their use.
- Portable: Skills use the same format everywhere. Build once, use across Claude apps, Claude Code, and API.
- Efficient: Only loads what's needed, when it's needed.
- Powerful: Skills can include executable code for tasks where traditional programming is more reliable than token generation.
Think of Skills as custom onboarding materials that let you package expertise, making Claude a specialist on what matters most to you. For a technical deep-dive on the Agent Skills design pattern, architecture, and development best practices, read our engineering blog.
Skills work with every Claude product
Claude apps
Skills are available to Pro, Max, Ultra, Team, and Enterprise users. We provide skills for common tasks like document creation, examples you can customize, and the ability to create your own custom skills.

Claude automatically invokes relevant skills based on your taskāno manual selection needed. You'll even see skills in Claude's chain of thought as it works.
Creating skills is simple. The "skill-creator" skill provides interactive guidance: Claude asks about your workflow, generates the folder structure, formats the SKILL.md file, and bundles the resources you need. No manual file editing required.
Enable Skills in Settings. For Team and Enterprise users, admins must first enable Skills organization-wide.
Claude Developer Platform (API)
Agent Skills, which we often refer to simply as Skills, can now be added to Messages API requests and the new /v1/skills endpoint gives developers programmatic control over custom skill versioning and management. Skills require the Code Execution Tool beta, which provides the secure environment they need to run.
Use Anthropic-created skills to have Claude read and generate professional Excel spreadsheets with formulas, PowerPoint presentations, Word documents, and fillable PDFs. Developers can create custom Skills to extend Claude's capabilities for their specific use cases.
Developers can also easily create, view, and upgrade skill versions through the Claude Console.
Explore the documentation , our skills cookbook, or Anthropic Academy to learn more.
ā
āSkills teaches Claude how to work with Box content. Users can transform stored files into PowerPoint presentations, Excel spreadsheets, and Word documents that follow their organization's standardsāsaving hours of effort.ā
āCanva plans to leverage Skills to customize agents and expand what they can do. This unlocks new ways to bring Canva deeper into agentic workflowsāhelping teams capture their unique context and create stunning, high-quality designs effortlessly.ā
āWith Skills, Claude works seamlessly with Notion - taking users from questions to action faster. Less prompt wrangling on complex tasks, more predictable results.ā
āSkills streamline our management accounting and finance workflows. Claude processes multiple spreadsheets, catches critical anomalies, and generates reports using our procedures. What once took a day, we can now accomplish in an hour.ā
Claude Code
Skills extend Claude Code with your team's expertise and workflows. Install skills via plugins from the anthropics/skills marketplace. Claude loads them automatically when relevant. Share skills through version control with your team. You can also manually install skills by adding them to ~/.claude/skills. The Claude Agent SDK provides the same Agent Skills support for building custom agents.
Getting started
- Claude apps: User Guide & Help Center
- API developers: Documentation
- Claude Code: Documentation
- Example Skills to customize: GitHub repository
What's next
We're working toward simplified skill creation workflows and enterprise-wide deployment capabilities, making it easier for organizations to distribute skills across teams.
Keep in mind, this feature gives Claude access to execute code. While powerful, it means being mindful about which skills you useāstick to trusted sources to keep your data safe. Learn more.