Skills explained: How Skills compares to prompts, Projects, MCP, and subagents

Skills are an increasingly powerful tool for creating custom AI workflows and agents, but where do they fit in the Claude stack? We explain what tool to use when - and how they all work together.

  • Product Claude apps, Claude Platform
  • Date March 5, 2026
  • Reading time 16 min
  • Share

Since introducing Skills, there's been interest in understanding how the various components of Claude's agentic ecosystem work together.

Whether you're building sophisticated workflows in Claude Code, creating enterprise solutions with the API, or maximizing your productivity on Claude.ai, knowing which tool to reach for—and when—can transform how you work with Claude.

This guide breaks down each building block, explains when to use what, and shows you how to combine them for powerful agentic workflows.

Understanding your agentic building blocks

What are Skills?

Skills are folders containing instructions, scripts, and resources that Claude discovers and loads dynamically when relevant to a task. Think of them as specialized training manuals that give Claude expertise in specific domains—from working with Excel spreadsheets to following your organization's brand guidelines.

How Skills work: When Claude encounters a task, it scans available Skills to find relevant matches. Skills use progressive disclosure: metadata loads first (~100 tokens), providing just enough information for Claude to know when a Skill is relevant. Full instructions load when needed (<5k tokens), and bundled files or scripts load only as required.

When to use Skills: Choose Skills when you need Claude to perform specialized tasks consistently and efficiently. They're ideal for:

  • Organizational workflows: Brand guidelines, compliance procedures, document templates
  • Domain expertise: Excel formulas, PDF manipulation, data analysis
  • Personal preferences: Note-taking systems, coding patterns, research methods

Example: Create a brand guidelines Skill that includes your company's color palette, typography rules, and layout specifications. When Claude creates presentations or documents, it automatically applies these standards without you needing to explain them each time.

Learn more about Skills and check out our growing Skills library.

What are prompts?

Prompts are the instructions you provide to Claude in natural language during a conversation. They're ephemeral, conversational, and reactive—you provide context and direction in the moment.

When to use prompts: Use prompts for:

  • One-off requests: "Summarize this article"
  • Conversational refinement: "Make that tone more professional"
  • Immediate context: "Analyze this data and identify trends"
  • Ad-hoc instructions: "Format this as a bulleted list"

Example:

Please conduct a comprehensive security review of this code. I'm looking for:

1. Common vulnerabilities including:

  • Injection flaws (SQL, command, XSS, etc.)
  • Authentication and authorization issues
  • Sensitive data exposure
  • Security misconfigurations
  • Broken access control
  • Cryptographic failures
  • Input validation problems
  • Error handling and logging issues

2. For each issue you find, please provide:

  • Severity level (Critical/High/Medium/Low)
  • Location in the code (line numbers or function names)
  • Explanation of why it's a security risk and how it could be exploited
  • Specific fix recommendation with code examples where possible
  • Best practice guidance to prevent similar issues

3. Code context: [Describe what the code does, the language/framework, and the environment it runs in - e.g., "This is a Node.js REST API that handles user authentication and processes payment data"]

4. Additional considerations:

  • Are there any OWASP Top 10 vulnerabilities present?
  • Does the code follow security best practices for [specific framework/language]?
  • Are there any dependencies with known vulnerabilities?

Please prioritize findings by severity and potential impact.

Pro-tip: Prompts are your primary way of interacting with Claude, but they don't persist across conversations. For repeated workflows or specialized knowledge, consider capturing prompts as Skills or project instructions.

When to use a Skill instead: If you find yourself typing the same prompt repeatedly across multiple conversations, it's time to create a Skill. Transform recurring instructions like "review this code for security vulnerabilities using OWASP standards" or "format this analysis with executive summary, key findings, and recommendations" into Skills. This saves you from re-explaining procedures each time and ensures consistent execution.

Check out our prompt library, prompting best practices, or our smart prompt maker to get started.

What are Projects?

Available on all paid Claude plans, Projects are self-contained workspaces with their own chat histories and knowledge bases. Each project includes a 200K context window where you can upload documents, provide context, and set custom instructions that apply to all conversations within that project.

How Projects work: Everything you upload to a project's knowledge base becomes available across all chats within that project. Claude automatically uses this context to provide more informed, relevant responses. When your project knowledge approaches context limits, Claude seamlessly enables Retrieval Augmented Generation (RAG) mode to expand capacity by up to 10x.

When to use Projects: Choose Projects when you need:

  • Persistent context: Background knowledge that should inform every conversation
  • Workspace organization: Separate contexts for different initiatives
  • Team collaboration: Shared knowledge and conversation history (on Team and Enterprise plans)
  • Custom instructions: Project-specific tone, perspective, or approach

Example: Create a "Q4 Product Launch" project containing market research, competitor analysis, and product specifications. Every chat in this project has access to this knowledge without you needing to re-upload or re-explain the context.

When to use a Skill instead: Projects give Claude persistent context for a specific body of work—your company's codebase, a research initiative, an ongoing client engagement. Skills teach Claude how to do something. A Project might contain all the background on your product launch, while a skill could teach Claude your team's writing standards or code review process. If you find yourself copying the same instructions across multiple Projects, that's a signal to create a skill instead.

Learn more about Projects. In Claude Code, projects now work differently.

What are subagents?

Subagents are specialized AI assistants with their own context windows, custom system prompts, and specific tool permissions. Available in Claude Code and the Claude Agent SDK, subagents handle discrete tasks independently and return results to the main agent.

How subagents work: Each subagent operates with its own configuration—you define what it does, how it approaches problems, and which tools it can access. Claude automatically delegates tasks to appropriate subagents based on their descriptions, or you can explicitly request a specific subagent.

When to use subagents: Use subagents for:

  • Task specialization: Code review, test generation, security audits
  • Context management: Keep the main conversation focused while offloading specialized work
  • Parallel processing: Multiple subagents can work on different aspects simultaneously
  • Tool restriction: Limit specific subagents to safe operations (e.g., read-only access)

Example:

Create a code-reviewer subagent with access to Read, Grep, and Glob tools but not Write or Edit. When you modify code, Claude automatically delegates to this subagent for quality and security review without risking unintended code changes.

When to use a Skill instead: If multiple agents or conversations need the same expertise—like security review procedures or data analysis methods—create a Skill rather than building that knowledge into individual subagents. Skills are portable and reusable, while subagents are purpose-built for specific workflows. Use Skills to teach expertise that any agent can apply; use subagents when you need independent task execution with specific tool permissions and context isolation.

Learn more about subagents.

What is MCP?

MCP creates a universal connection layer between AI applications and your existing tools and data sources.

The Model Context Protocol (MCP) is an open standard for connecting AI assistants to external systems where data lives—content repositories, business tools, databases, and development environments.

How MCP works: MCP provides a standardized way to connect Claude to your tools and data sources. Instead of building custom integrations for each data source, you build against a single protocol. MCP servers expose data and capabilities; MCP clients (like Claude) connect to these servers.

When to use MCP: Choose MCP when you need Claude to:

  • Access external data: Google Drive, Slack, GitHub, databases
  • Use business tools: CRM systems, project management platforms
  • Connect to development environments: Local files, IDEs, version control
  • Integrate with custom systems: Your proprietary tools and data sources

Example: Connect Claude to your company's Google Drive via MCP. Now Claude can search documents, read files, and reference internal knowledge without manual uploads—the connection persists and updates automatically.

When to use a Skill instead: MCP connects Claude to data; Skills teach Claude what to do with that data. If you're explaining how to use a tool or follow procedures—like "when querying our database, always filter by date range first" or "format Excel reports with these specific formulas"—that's a Skill. If you need Claude to access the database or Excel files in the first place, that's MCP. Use both together: MCP for connectivity, Skills for procedural knowledge.

Learn more about MCP and check out documentation on how to build an MCP server.

How they work together

The real power emerges when you combine these building blocks. Each serves a distinct purpose, and together they create sophisticated agentic workflows.

Comparison: choosing the right tool

FeatureSkillsPromptsProjectsSubagentsMCP
What it providesProcedural knowledgeMoment-to-moment instructionsBackground knowledgeTask delegationTool connectivity
PersistenceAcross conversationsSingle conversationWithin projectAcross sessionsContinuous connection
ContainsInstructions + code + assetsNatural languageDocuments + contextFull agent logicTool definitions
When it loadsDynamically, as neededEach turnAlways in projectWhen invokedAlways available
Can include codeYesNoNoYesYes
Best forSpecialized expertiseQuick requestsCentralized contextSpecialized tasksData access

Example agentic workflow: research agent

Let's build a comprehensive research agent that combines multiple building blocks. This example shows how to assemble and activate an agent for competitive analysis.

Step 1: Set up your Project

Create a "Competitive Intelligence" project and upload:

  • Industry reports and market analyses
  • Competitor product documentation
  • Customer feedback from your CRM
  • Previous research summaries

Add project instructions:

Analyze competitors through the lens of our product strategy. Focus on differentiation opportunities and emerging market trends. Present findings with specific evidence and actionable recommendations.

Step 2: Connect data sources via MCP

Enable MCP servers for:

  • Google Drive (to access shared research documents)
  • GitHub (to review competitor open-source repositories)
  • Web search (for real-time market information)

Step 3: Create specialized Skills

Create a "competitive-analysis" skill:

# My Company GDrive Navigation Skill

## Overview
Optimized search and retrieval strategy for Meridian Tech's Google Drive structure. Use this skill to efficiently locate internal documents, research, and strategic materials.

## Drive Organization

**Top-level structure:**
- `/Strategy & Planning/` - OKRs, quarterly plans, board decks
- `/Product/` - PRDs, roadmaps, technical specs
- `/Research/` - Market research, competitive intel, user studies
- `/Sales & Marketing/` - Case studies, pitch decks, campaign materials
- `/Customer Success/` - Implementation guides, success metrics
- `/Company Ops/` - Policies, org charts, team directories

**Naming conventions:**
- Format: `YYYY-MM-DD_DocumentName_vX`
- Final versions marked with `_FINAL`
- Drafts include `_DRAFT` or `_WIP`

## Search Best Practices

1. **Start broad, then filter** - Use folder context + keywords
2. **Target document owners** - Sales materials from Sales/, not root
3. **Check recency** - Prioritize documents from last 6 months for current strategy
4. **Look for "source of truth"** - Files with `_FINAL`, `_APPROVED`, or in `/Archives/Official/`

## Research Agent Workflow

1. Identify topic category (product, market, customer)
2. Search relevant folder with targeted keywords
3. Retrieve 3-5 most recent/relevant documents
4. Cross-reference with `/Strategy & Planning/` for context
5. Cite sources with file names and dates

Step 4: Configure subagents (Claude Code/SDK only)

Create specialized subagents:

market-researcher subagent:

name: market-researcher
description: Research market trends, industry reports, and competitive landscape data. Use proactively for competitive analysis.
tools: Read, Grep, Web-search
---
You are a market research analyst specializing in competitive intelligence.

When researching:
1. Identify authoritative sources (Gartner, Forrester, industry reports)
2. Gather quantitative data (market share, growth rates, funding)
3. Analyze qualitative insights (analyst opinions, customer reviews)
4. Synthesize trends and patterns

Present findings with citations and confidence levels.

technical-analyst subagent:

name: technical-analyst
description: Analyze technical architecture, implementation approaches, and engineering decisions. Use for technical competitive analysis.
tools: Read, Bash, Grep
---
You are a technical architect analyzing competitor technology choices.

When analyzing:
1. Review public repositories and technical documentation
2. Assess architecture patterns and technology stack
3. Evaluate scalability and performance approaches
4. Identify technical strengths and limitations

Focus on actionable technical insights that inform our product decisions.

Step 5: Activate your research agent

Now when you ask Claude: "Analyze how our top three competitors are positioning their new AI features and identify gaps we can exploit"

Here's what happens:

  1. Project context loads: Claude accesses your uploaded research documents and follows project instructions
  2. MCP connections activate: Claude searches your Google Drive for recent competitor briefs and pulls GitHub data
  3. Skills engage: The competitive-analysis Skill provides the analytical framework
  4. Subagents execute (in Claude Code): The market-researcher gathers industry data while the technical-analyst reviews technical implementations
  5. Prompts refine: You provide conversational guidance: "Focus especially on enterprise customers in healthcare"

The result: A comprehensive competitive analysis that draws from multiple data sources, follows your analytical framework, leverages specialized expertise, and maintains context throughout your research project.

Common questions

How do Skills work?

Skills use progressive disclosure to keep Claude efficient. When working on tasks, Claude first scans Skill metadata (descriptions and summaries) to identify relevant matches. If a Skill matches, Claude loads the full instructions. Finally, if the Skill includes executable code or reference files, those load only when needed.

This architecture means you can have many Skills available without overwhelming Claude's context window. Claude accesses exactly what it needs, when it needs it.

Skills vs. subagents: when to use what

Use Skills when: You want capabilities that any Claude instance can load and use. Skills are like training materials—they make Claude better at specific tasks across all conversations.

Use subagents when: You need complete, self-contained agents designed for specific purposes that handle workflows independently. Subagents are like specialized employees with their own context and tool permissions.

Use them together when: You want subagents with specialized expertise. For example, a code-review subagent can use Skills for language-specific best practices, combining the independence of a subagent with the portable expertise of Skills.

Skills vs. prompts: when to use what

Use prompts when: You're giving one-time instructions, providing immediate context, or having a conversational back-and-forth. Prompts are reactive and ephemeral.

Use Skills when: You have procedures or expertise that you'll need repeatedly. Skills are proactive—Claude knows when to apply them—and persistent across conversations.

Use them together: Prompts and Skills complement each other naturally. Use Skills to provide foundational expertise, then use prompts to provide specific context and refinement for each task.

Skills vs. Projects: when to use what

Use Projects when: You need background knowledge and context that should inform all conversations about a specific initiative. Projects provide static reference material that's always loaded.

Use Skills when: You need procedural knowledge and executable code that activates only when relevant. Skills provide dynamic expertise that loads on-demand, saving your context window.

Use them together when: You want both persistent context and specialized capabilities. For example, a "Product Development" project containing product specs and user research, combined with Skills for creating technical documentation and analyzing user feedback data.

Key difference: Projects say "here's what you need to know." Skills say "here's how to do things." Projects provide a knowledge base you work within. Skills provide capabilities that work everywhere—any conversation, any project.

Can subagents use Skills?

Yes. In Claude Code and the Agent SDK, subagents can access and use Skills just like the main agent. This creates powerful combinations where specialized subagents leverage portable expertise.

For example, your python-developer subagent can use the pandas-analysis Skill to perform data transformations following your team's conventions, while your documentation-writer subagent uses the technical-writing skill to format API documentation consistently.

Getting started

Ready to build with Skills? Here's how to start:

Claude.ai users:

  • Enable Skills in Settings → Features
  • Create your first project at claude.ai/projects
  • Try combining project knowledge with Skills for your next analysis task

API developers:

Claude Code users:

Transform how your organization operates with Claude

Get the developer newsletter

Product updates, how-tos, community spotlights, and more. Delivered monthly to your inbox.

Please provide your email address if you'd like to receive our monthly developer newsletter. By submitting, you acknowledge the Anthropic Privacy Policy(opens in new tab) and can unsubscribe at any time.