Smart reports, surveys, and pooled group budgets for Claude Enterprise

In many organizations, members have identified the unique work that Claude can unlock. The next step is expanding that work to every team.

  • ProductClaude Enterprise
  • DateOctober 28, 2026
  • Reading time3 min
  • Share

Smart reports show what that work is, and where that work is happening, in-app surveys capture their feedback about how Claude is enabling them to do new work, and pooled group budgets let admins set one shared budget per team. All three are now generally available for Claude Enterprise.

Smart reports show how your teams work in Claude, and how to spread what’s working

Smart reports surface what a team gets done with Claude, and what that work costs. The reports show ambitious work your teams are doing with Claude, and how Claude made it possible. They then show how to turn that work into repeatable workflows, so the rest of your organization can do it too.

Pick a team, a date range, and the products to include. Claude analyzes a sample of the team’s transcripts and groups the work into workstreams. See the spend for each one, the deliverables produced, and the most common points of friction, such as a missing connector or a failed tool call.

Each report has one consolidated list of recommendations, including recurring workflows to turn into skills and rules to add to your code repository. Share any finding as an artifact with the people who can act on it. Reports also answer custom questions about model usage and cost, and admins can save their questions and custom insights as templates to reuse in future reports. If a spend limit is holding someone back, admins with billing permission can raise it from the report.

Owners can let team leads who aren’t admins run reports for their own groups, so the people closest to the work act on the findings. Smart reports help admins understand adoption and inform investment planning, but they aren’t for evaluating individual performance or making employment decisions.

In-app surveys capture feedback

In-app survey editor with a text question and a multiple-choice question about time saved

In-app surveys add the team's own perspective on that work. The default questions focus on value: the most valuable thing someone has done with Claude recently, how Claude changed the time that work took, which use of Claude a teammate should copy, and, if the team lost access tomorrow, what would break or slow down first. Admins can customize or remove questions and choose who receives a survey, when it runs, and where it appears. Members see it as a short card after a reply in the tool they’re already working in.

Responses appear on the survey page as they arrive, and admins can export them to a spreadsheet. In-app surveys can now be enabled for organizations that use customer-managed encryption keys, and for organizations that set one retention period for all data, surveys and their responses are deleted on that schedule.

In-app surveys are treated as your data, so Anthropic accesses them only as necessary to operate the service.

Pooled group budgets put spend where the work happens

Pooled group budgets give a group one shared monthly budget, so people who use Claude heavily are less likely to hit an individual limit early in the month while others leave budget unspent. Member limits still work as a guardrail against unusually high individual use. Every request counts against both, and a member stops at whichever runs out first. When someone hits a limit, they can request more from inside Claude, and the request goes to admins for review. The setup suggests an amount based on the group's recent usage, and admins with billing permissions receive email alerts at 50%, 75%, 95%, and 100% of a budget.

Getting started

Smart reports, in-app surveys, and pooled group budgets are generally available today for Claude Enterprise. Availability varies by configuration, including for organizations with a HIPAA configuration or customer-managed encryption keys. Visit the Help Center for eligibility and detailed setup steps.

Transform how your organization operates with Claude

Get the developer newsletter

Product updates, how-tos, community spotlights, and more. Delivered monthly to your inbox.

Please provide your email address if you'd like to receive our monthly developer newsletter. You can unsubscribe at any time.