Steering Claude Code: when to use CLAUDE.md, skills, hooks, and subagents

  • Product Claude Code
  • Date June 18, 2026
  • Reading time 5 min
  • Share

Claude is built to work the way you work, and in Claude Code you can customize it.

There are seven methods for instructing Claude's behavior: CLAUDE.md files, rules, skills, subagents, hooks, output styles, and appending the system prompt.

Each method controls:

  • When an instruction loads into context;
  • Whether it persists through long sessions (compaction behavior); and
  • How much authority it carries.

The table below provides a quick summary of key differences across each method while the post provides additional detail and decision framework for determining where each of your Claude instructions belongs.

MethodWhen it's loadedCompaction behaviorContext costWhen to use
CLAUDE.md (root)Session start; stays in context for the entire sessionMemoized. Read once and cached for the session; cache cleared and re-read after compactionHigh. Every line costs tokens whether relevant or notBuild commands, directory layout, monorepo structure, coding conventions, team norms
CLAUDE.md (subdirectory)On-demand, when Claude reads a file under that subdirectoryLost until that subdirectory is touched againLow. Only consumes context when the relevant subdirectory is being worked onConventions specific to a subdirectory
RulesSession start (user-level rules) or only when matching files are touched (path-scoped)Re-injected on compactionMedium. Always-on unless path-scopedSpecific constraints or conventions (e.g., all API handlers must validate input with Zod)
SkillsName and description at session start; full body loads when the skill is invokedInvoked skills re-injected up to a shared budget; oldest dropped firstLow. Full body loads only when invoked; subject to a shared token budget across invoked skillsProcedural workflows (deploy or release checklists)
SubagentsName, description, and tool list at session start; body loads only when called via the Agent toolOnly the final message (summary plus metadata) returns to the main sessionLow. Zero cost in main context until called; runs in its own isolated context windowRunning work in parallel or side tasks that should run in isolation and return only a summary (deep search, log analysis, dependency audit)
HooksFire on lifecycle eventsBypass compaction entirelyLow. Configuration lives outside main context; some output may return (e.g., blocking errors)Deterministic automation: run linters, post to Slack on completion, block commands, back up chat history on PreCompact
Output stylesSession start; injected into the system promptNever compactedHigh. Occupies context window, but overwrites default system promptSignificant role changes (code assistant to general assistant)
Appending the system promptSession start; passed as a CLI flagNever compacted; applies only to that invocationModerate. Cached after first request in a sessionTone, response length, formatting preferences

The seven methods for delivering instructions

There are seven ways to customize Claude Code's behavior: CLAUDE.md files for always-on project context, rules for hard constraints, skills for reusable procedures, subagents for delegated work, hooks for deterministic automation, and output styles or system-prompt appends for global changes.

Each method trades context cost against authority. These methods influence Claude's behavior while two separate dials, which model and effort level you choose, control how capable it is and how hard it works.

CLAUDE.md files

CLAUDE.md is a markdown file at the root of your project. It loads into context at session start and stays there for the entire session.

Build commands, directory layout, monorepo structure, coding conventions, and team norms all fit naturally here.

There are two types, and they load differently:

  • Always loaded: The first type is a root CLAUDE.md file, either in a shared repository and/or saved locally for your personal preferences specific to a project. All these files load at session start, and won’t get lost or degraded across long sessions. When Claude Code compacts the conversation, it re-reads these files.
  • On-demand: CLAUDE.md files in subdirectories below the folder where you initialized the session. For example, app/api/CLAUDE.md loads when Claude reads a file under app/api, not at session start. It shares the compaction behavior of path-scoped rules: gone until that subdirectory is touched again.
All subdirectory CLAUDE.md files below the cwd load when Claude reads a file within that directory.

In a shared repository, CLAUDE.md grows the way any unowned config file does: every team appends its own instructions and nothing gets deleted. The cost compounds at scale.

Every line loads into every session for every engineer working in the repo, whether it's relevant to their task or not. This consumes tokens and dilutes adherence to the instructions that actually matter. As the file grows, push team-specific conventions into path-scoped rules and procedures into skills, where they load only when relevant.

Tip: Keep CLAUDE.md under 200 lines, give it an owner, and review changes to it like code. The content itself should follow the same rules as any prompt: writing effective prompts means being explicit, explaining the why behind constraints, and showing examples.

Think of this file as giving Claude an overview of your codebase, or as an index pointing to other files where Claude can find more information as needed.

In monorepos, give each team's directory its own subdirectory CLAUDE.md so teams only load their own conventions, and developers can use the claudeMdExcludes setting to skip files from teams whose code they never touch.

For standards that must apply to every repository in the organization — security policies, compliance requirements — a centrally managed CLAUDE.md can be deployed to developer machines via MDM or config management, and it can't be excluded by individual settings.

More on setting up CLAUDE.md in our blog post, CLAUDE.md files: Customizing Claude Code for your codebase.

Rules

Rules are markdown files in .claude/rules/ that give Claude specific constraints or conventions.

Unscoped rules behave like CLAUDE.md in that they are always loaded at session start and get re-injected on compaction. This can waste tokens by loading context even when it's not relevant for the task at hand.

Path-scoped rules allow you to load rule instructions only when they are relevant by adding a paths field that controls when they load.

For example: a rule scoped to src/api/** stays out of context during a docs-only session. It would only be loaded whenever Claude reads files within that src/api/ directory.

Here’s what that looks like:

---
paths:
  - "src/api/**"
  - "**/*.handler.ts"
---
All API handlers must validate input with Zod before processing.

Tip: A file-specific constraint, like "migrations are append-only," fits best as a rule placed in your paths: frontmatter. Reach for a path scoped rule over a nested CLAUDE.md file when the instruction regards a cross-cutting concern or file that appears in multiple (but not all) corners of the codebase.

Skills

Skills live in .claude/skills/ as folders of instructions, scripts, and resources that Claude loads dynamically. Each skill has a SKILL.md file with a name, description, and body.

Only the name and description load at session start; the full body loads when Claude invokes the skill, either through a slash command (/code-review) or by auto-matching the task.

Skills are triggered via your system prompt.

For example, /code-review is a built-in skill that reviews your current diff and reports its findings without editing files. The skill defines the playbook so Claude follows the same structured approach every time you invoke it.

On compaction, Claude Code re-injects invoked skills up to a total budget across all invoked skills. If you’ve invoked many skills during a session, the oldest ones drop first.

Tip: Instructions that are procedural, like deploy workflows, release checklists, or review processes, belong in a skill rather than in CLAUDE.md.

Claude Code ships with skills, but you can also write your own custom skills. Our complete guide to building skills for Claude shows you how.

Subagents

Subagents are markdown files in .claude/agents/ that define isolated assistants for specific side tasks. Each file uses YAML frontmatter (name, description, plus optional fields for model and tool access) followed by a body that becomes that subagent's system prompt.

Subagents are similar to skills in that the name, description, and tool list load at session start, but the larger context within the body of the agent doesn’t auto-invoke. Claude calls them via the Agent tool, passing in a prompt string.

Claude Code’s context window holds everything Claude knows about your session. The interactive timeline here walks through what loads and when.

Not only does the larger instructional context within the body of the subagent not auto-invoke, it never enters the parent conversation at all.

The subagent then runs in its own fresh context window, and the only thing that returns to your main session is the subagent’s final message (often the aggregated result of many subtasks) plus metadata.

This pattern scales: subagents can nest up to five levels deep, and dynamic workflows orchestrate tens to hundreds of background agents without requiring you to specify each detail of the subagent architecture. The orchestration plan and intermediate results live in script variables rather than in Claude’s context window, which enables scale without losing instructional fidelity.

Tip: That isolation is one of the main reasons to reach for a subagent instead of a skill. Use a subagent when a side task like deep search, a log analysis pass, or a dependency audit would clutter your main conversation with intermediate results you won't reference again. Use a skill when you want the procedure to play out inside the main thread so you can see and steer each step.

Hooks

Hooks are user-defined commands, HTTP endpoints, or LLM prompts that provide more deterministic control over Claude’s behavior by firing on specific events in Claude’s lifecycle like file edits, tool calls, or session start.

A map of events in a Claude Code session when a hook can fire.

You register hooks in settings.json, managed policy settings, or skill/agent frontmatter.

There are several types of hooks: command, HTTP, mcp_tool, prompt, and agent. All hooks are deterministically triggered. The first three execute deterministically while the latter two, prompt and agent, use Claude’s judgment rather than a set of rules to determine the output.

Hooks have low context costs because the configuration or instruction lives outside the main context window. The harness runs the handler (command, http, mcp_tool) or makes model calls with separate windows (prompt, agent) depending on the hook type.

Some hooks may have the output saved to the main context window. For example, a blocking hook's standard error is saved within context so Claude knows why the call was denied.

But most hooks won’t have the output saved to the main window unless the configuration explicitly returns it. If you backed up your chat history into another file for later reference before compaction using the PreCompact event, Claude wouldn’t know which file had the chat history saved.

This makes these hook types fundamentally different from CLAUDE.md, rules, and skills. You can learn more in our post how to configure hooks.

Tip: Use hooks for anything that should happen deterministically: running linters after edits, posting to Slack on completion, or blocking specific commands before they execute. A PreToolUse hook can inspect any tool call and exit code 2 to deny it.

They have low context cost because they are code that the harness runs rather than instructions to Claude that get loaded into context. Skills and hooks are also the building blocks of designing agent loops—repeating workflows that run until a stop condition is met.

Output styles

Output styles are files in .claude/output-styles/ that inject instructions into the system prompt. They never get compacted, load at the start of every session, and are cached after the first request within a session, meaning they have a moderate context cost.

Because they sit in the system prompt, output styles carry the highest instruction-following weight of any method that we've covered so far and should be used judiciously.

Changes to the output style will replace the default output style (unless you set keep-coding-instructions: true in the style's frontmatter).

In Claude Code, this would remove instructions that tell Claude it is helping users with software engineering tasks and contains other critical default instructions such as:

  • How to scope changes;
  • When to add or omit code comments;
  • What to do about security concerns; and
  • Verification habits like running tests before declaring work complete.

By default, a custom output style drops all of this and Claude Code becomes more of a general assistant than a software engineer assistant.

Tip: Before writing a custom output style, check the built-in styles. Proactive, Explanatory, and Learning cover the most common needs (autonomy, teaching mode, collaborative coding) without you having to maintain a style file.

Appending the system prompt

An alternative to modifying output styles is the append-system-prompt flag. Whereas modifying output style files can have large, unintended changes to Claude’s behavior, the append flag is only additive to the original system prompt. It doesn’t modify Claude’s role; it just adds instructions to its default role.

It is also passed at invocation time, and only applies to that invocation, rather than persisted as a file across sessions.

Appending the system prompt can have a higher context cost compared to other methods of passing instructions. It increases input tokens, though prompt caching reduces this cost after the first request in a session. Instructing Claude to use a more verbose or longer style also increases output tokens.

Tip: Appending the system prompt is best for adding specific coding standards, output formatting, or domain-specific knowledge. Keep in mind that appending the system prompt has diminishing returns for adherence. Generally, the more instructions you provide using this method, the less strictly Claude will follow them, particularly if any contradict.

When to use each method

If you find yourself doing one of the following, you may want to consider an alternative location for your instructions:

"Every time X, always do Y" in CLAUDE.md. If the behavior should happen reliably, like running prettier after every edit or posting to Slack on completion, use a hook in settings.json instead. The model choosing to run a formatter is different from the formatter running automatically.

“Never do this” in CLAUDE.md. When there's something that absolutely must not happen, an instruction is the wrong tool. Claude will follow the instruction most of the time, but when under pressure, in a long session or an ambiguous situation, or due to a prompt injection in a file accessed as part of the task, the model can fail to follow a prompted rule. A real guardrail needs to be deterministic, and the enforcement methods are hooks and permissions. A PreToolUse hook can inspect a call and exit with code 2 to block it. Managed settings go further: they are admin-deployed, cannot be overridden by a user's local config, and are the only way to enforce a deterministic, organization-wide guardrail.

A 30-line procedure in CLAUDE.md. Procedures belong in skills. CLAUDE.md is for facts Claude should hold all the time: build commands, monorepo layout, team conventions. A deployment runbook or a security review checklist should live in .claude/skills/, where the body loads only when invoked.

An API-specific rule without paths. If a rule only applies to src/api/**, scoping it with paths: keeps it out of context during unrelated work. An unscoped rule is mechanically identical to putting the content in CLAUDE.md: always loaded, always costing tokens.

Writing personal preferences to a project-level CLAUDE.md file. All file-based methods have a user-level counterpart loaded for every Claude Code session regardless of which repo you’re in. Use local files for personal preferences (always use semantic commit messages). Keep project-level files for preferences that are team-wide but specific to a given codebase.

Getting started with Claude Code customization

You can find more tips and patterns for getting the most out of Claude Code, from configuring your environment to scaling across parallel sessions, in our best practices for Claude Code documentation.

Once you have a few of these working, you can bundle many of them (skills, subagents, hooks, output styles) as a plugin to share a coherent setup across teammates or projects.

This article was written by Michael Segner member of Anthropic staff.

Transform how your organization operates with Claude

Get the developer newsletter

Product updates, how-tos, community spotlights, and more. Delivered monthly to your inbox.

Please provide your email address if you'd like to receive our monthly developer newsletter. You can unsubscribe at any time.