Structured outputs on the Claude Developer Platform

Guarantee responses match your JSON schemas and tool definitions with structured outputs.

  • ProductClaude Platform
  • DateNovember 14, 2025
  • Reading time4 min
  • Share

Update: Now generally available (GA) natively on the Claude Developer Platform and in Amazon Bedrock for Claude Sonnet 4.5, Opus 4.5, and Haiku 4.5. GA adds support for more complex schemas. (Feb 4, 2026)

Update: Now available on Claude Haiku 4.5—supported on the Claude Developer Platform, natively and in Microsoft Foundry. (Dec 4, 2025)

The Claude Developer Platform now supports structured outputs for Claude Sonnet 4.5 and Opus 4.1. Available in public beta, this feature ensures API responses always match your specified JSON schemas or tool definitions.

With structured outputs, developers can eliminate schema-related parsing errors and failed tool calls by ensuring that Claude's responses conform to a defined schema—whether you're extracting data from images, orchestrating agents, or integrating with external APIs.

Building reliable applications

For developers building applications and agents in production, a single error in data formatting can cause cascading failures. Structured outputs solves this by guaranteeing your response matches the exact structure you define, without any impact to model performance. This makes Claude dependable for applications and agents where accuracy is critical, including:

  • Data extraction when downstream systems rely on error-free, consistent formats.
  • Multi-agent architectures where consistent communication between agents is critical for a performant, stable experience.
  • Complex search tools where multiple search fields must be filled in accurately and conform to specific patterns.

Structured outputs can be used two ways: with JSON or tools. When used with JSON, you provide your schema definition in the API request. For tools, you define your tool specifications, and Claude's output conforms to those tool definitions automatically.

The end result is a reliable output, reduced retries, and a simplified codebase that no longer needs failover logic or complex error handling.

Customer Spotlight: OpenRouter

OpenRouter provides 4M+ developers access to all major AI models through a single, unified interface.

"Structured outputs have become a really valuable part of the agentic AI stack. Agents constantly ingest and produce structured data, so Anthropic’s structured outputs close a real gap for developers. Agent workflows run reliably, every time, and teams can focus on their customers rather than debugging tool calls,” said Chris Clark, COO, OpenRouter.

Getting started

Structured outputs is now available in public beta for Sonnet 4.5 and Opus 4.1 on the Claude Developer Platform, with support for Haiku 4.5 coming soon. Explore our documentation for supported JSON schema types, implementation examples, and best practices.

Transform how your organization operates with Claude

Get the developer newsletter

Product updates, how-tos, community spotlights, and more. Delivered monthly to your inbox.

Please provide your email address if you'd like to receive our monthly developer newsletter. You can unsubscribe at any time.