How and when to use subagents in Claude Code

A practical guide to Claude Code subagents: when they help, how to direct them, and the signals that tell you delegation is worth it.

  • ProductClaude Code
  • DateApril 7, 2026
  • Reading time17 min
  • Share

Claude Code handles complex, multi-step projects well, but long sessions accumulate weight. Every file read, every tangent explored, every half-finished thought stays in the context window, slowing responses and driving up token costs.

Consider building a new feature in a large TypeScript monorepo. The main work is the implementation, but side tasks keep appearing: trace how an existing service handles auth, find the shared util for date formatting, check whether the design system already has a component close to what you need. None of these need the full project context, and running them inside the main session adds noise. What if you could run them in parallel?

Enter subagents. A subagent is an isolated Claude instance with its own context window. It takes a task, does the work, and returns only the result. Think of subagents as the browser tabs of a Claude Code session: a place to chase a tangent without losing the main thread.

In this article, we discuss when it makes sense to use subagents, how to invoke them, and when the overhead isn't worth it.

What is a subagent?

Subagents are self-contained agents that operate with their own context windows. When Claude spawns a subagent, that assistant works independently to read files, explore code, or make changes. When it completes its task, the subagent returns only the relevant results to the main conversation.

Each subagent starts fresh, unburdened by the history of the conversation or invoked skills. Multiple subagents can run in parallel, and each can have different permissions: a research subagent might have read-only access, while an implementation subagent gets full editing capabilities.

Claude Code includes several built-in subagent types, including:

  • General-purpose agents for complex multi-step tasks
  • Plan agents that research codebases before presenting implementation strategies
  • Explore agents optimized for fast, read-only code search

Claude Code often spawns subagents on its own to handle assigned tasks. It's also possible to direct that behavior explicitly and to define reusable specialists that Claude delegates to automatically. Knowing when to reach for subagents is what makes the feature useful.

When should you use subagents?

Certain categories of work benefit clearly from subagent delegation. Learning to recognize them makes the feature far more effective.

Research-heavy tasks

When understanding how something works is a prerequisite to changing it, a subagent can explore the codebase and return a summary rather than dumping dozens of files into the conversation.

The signal: Gathering context requires reading dozens of files.

The benefit: The main conversation stays clean, and synthesized findings arrive instead of raw content.

Multiple independent tasks

When fixing errors across several files, updating patterns in multiple components, or making changes that don't depend on each other, parallel subagents complete the task faster.

The signal: Sub-tasks have no dependencies between them.

The benefit: Three subagents working simultaneously generally finish the task in less time.

Fresh perspective needed

When an unbiased review of an implementation is the goal, a subagent provides a clean slate because it doesn't inherit the assumptions, context, or blind spots from the primary conversation.

The signal: Verification is needed without conversation history influencing the analysis.

The benefit: Cleaner, more objective feedback.

Pro-tip: The /clear command also resets context and conversation history, providing a similarly unbiased slate, but at the cost of losing that history entirely. A subagent achieves the same fresh perspective while the main conversation stays intact.

Verification before committing

Before finalizing changes, an independent subagent can verify the implementation isn't overfitting to tests or missing edge cases.

The signal: A second opinion is warranted before committing code.

The benefit: Catches issues that familiarity with the code might obscure.

Pipeline workflows

When a task has distinct phases (i.e., design, then implement, then test), each stage benefits from focused attention.

The signal: Sequential stages with clear handoffs.

The benefit: Each subagent concentrates on its phase, without context from other stages creating noise.

‍Pro-tip: When a task requires exploring ten or more files, or involves three or more independent pieces of work, that's a strong signal to direct Claude toward subagents.

How to direct subagent usage

Several methods exist for invoking subagents, ranging from simple conversation to automated workflows. The right starting point depends on the workflow, and sophistication can be layered on as patterns emerge.

Conversational invocation

The most flexible approach is simply asking Claude to use subagents in conversation. This works across all Claude Code interfaces: terminal, VS Code, JetBrains, the web, and desktop applications.

Natural language patterns that reliably invoke subagents include:

  • "Use a subagent to explore how authentication works in this codebase"
  • "Have a separate agent review this code for security issues"
  • "Research this in parallel. Check the API routes, database models, and frontend components simultaneously"
  • "Spin up subagents to fix these TypeScript errors across the different packages"

Being explicit matters. Specify the scope, request parallel execution when tasks are independent, and describe the desired output.

Here's an effective prompt structure:

This prompt works because it clearly defines three independent tasks, explicitly requests parallel execution, and specifies the output format. Claude understands the intent and spawns appropriate subagents.

Tips for effective conversational invocation include:

  • Scope tasks clearly. "Explore how payments work" beats "explore everything."
  • Request parallelization explicitly. Say "these can run in parallel" or "work on all three simultaneously."
  • Specify what should be returned. Summaries, specific findings, or recommendations. Naming the output format helps Claude deliver it.
  • Ask for fresh context when unbiased analysis matters. "Use a subagent that does not see our previous discussion" ensures clean evaluation.

Pro-tip: When a subagent is taking a while, Ctrl+B sends it to the background. The conversation can continue while it runs, and results surface automatically when it finishes. The /tasks command shows anything running in the background.

Custom subagents

When the same kind of subagent keeps getting requested (a security reviewer, a test writer, a docs proofreader), it can be defined once as a custom subagent.

Claude then delegates to it automatically whenever a task matches its description, no prompting required.

Custom subagents live as markdown files in .claude/agents/ (project-level, shared with the team) or ~/.claude/agents/ (user-level, available across all projects). Each one gets its own system prompt, tool permissions, and optionally its own model.

The easiest way to create one is the /agents command, which walks through setup interactively and can generate a first draft from a description. The file can also be written by hand, for example:

With this in place, Claude routes matching work to the subagent automatically. It can also be invoked by name: "Have the security-reviewer look at the staged changes."

Custom subagents work best when:

  • A specialist should be available for Claude to delegate to automatically when a task matches
  • The work benefits from a tightly scoped system prompt and restricted tools
  • The configuration should be shared across a team or reused across projects

Pro-tip: The description field is what Claude uses to decide when to delegate. Be specific about the trigger conditions, not just the capability. "Reviews code for security issues before commits" routes better than "security expert."

For the full configuration reference, including permission modes and how project and user subagents interact, see our Claude Code subagents docs.

CLAUDE.md instructions

Custom subagents define who the specialists are. CLAUDE.md files define the rules for when Claude should reach for them. If every code review should go through a read-only subagent, or every architecture question should trigger a research pass first, CLAUDE.md is where that policy lives. Claude reads it at the start of every conversation, so the behavior stays consistent across sessions and teammates without anyone needing to remember to ask.

CLAUDE.md is a good fit for subagent instructions when:

  • Code reviews should always use read-only subagents
  • The project has specific research patterns Claude should follow
  • Consistent behavior is needed across team members and sessions

Here’s an example of a simple CLAUDE.md file that triggers a subagent given specific conditions:

With the above CLAUDE.md file, every code review request automatically uses the defined pattern, eliminating the need to specify it each time.

For more on CLAUDE.md files, see Customizing Claude Code for your codebase: setting up a CLAUDE.md file and our Claude Code CLAUDE.md file docs.

Skills

For complex multi-step workflows that run repeatedly, skills provide a reusable interface. Define a skill once in .claude/skills/, then invoke it with /skill-name or let Claude load it automatically when a task matches its description.

Skills differ from CLAUDE.md files in scope. CLAUDE.md files are always loaded and shape every interaction. A skill is loaded on demand, either because it was invoked explicitly or because Claude matched the current task to the skill's description field. That makes skills the right place for workflows that should be available but not applied to every prompt.

Skills fit well when:

  • Certain actions get run regularly
  • Different team members need access to the same complex operation
  • Standardizing how certain tasks are performed across the team matters

Here’s an example of a deep-review skill for comprehensive code review:

In the code snippet above, /deep-review triggers a three-part subagent analysis on demand. Because the description mentions reviewing staged changes before commits, Claude can also reach for this skill automatically when that context comes up.

A skill is a directory, not a single file. Alongside SKILL.md, it can hold templates Claude fills in, example outputs showing the expected format, or scripts Claude executes as part of the workflow. The legacy .claude/commands/ format was a single flat file, so everything had to live in the prompt itself.

For more on using skills with Claude Code, see our Claude Code skills docs.

Hooks

Hooks are user-defined shell commands, HTTP endpoints, or LLM prompts that execute automatically at specific points in Claude Code's lifecycle. Hooks can automate subagent workflows based on events. Hooks trigger on specific actions and run subagent tasks without manual invocation.

Hooks are the right tool when:

  • Every commit should be reviewed automatically before it's created
  • Security checks should run without anyone remembering to ask
  • CI-like quality gates belong in the local development process

Here is an example of a Stop hook that blocks Claude from ending its turn until a test is passed:

And the script at .claude/hooks/check-tests.sh:

When Claude finishes its turn, the Stop event fires. The script runs the test suite—if tests fail, it returns JSON with decision: "block" and a reason. Claude Code reads that, doesn't let Claude stop, and feeds the reason back into the conversation as instruction to keep working. The stop_hook_active guard at the top prevents infinite loops: if Claude is already continuing because of a previous stop-hook block, the script lets it exit.

Hooks represent the most automated approach to subagent orchestration. Conversational invocation or CLAUDE.md instructions are the better starting point; hooks come later, as workflows mature.

For complete hooks configuration, see Claude Code power user customization: how to configure hooks or our Claude Code hooks docs.

Practical patterns for using subagents

The following patterns demonstrate subagent direction applied to common scenarios.

Research before implementing

When adding a feature to unfamiliar code, delegating research to a subagent first keeps the implementation discussion informed rather than exploratory, for example:

A synthesized summary arrives instead of twenty files of raw context, and the implementation discussion starts from a solid foundation.

Parallel modifications

When the same pattern needs updating across multiple files, parallel subagents finish faster and maintain focus, for example:

Three subagents working in parallel complete in roughly the time one would take. Each focuses on its file without context from the others creating confusion or inconsistency.

Independent review

After implementing something complex, verification from a subagent that hasn't been influenced by the implementation journey catches what familiarity obscures, for example:

The review subagent evaluates the code without knowing what tradeoffs were considered, what approaches were rejected, or what assumptions were made. This outside perspective surfaces issues the main conversation might miss.

Pipeline workflow

For multi-stage tasks, chaining subagents with explicit handoffs between phases keeps each stage focused, for example:

Using a pipeline workflow, each stage in the task receives focused context. The design subagent isn't distracted by implementation concerns, the implementation subagent works from a clean spec, and the testing subagent evaluates the result independently.

When shouldn’t you use subagents?

While subagents are a useful feature, subagents carry overhead. Each one spins up its own context, consumes tokens, and adds a layer of indirection between the developer and the work. They're worth that cost when context isolation, parallelism, or a fresh perspective actually helps.

For smaller or tightly sequential tasks, sticking to the main conversation is usually simpler, for example:

  • Sequential, dependent work. When step two needs the full output of step one, and step three needs both, a single session handling the chain is usually cleaner than a relay of subagents passing state through files.
  • Same-file edits. Two subagents editing the same file in parallel is a recipe for conflict. In this scenario, keep tightly coupled changes in one context window.
  • Small tasks. For a quick fix or a focused question, the overhead of delegation outweighs the benefit. Just prompt or ask in your main conversation.
  • Too many specialist agents. It's tempting to define a custom subagent for everything, but flooding Claude with options makes automatic delegation less reliable. Most teams settle on a handful of well-scoped agents rather than a sprawling roster.
  • Work that needs agents to coordinate with each other. Subagents report back to the main conversation but can't talk to one another. For tasks where subagents need to communicate, use agent teams. With agent teams, subagents coordinate across separate sessions rather than within one, which makes them heavier and more expensive. For more guidance on when to use subagents vs Agent Teams, check out our Claude Code agent teams docs.

The signals described earlier (i.e., needing a second opinion, a lack of dependencies between sub-tasks, and extensive research) make it clear when delegation to a subagent is worth it.

Start conversational, automate later

Subagents deliver their full value when used deliberately. The automatic invocation Claude provides is helpful, but knowing when to delegate research, parallelize work, and request a fresh perspective produces better results than leaving it to chance.

When using subagents, start with conversational prompts. Notice which requests keep occurring and build automation as those patterns clarify. The goal is to make subagent delegation effortless, so your attention stays on the work that matters.

Transform how your organization operates with Claude

Get the developer newsletter

Product updates, how-tos, community spotlights, and more. Delivered monthly to your inbox.

Please provide your email address if you'd like to receive our monthly developer newsletter. You can unsubscribe at any time.