T. Rowe Price brings more of Claude to its investment process

T. Rowe Price's portfolio managers and analysts are working with Claude and Claude Cowork on fundamental research, and its developers are building investment tools with Claude Code.

  • Category Enterprise
  • Product Claude apps, Claude Code, Claude Cowork
  • Date September 10, 2026
  • Reading time 4 min
  • Share

T. Rowe Price, a global investment management firm, and Anthropic today announced the expansion of Claude across the firm’s investment organization. Portfolio managers and analysts at the global investment management firm are working with Claude and Claude Cowork on their research, and its developers are building investment tools with Claude Code.

T. Rowe Price is an active manager, so its investment decisions rest on its own fundamental research. Analysts and portfolio managers read and evaluate large volumes of information, then apply their judgment to reach a view. The firm's goal with using Claude is to give them more capacity for this type of work.

How T. Rowe Price uses Claude

The firm is using Claude for three areas of the investment process:

  • Research. Investment professionals ask Cowork to synthesize complex information, which leaves more time for analysis and debate.
  • Multi-step processes. Teams work with Cowork on knowledge-intensive tasks where consistency and oversight matter.
  • Tool building. Developers work with Claude Code to build and improve tools that support investment and operating teams.

All of this runs under the AI leadership model T. Rowe Price announced in August, which places AI leaders inside Investments and Global Distribution and charges T. Rowe Price Labs, the firm’s enterprise AI and data innovation hub, with evaluating and scaling AI across the firm. Each application is owned by the business, governed by the firm's standards for responsible use, and built so that human judgment and accountability stay at the center of client outcomes.

"Most enterprise AI deployments start with the back office. T. Rowe Price started with the people who pick the securities," said Peter Nolan, Head of Asset and Wealth Management at Anthropic.

Eric Veiel, President, Co-head of Global Investments, and Chief Investment Officer at T. Rowe Price, described Claude as an extension of a research process that has served the firm's clients for nearly 90 years. "Claude lets our investment professionals cover more ground and go deeper on what matters," he said.

What's next

This work fits into T. Rowe Price’s broader AI efforts, which include training, talent development, and responsible-use guidance to help associates build confidence using AI while keeping human judgment and client focus front and center. The firm's stated ambition is to lead the investment management industry in how AI is applied to investing, to running the firm, and to serving clients.

Get started with Claude Enterprise today.

Transform how your organization operates with Claude

Get the developer newsletter

Product updates, how-tos, community spotlights, and more. Delivered monthly to your inbox.

Please provide your email address if you'd like to receive our monthly developer newsletter. You can unsubscribe at any time.