Introducing the Claude Team plan and iOS app

Claude now offers a Team plan with increased usage and a free iOS app.

  • ProductClaude apps
  • DateMay 1, 2024
  • Reading time5 min
  • Share

Today, we’re announcing two updates for Claude: a new Team plan and an iOS app.

  • The Team plan enables ambitious teams to create a workspace with increased usage for members and tools for managing users and billing. It’s the best way for teams across industries to leverage our next-generation Claude 3 model family. This plan is available for $30 per user per month.
  • The Claude iOS app is available to download for free for all Claude users. It offers the same intuitive experience as mobile web, including syncing your chat history and support for taking and uploading photos.

Claude is designed to help individuals—and now teams—harness the power of the industry’s most advanced AI models. Whether you need a partner for deep work, a knowledgeable expert, a creative collaborator, or an assistant that’s available instantly, Claude augments every employee's capabilities and enables businesses to achieve new levels of productivity to drive better results.

Team plan

Claude enables companies to shape their workflows based on their teams' unique needs and goals, rather than being limited by their existing tools. Built with security and data privacy in mind, Claude helps protect sensitive business information.

The new Team plan features:

  • Increased usage: Provides greater usage per user compared to our Pro plan, enabling every teammate to significantly increase the number of chats they can have with Claude.
  • Access to the Claude 3 model family: Offers the full Claude 3 model family—including Opus, Sonnet, and Haiku—providing teams and business users a suite of cutting-edge AI models tailored for different use cases. Choose the best-suited model for your specific business needs.
  • 200K context window: Enables businesses to process long documents (e.g., research papers, legal contracts), discuss complex topics (e.g., financial forecasting, product roadmapping), and maintain multi-step conversations (e.g., customer support inquiries, project planning discussions), helping individuals and teams gain deeper insights from their data.
  • Admin tools and billing management: Introduces administrative tools to conveniently control user and billing management for easier onboarding and less overhead.
  • Everything in Pro: Includes all Claude Pro features including priority access during high-traffic periods, early access to new features, greater usage rates, and more.

In the coming weeks, we will be releasing additional collaboration features, including citations from reliable sources to verify AI-generated claims, integrations with data repositories like codebases or CRMs, and iterating with colleagues on AI-generated documents or projects—all while maintaining the highest standards of security and safety.

The Team plan is $30 per user per month, with a minimum of 5 seats. To get started with the Team plan, sign up here.

‍
iOS app

We’re also announcing the launch of the Claude iOS app, so you can access Claude from anywhere, any time.

The Claude iOS app features:

  • Seamless syncing with web chats: Pick up where you left off across devices.
  • Vision capabilities: Use photos from your library, take new photos, or upload files so you can have real-time image analysis, contextual understanding, and mobile-centric use cases on the go.
  • Open access: Users across all plans, including Pro and Team, can download the app free of charge.

Early testers report that the Claude app is exceptional for brainstorming ideas on the go, getting quick answers to questions, or analyzing scenes and images from the real world. Our new iOS app puts the power of frontier intelligence in your back pocket.

To download the iOS app, find us on the Apple App Store.

Transform how your organization operates with Claude

Get the developer newsletter

Product updates, how-tos, community spotlights, and more. Delivered monthly to your inbox.

Please provide your email address if you'd like to receive our monthly developer newsletter. You can unsubscribe at any time.

Introducing the Claude Team plan and iOS app | Claude by Anthropic