The advisor strategy: Give agents an intelligence boost

Pair Opus as an advisor with Sonnet or Haiku as an executor, and get near Opus-level intelligence in your agents at a fraction of the cost.

  • ProductClaude Platform
  • DateApril 9, 2026
  • Reading time4 min
  • Share

Developers who want to better balance intelligence and cost have converged on what we call the advisor strategy: pair Opus as an advisor with Sonnet or Haiku as an executor. This brings near Opus-level intelligence to your agents while keeping costs near Sonnet levels.

Today we're introducing the advisor tool on the Claude Platform to make the advisor strategy a one-line change in your API call.

Build cost-effective agents with the advisor strategy

With the advisor strategy, Sonnet or Haiku runs the task end-to-end as the executor, calling tools, reading results, and iterating toward a solution. When the executor hits a decision it can't reasonably solve, it consults Opus for guidance as the advisor. Opus accesses the shared context and returns a plan, a correction, or a stop signal, and the executor resumes. The advisor never calls tools or produces user-facing output, and only provides guidance to the executor.

This inverts a common sub-agent pattern, where a larger orchestrator model decomposes work and delegates to smaller worker models. In the advisor strategy, a smaller, more cost-effective model drives and escalates without decomposition, a worker pool, or orchestration logic. Frontier-level reasoning applies only when the executor needs it, and the rest of the run stays at executor-level cost.

In our evaluations, Sonnet with Opus as an advisor showed a 2.7 percentage point increase on SWE-bench Multilingual1 over Sonnet alone, while reducing cost per agentic task by 11.9%.

The advisor tool

We’re bringing the advisor strategy to our API with the advisor tool, a server-side tool which Sonnet and Haiku know to invoke when they need guidance or help with a specific task.

In our evaluations, Sonnet with an Opus advisor improved scores across BrowseComp2 and Terminal-Bench 2.03 benchmarks while costing less per task than Sonnet alone.

The advisor strategy also works with Haiku as the executor. On BrowseComp, Haiku with an Opus advisor scored 41.2%, more than double its solo score of 19.7%. Haiku with an Opus advisor trails Sonnet solo by 29% in score but costs 85% less per task. The advisor adds cost relative to Haiku alone, but the combined price is still a fraction of what Sonnet costs, making it a strong option for high-volume tasks that require a balance of intelligence and cost.


Declare advisor_20260301 in your Messages API request, and the model handoff happens inside a single /v1/messages request—no extra round-trips or context management. The executor model decides when to invoke it. When it does, we route the curated context to the advisor model, return the plan, and the executor continues all within the same request.

response = client.messages.create(
    model="claude-sonnet-4-6",  # executor
    tools=[
        {
            "type": "advisor_20260301",
            "name": "advisor",
            "model": "claude-opus-4-6",
            "max_uses": 3,
        },
        # ... your other tools
    ],
    messages=[...]
)

# Advisor tokens reported separately
# in the usage block.

Pricing. Advisor tokens are billed at the advisor model's rates; executor tokens are billed at the executor model's rates. Since the advisor only generates a short plan (typically 400-700 text tokens) while the executor handles the full output at its lower rate, the overall cost stays well below running the advisor model end-to-end.

Built-in cost controls. Set max_uses to cap advisor calls per request. Advisor tokens are reported separately in the usage block so you can track spend per tier.

Works alongside your existing tools. The advisor tool is just another entry in your Messages API request. Your agent can search the web, execute code, and consult Opus in the same loop.

Get started

The advisor tool is available now in beta natively on the Claude Platform. To get started:

  1. Add the beta feature header: anthropic-beta: advisor-tool-2026-03-01
  2. Add the advisor_20260301 tool to your Messages API request
  3. Modify your system prompt based on your use case

We recommend running your existing eval suite against Sonnet solo, Sonnet executor with Opus advisor, and Opus solo. Explore the docs to learn more.

Footnotes

  1. SWE-bench Multilingual: Sonnet 4.6 solo used adaptive thinking. Sonnet 4.6 + Advisor used our suggested system prompt for coding with thinking turned off. Both runs used high effort with bash and file editing tools. Scores are averaged over five trials of 300 problems across nine languages. Opus 4.6 was used as the advisor model in all runs.
  2. BrowseComp: All runs used thinking turned off with web search and web fetch tools. Sonnet 4.6 runs used medium effort. Sonnet 4.6 + Advisor used our suggested system prompt for coding; Haiku 4.5 + Advisor did not. No programmatic tool calling or context compaction. Scores are based on 1,266 problems with one attempt per problem. Opus 4.6 was used as the advisor model in all runs.‍
  3. Terminal-Bench 2.0: All runs used thinking turned off with bash and file editing tools. Sonnet 4.6 runs used medium effort. Neither advisor run used our suggested system prompt for coding. Each task ran in an isolated pod with 3x resource allocation and a 1x timeout. Scores are averaged over five attempts per task across 89 tasks. Opus 4.6 was used as the advisor model in all runs.

Transform how your organization operates with Claude

Get the developer newsletter

Product updates, how-tos, community spotlights, and more. Delivered monthly to your inbox.

Please provide your email address if you'd like to receive our monthly developer newsletter. You can unsubscribe at any time.