The AI-native SDLC playbook

How to transform your software development lifecycle with AI—stage by stage.

‍

  • Product Claude Enterprise, Claude Code, Claude Tag
  • Author Louis Claxton
  • Date August 21, 2026
  • Reading time 40 min
  • Share
Prefer a PDF?
This playbook is also available for download — the same six stages, plays, and worked examples, laid out for reading offline or sharing with your team.
Download the PDF ↓

Code is no longer the bottleneck

Organizations have started using AI to write code at a speed unthinkable one year ago, yet the processes around the code haven't changed at the same pace.

Many engineering teams still have the same approval gates, reviews, handoffs, and policies, stalling productivity gains made by using agentic coding solutions like Claude Code.

The software development lifecycle (SDLC) is the process that takes software from idea to production. Most organizations run some version of the same six stages, covering planning, design, building, testing, deploying, and maintaining software. Traditionally, each stage is a discrete phase owned by a different role. Product managers write requirements, technical architects turn them into designs, engineers build the designs, QA teams at regulated enterprises verify it, releases teams ship it, and operations monitors what is running. Work moves between the phases through documents, tickets, and sign-offs.

The traditional software development lifecycle (SDLC) is process-heavy to ensure accountability and control at each step. However, the traditional SDLC was designed to maximize efficiency in an era where the most time-consuming and expensive stage was writing and implementing code, which is no longer the case. PRDs, estimation rituals, and product security reviews all existed to force alignment during what could be weeks, months, or quarters of development work.

The traditional SDLC also features controls that assume every step is performed by humans. The organizations generating the most value have rebuilt their process around what agentic AI can now do, while ensuring that humans stay in the loop. In this guide, we walk through several of our Applied AI team's best practices for integrating Claude internally across each stage of the SDLC to accelerate development and make processes run faster, inspired by working with our customers.

When code is no longer the bottleneck and the build phase runs faster than the traditional SDLC allows for, three things become true:

  • The bottleneck moves to the steps to the left and right of the build phase. This is mainly plan, review/test, and deploy, which still run at human speed.
  • The controls stop matching reality and become intractable. Reviewing each line by hand made sense when a person had written it, but it can't keep up once agents write most of the diff.
  • Governance costs increase because exceptions still route through meetings and committees that meet weekly or monthly.
Build is no longer the constraint — the human-speed steps around it are. Human-speed stages keep their length while build collapses to hours.

Let's use a security bottleneck as an example. Security teams are sized for human output, so when agents multiply code output, either the review queue builds or code ships under-reviewed. A regulated organization can't accept either outcome, so its security and policy checks have to keep pace with the agents.

To better realize the productivity gains of and secure agentic AI, the traditional SDLC lifecycle requires the same level of transformation as the implementation phase has undergone.

What is an AI-native SDLC?

The AI-native SDLC is a reimagined process that combines the old control objectives with new enforcement. Instead of a linear flow, the process becomes a loop, and AI is embedded at each point. The AI-native SDLC promotes automated handover and triggering of subsequent plays, helping to address the manual and clunky nature of handoff between the phases of the traditional SDLC.

You'll also hear this shift called the agentic SDLC, the AI SDLC, or simply agentic software development — the labels differ, but they describe the same thing.

The shifts across the six stages of an AI-native SDLC

The table below highlights the ends of the spectrum between traditional SDLC and AI-native SDLC, supported by Claude. Most organizations sit somewhere between the two columns.

StageTraditional SDLCAI-native SDLC
PlanRequirements gathered by committee, distilled through workshops and sign-offs, written up by handClaude synthesizes pain points straight from the sources and captures them within intent.md which is human readable and machine actionable
DesignSpec written by analysts, parsed by designersRequirements and design compressed into one working session with an agent, guided by standards encoded as skills, versioned in git
BuildTests and code are handwritten and documentation is written after the main development happensTests and code are generated by AI and institutional knowledge is maintained as versioned machine-readable CLAUDE.md files and skills
TestQA gates at stage boundariesContinuous evals woven through implementation
DeployHumans review every line of code and governance occurs in review cycles, often inconsistentlyLayers of agentic review with human review reserved for regulated and critical code. Governance is enforced as the AI acts, with hooks as approval gates
MaintainHumans watch production for bugsAgents monitor live deployments. Any breached control band is diagnosed and written back into the loop as a new intent.md

The thread running through the right-hand column is the committed artifact. Each stage ends by writing one to version control (including intent.md, spec.md, plan.md, the diff and its tests, the PR with its review findings, and the incident record) and the next stage begins by reading it. For the early stages, .md files are the predominant artifact because a product owner and an agent can both read and act on the same file. From Build onward, the artifact is code and its records. The chain of commits is also the audit trail: who asked for what, what the agent produced, and who approved it.

Humans remain accountable for every decision that requires judgment. In the agentic SDLC world, the human attention shifts along with the artifacts that must be reviewed.

Every stage commits an artifact the next stage can read. Together, the intent, the spec, the plan, the diff and the review findings are the audit trail.

Plays

The plays are the core of the playbook and are grouped into six non-linear stages (Plan, Design, Build, Test, Deploy, Maintain), which together cover the complete lifecycle.

Each play covers:

  • What changes;
  • Getting started;
  • Concrete steps for implementation;
  • Governance considerations; and
  • How you measure whether it worked.

The steps are modular and organizations may choose to prioritize transforming different stages at different times based on their unique needs. Each play names its dependencies under "Prerequisites," which the dependency graph further illustrates.

A stage ends by committing an artifact with the commit initiating the next stage. An accepted intent.md triggers the requirements and design pass, an approved spec.md triggers plan mode, a merged PR triggers the pipeline, and a breached control band in production writes the next intent.md and so the loop continues.

First, you prompt each step by hand with the end state being a loop in which each accepted artifact fires the next gate. Human attention concentrates at the gates, reviewing what the agent flagged rather than starting each stage from scratch.

The plays are listed with stage; the arrows give the order to adopt them in. The two are not the same. Start with any clay play — nothing points into it, so it needs nothing first. For any other play, the arrows pointing into it are the plays to adopt before it.
01

Plan

Ideas stop waiting for someone to write them up. Intent is captured once, in the originator's own words, as a version-controlled artifact the next stage can act on.

Capture as intent.md

The intent.md, which kicks off the software development process, can enter through different routes. A person has an idea, a ticket is filed, or an incident is surfaced via an alert (see Stage 6: Maintenance).

When a person has an idea, they brainstorm with Claude and produce a markdown proto-spec. In the traditional SDLC, the same person must then convince a member of the product team to write the idea up with them or on their behalf.

The proto-spec generated by Claude is human readable, version-controlled, and immediately consumable by the next stage. The proto-spec is saved as an intent.md.

Regardless of whether the intent originates from an event trigger or an agent, the same steps apply: the product owner reviews and corrects the agent-written intent.md before it is committed.

TraditionalAn idea passes through backlog entries, user stories, story points, and refinement meetings before anyone can act on it. Ownership transfers at each handoff, so what reaches engineering is several steps removed from what the originator meant.
AI-nativeThe originator brainstorms with Claude and writes the result down as intent.md, a proto-spec in the originator's own terms. The artifact contains what is wanted, why, and under which constraints. Repeat processes are encoded via skills.
Getting started
Prerequisites
None.
Infrastructure
Claude access for people who are not engineers (claude.ai or Cowork); an agreed intent.md template; a shared, version-controlled home for intent that the product owner watches. For a single product the simplest home is an intent/ folder in the product repo. This setup keeps the artifact chain next to the code derived from it. A dedicated intent repo is only worth the overhead when intent spans many repositories, and in a monorepo it is a directory. The Stage 3: Build sidebar covers how this home relates to a Jira or requirements tool that already holds the record.

Setting this up is a one-time task for the platform or engineering team. A technical team member needs to stand up the intent home and decide who can write to it, since many contributors will come from across the organization.

Once the repository exists, contributors without git experience don't need to use git directly. Instead a connector to the version-control system (e.g. GitHub) lets Claude commit markdown files on their behalf from claude.ai or Cowork.

How to execute it

  1. The originator describes the problem to Claude in their own words. The originator may describe what they cannot do today, who is affected by the idea, what better looks like, or what is out of scope. No formal language is required.
  2. Brainstorm until the idea is concrete. Claude asks the questions an analyst would ask: scope, users, constraints, and what success looks like.
  3. Ask Claude to write the result as intent.md using the organization's template, which can be encoded as a skill set up by a technical team member and signed off by a lead. This can cover the problem, proposed outcome, affected users and systems, constraints, and open questions.
  4. The originator corrects anything Claude misunderstood.
  5. Commit intent.md to the shared home. Author and timestamp join the record, and the product owner picks the idea up from there.
# Intent: claims status self-service
Author: J. Ortiz (claims operations). Status: draft.

## Problem
Customers phone the contact center to ask where their claim is.
Handlers spend roughly a third of call time on status-only queries.

## Proposed outcome
Customers see claim status, next step and expected date in the portal.

## Affected users and systems
Claims handlers, portal team, claims-core API.

## Constraints
No new PII in the portal session. Existing authentication only.

## Open questions
Do third-party loss adjusters need access too?

Governance considerations

The evidence is the committed intent.md, which lists the author, the timestamp and the full revision history. It's logged in the git history of the intent home. The product owner approves, and the accept or reject decision that sends the intent into Stage 2: Design is recorded as the merge or the closing review.

How to measure it
Leading indicator
Time from first conversation to a committed intent.md, read from git history on the intent home, which records author and time stamp. The expectation is to fall from a multi-week elicitation and refinement cycle to hours.
Lagging indicator
The survival rate, or the share of intent.md files that the product owner accepts into Stage 2: Design rather than closes. The accept or reject decision is recorded as the merge of the artifact or the closed review. Additionally, the number of changes made to the intent.md that are made after the first spec.md commit for the same change.
02

Design

Requirements and design collapse into one session. Policy is applied while the spec is written, not discovered in a review weeks later.

Requirements and design

Once approved by the product owner, Claude takes the accepted intent.md and produces a requirements and design spec. This is guided by the organization's skills for brand, security, compliance, and UX.

The product owner reviews that spec, but doesn't write it. The goal of this process is to create a spec the engineering team can plan against, with flagged areas of concern.

Front-end work is the clearest example. Once the intent.md is accepted, the product owner mocks the design up in Claude Design (beta) from the intent.md, iterates on the mock, and then exports it to Claude Code to build.

TraditionalRequirements and design are separate phases run by separate teams. Analysts formalize the idea into requirements and designers then parse those back into a design. The separation exists for accountability, but it is slow and lossy.
AI-nativeBoth phases happen in a single prompted session. Claude takes intent.md and produces a requirements and design spec, constrained by the organization's skills, with areas of concern flagged.
Getting started
Prerequisites
Write an intent.md file, with brand, security, compliance, and UX policies written as skills.
Infrastructure
A product owner with Claude access. No engineering skill is required.

How to execute it

  1. The product owner opens a session with the organization's skills available and attaches the intent.md.
  2. The product owner's prompt points at the intent.md, names the constraints, and demands flagged concerns. Run it by hand at first, then codify it as an organization-level slash command. From there make the acceptance of intent.md in the intent home the trigger, with a non-interactive job that fires on the merge, runs the pass with the organization's skills loaded, and commit spec.md as a pull request (the CI/CD play in Stage 5: Deploy covers the plumbing). From that point the product owner's first involvement is the review.
  3. The same product owner reviews the spec against the idea. Does the spec solve the stated problem, and are the open questions from intent.md answered or carried forward?
  4. Work through the flagged concerns first as they are the points an analyst would have escalated. The product owner resolves each one with its policy owner before engineering sees the spec.
  5. Commit spec.md alongside intent.md. The file pair records what was asked for and what was decided.
  6. The product owner decides whether the spec and intent progress to build, consulting a technical lead for anything the organization classes as higher risk. A human team mate always makes this call, and accepting the spec is what starts the plan mode play in Stage 3: Build.

What it looks like (the prompt)

Read the attached intent.md and produce a requirements and design spec for integrating it into our existing codebase. Apply the skills available to you so the plan conforms to our brand guidelines, security policies and UX standards. Document the spec fully as spec.md, ready to hand to the engineering team. Describe clearly any areas of concern, especially where you cannot satisfy contradicting policies.

Governance considerations

Instead of being discovered in a review weeks later, the live policy is read and applied while the spec is written. The organization's skills are applied as constraints on the spec. The spec, the prompt that produced it, and the skill versions in force are all logged in version control. The product owner signs off the spec, and routes flagged concerns to the named policy owners.

How to measure it
Leading indicator
Elapsed time between the intent.md commit and the spec.md commit for the same change (two git timestamps), compared with the old requirements-plus-design cycle.
Lagging indicator
Requirements rework after build starts. Count spec.md commits dated after the first plan.md commit for the same change. Git log will give this directly.
03

Build

Nothing is implemented without an accepted plan. Institutional knowledge becomes files the agent reads, and the guardrails run as code rather than as habits.

Claude Code plan mode as the default starting point

Engineers start Claude Code sessions in plan mode, give Claude the approved spec.md from Stage 2: Design, and let it interview them, iterating on the plan until the engineer is happy with it.

TraditionalAn engineer reads the design and starts writing code. How the change will be made, down to which files and which tests, stays in the engineer's head or at best a ticket comment. Nobody else can review it. The first thing a reviewer sees is the finished diff, and by then rework is slow.
AI-nativeWork starts with a written plan that Claude produces in plan mode, where it can read the codebase without changing anything. The engineer corrects the plan before code is written, and the approved version is committed as plan.md for later stages to check against.
Getting started
Prerequisites
The intent artifact (intent.md or spec.md) if one exists, and the CLAUDE.md file helps.
Infrastructure
Claude Code with access to the repository.

How to execute it

  1. The engineer starts the session in plan mode with Claude.
  2. The engineer gives Claude the intent.md and the spec.md and asks for an implementation plan that names the files that change, the order of the work, and the tests that prove it.
  3. Interrogate the plan by asking what the change could break, which step is most risky, and what other options Claude chose not to do.
  4. Iterate until an engineer who has never seen the conversation could implement the change from the plan alone.
  5. Commit the approved plan as plan.md. The plan joins the audit trail, and the PR review play (Stage 5: Deploy) checks the eventual diff against it.
  6. Accept the plan and let Claude implement. With a solid plan, the implementation is often a single pass.
  7. When implementation departs from the plan, update plan.md in the same commit. Consider using a hook to enforce synchronization between the two.

What it looks like (plan.md)

# Plan: claims status self-service (from intent.md 2026-06-02)

## Files that change
portal/src/claims/StatusPanel.tsx (new), claims-api/routes/status.py,
claims-api/tests/test_status.py

## Order of work
1. Add the status endpoint behind existing auth.
2. Panel against the endpoint.
3. Wire into the portal nav.

## Risks
The claims-core API rate-limits at 50 rps; the panel must cache.

## Proof
test_status.py covers the four claim states; screenshot matches the
approved mock.

Governance considerations

Design review happens before any code is generated, when changing course is still a matter of editing a document. Plan mode enforces this itself, since Claude cannot edit files until the engineer accepts the plan. The plan and its revisions are logged along with who accepted it. Routine changes are approved by the engineer, and anything the organization classes as higher risk goes to a tech lead or architect.

How to measure it
Leading indicator
Share of changes that merge from the first implementation pass, and time from plan approval to merged PR with the required data within the PR metadata.
Lagging indicator
Rework cycles per change, again from the PR metadata, and how often the merged diff still matches the committed plan.md.

Claude Code on auto mode

Claude Code can also run in auto mode, where the engineer approves the plan and, once happy and iterated upon, Claude applies each change without a per-edit prompt. As the guardrails from the later plays mature (a tuned CLAUDE.md, skills that encode policy, hooks that block unsafe actions, and a test suite Claude can run), auto-accept becomes the default for routine work: a tight spec.md, a small blast radius, and code the tests already cover.

The shift is now away from the user watching the agent make the edits and reviewing actions, towards the review of artifacts after longer autonomous sessions. Auto-accept mode further enables parallelism across individuals and the team when used with worktrees and is fundamental to running the SDLC autonomously and closing the loop as described in Stage 6: Maintenance.

Sidebar

Legacy systems and the source of truth

Applies to every artifact the process produces.
Existing SDLC processes likely already track artifacts, just not in markdown files. Work items may be in Jira, requirements in a tool with regulatory traceability built in, designs in Figma, and change approvals with a change board. Those systems are hard to displace because auditors and regulators already accept them and other teams depend on them, so the AI-native SDLC has to fit around what exists.
When transitioning to the AI-native SDLC, for every artifact the process produces, name one system as the source of truth, with everything else holding a copy or a link to the original. The configurations below can be set up to have one source of truth, with the choice differing per artifact:
The repo as the source of truth. The markdown artifacts are the authoritative record and the legacy system references files within commits. This can be one of the cleanest configurations for engineering-led organizations, as all records live in one tool with one timestamp authority.
The legacy system as the source of truth. Jira, ServiceNow, or the requirements tool holds the authoritative record and the markdown artifacts are working copies. Claude reads the record at the start of the session and writes the outcome back through an MCP connector in the same session that produced the spec or the plan.
Linkage as the minimum bar. All artifacts note the record ID and all legacy records contain the commit SHA of the markdown file. Linkage is a good place to start when transitioning to the AI-native SDLC, accepting that there are two sources of truth.
Both the legacy system and the markdown-first system can coexist, so long as there is a link between the two or one is declared the source of truth.

The CLAUDE.md

CLAUDE.md gives Claude the context a new joiner would need, covering conventions, commands, architecture, and the mistakes the team sees most often. Knowledge that used to sit in people's heads and on wikis becomes a file the agent reads at the start of every session, maintained by the whole team and iterated on whenever a mistake is made.

Getting started
Prerequisites
None.
Infrastructure
A repo, Claude Code installed, and one engineer who knows the codebase well.

How to execute it

  1. Run /init in the repo. Claude generates a starting CLAUDE.md from what it finds.
  2. Cut the generated file down to what a new joiner would need on day one. Keep the build, test and lint commands, the conventions that matter, and the things Claude keeps getting wrong.
  3. Check CLAUDE.md into git at the repo root so the whole team shares one version and changes are reviewed like code.
  4. A working rule helps here. When Claude makes a mistake twice, the correction goes into CLAUDE.md.
  5. Keep it under a page, because Claude reads all of it at the start of a session and anything stale is taking up context for no benefit.

What it looks like (CLAUDE.md)

# Payments service

## Commands
- Build: make build
- Test: make test (unit), make itest (integration, needs docker)
- Lint: make lint (runs in CI; fix before pushing)

## Conventions
- Java 21, Spring Boot 3. No new Lombok.
- Money is always BigDecimal, never double.
- Every endpoint needs an integration test in src/itest.

## Architecture
- api/ holds REST controllers, core/ holds domain logic,
  adapters/ talks to external systems.
- Kafka events are defined in schemas/; never edit generated classes.

## Things Claude gets wrong
- Do not bump dependency versions; the platform team owns them.
- The legacy v1/ package is frozen; changes go in v2/.

Governance considerations

CLAUDE.md is version controlled, so the instructions the agent works to are reviewable and auditable. Team conventions are applied through the file, changes to it are logged in git history, and code owners approve those changes in PR review.

How to measure it
Leading indicator
How often Claude repeats a mistake CLAUDE.md should have caught. The corrections or changes to the CLAUDE.md should be tracked within the git history.
Lagging indicator
Time to first merged PR for a new member of the team from PR history.

Skills as institutional knowledge

Skills are how an organization makes its institutional knowledge operational. The instructions are explicit, version-controlled, applied broadly, and updated centrally when policy changes. The rule of thumb: write a skill for institutional knowledge that must be applied consistently; don't write a skill for components that belong in CLAUDE.md or a prompt.

Getting started
Prerequisites
None required. Having a CLAUDE.md helps, because it keeps the agent's working knowledge in the repo, but a skill does not depend on it.
Infrastructure
One policy with a named owner and a written source of truth.

How to execute it

  1. Pick one piece of knowledge that is enforced inconsistently today. This could be a security standard, an API design convention, or a brand rule.
  2. Write it as a skill, a folder containing a SKILL.md whose frontmatter says when it triggers and whose body says what to do. An engineer writes it from the policy owner's source of truth, using Claude to help.
  3. Put the skill in the repo at .claude/skills/<name>/ so it ships with the code, or distribute it organization-wide through a plugin.
  4. Test that the skill triggers. Ask Claude to do the relevant task in different ways and confirm the skill loads each time.
  5. When the policy changes, change the skill and have the policy owner sign off the change.
  6. Engineers pick up the new version automatically in their next session.

What it looks like (.claude/skills/secure-api-review/SKILL.md)

---
name: secure-api-review
description: Apply the API security standard. Use whenever creating or
  modifying an external-facing endpoint, reviewing API code, or
  generating an OpenAPI spec.
---
# Secure API review

When you create or change an API endpoint:
1. Authentication: every endpoint requires the gateway JWT;
   no anonymous routes outside /health.
2. Input validation: validate request bodies against the OpenAPI
   schema and reject unknown fields.
3. Audit: every state-changing endpoint emits an audit event with
   actor, action, entity and timestamp.
4. Data classification: fields tagged pii in the schema must never
   appear in logs or error messages.

Run scripts/check-endpoints.sh and include its output in your summary.

Governance considerations

A skill is a control, though an advisory one. It makes Claude likely to apply the policy while the code is written, and nothing forces a session to comply with it. A policy that must always hold needs something deterministic behind the skill, such as a hook that blocks the action or a review pass that re-checks the policy at the PR. The skill makes violations rare and the hook makes them close to impossible. Skill invocations are logged in session traces, and the policy owner reviews skill changes like code.

How to measure it
Leading indicator
Time from the policy owner approving a policy change to the updated skill merging, taken from the PR on the skill folder.
Lagging indicator
PR reviews findings that cite the policy, which should fall towards zero once the skill is applying the policy while the code is written. Where the findings don't fall towards zero, either the skill isn't triggering or its text has drifted from the official policy.

Hooks as build-time guardrails

A skill is an advisory control while a hook is the deterministic layer behind it. Most of Claude's actions are file edits and shell commands during implementation, so the build phase is where hooks can end up firing most often.

Build-phase hooks can:

  • Block edits to protected paths such as generated classes or a frozen package;
  • Run the formatter and linter after file edits so drift never accumulates;
  • Keep credentials out of the diff.

Back any skill whose policy has to hold without exception. A hook runs on each action that matches it, so build-phase hooks should be fast and scoped to the file that changed. Heavier checks such as the full test suite belong at the commit or the PR.

A hook that asks a human for approval belongs with the gates in Stage 5: Deploy, because an approval prompt during the build puts a person back on the critical path of all the sessions running in parallel.

Parallel sessions and subagents

One engineer can drive several streams of work at once.

A parallel session is another full Claude Code instance, working a separate task in its own git worktree. Each independent session knows nothing about the others, and the engineer steering them is the only thing they share.

A subagent runs inside a single session as a scoped helper with its own context window and tool limits and suits jobs that recur in multiple tasks such as verifying the app runs as expected.

Parallel sessions raise the number of tasks an engineer can have in flight, while subagents keep each session focused on its own task. The engineer's job is steering and reviewing all of them.

TraditionalOne engineer works one task at a time and spends a significant portion of their day or week on builds, tests and reviewers. Switching between tasks while waiting is possible, but the context switch is tiring enough that few people choose to.
AI-nativeOne engineer runs several Claude sessions at once, each in its own worktree on its own task. Repeated jobs become subagents with their own context and tool limits. The engineer's job shifts to orchestrating, and eventually, to building and monitoring loops.
Getting started
Prerequisites
The CLAUDE.md, since all sessions read the file. The feedback loop (Stage 4: Test) also helps here, because less supervision from the engineer is needed when a session can verify its own work.
Infrastructure
A git repository, since isolation comes from worktrees and permission settings tuned so sessions are not waiting on approval prompts for commands the organization considers safe.

How to execute it

  1. The engineer splits the work into tasks that touch different files, using the plan from the plan mode play (Stage 3: Build) to see where the work is independent. Tasks that share files run in a single session, one after another.
  2. Each parallel task gets its own worktree, for example claude --worktree feature-auth in one terminal and claude --worktree fix-rate-limit in another. A worktree is a separate checkout on its own branch, which stops sessions colliding on files.
  3. Two or three sessions is a sensible starting point. The practical ceiling is how many streams one person can review properly, so add sessions only while review is keeping up.
  4. Turn repeated jobs into subagents, as defined in markdown files in .claude/agents/, each with a name, a description of when to use it, and the tools it may touch. Examples include a code simplifier that strips needless complexity after the main agent finishes, a verifier that runs the app and checks behavior, a researcher that explores the codebase and reports back without flooding the main context. Check the definitions into git so the whole team shares them.

What it looks like (.claude/agents/verifier.md)

---
name: verifier
description: Runs the app and checks the change works before the session
  reports done
tools: Bash, Read
---
Start the app with make run. Exercise the changed behavior and the two
nearest neighboring flows. Report what you ran, what you saw, and any
behavior that does not match plan.md. Do not fix anything; report only.

Governance considerations

More sessions means more output, so the controls have to come from configuration in the repo. Hooks and permission settings there apply to all sessions, and what a session does is logged and attributed to the engineer who ran it.

How to measure it
Leading indicator
Concurrent sessions per engineer while review quality holds, counted from the OpenTelemetry export, and the share of the day spent steering rather than waiting.
Lagging indicator
Changes merged per engineer per week read alongside the rework rate as determined per the PR history.
04

Test

Every session checks its own work before a human sees it, and the configuration that steers the agent gets regression-tested like the code it writes.

Give Claude a feedback loop

Always give Claude a way to verify its own work, whether tests, a build, or a screenshot diff. A session checks its own work and fixes its own mistakes before an engineer sees them.

The feedback loop should not be confused with a verifier subagent (Stage 3: Build). The feedback loop runs through the whole task as many times as the work requires. The verifier subagent, on the other hand, is one way to package the final check by running a fresh context window once the session believes the work is done. This way the verdict is not colored by the assumptions that produced the code.

TraditionalThe signal that code works arrives late. CI minutes later, a tester days later, production weeks later. With an agent producing the code, a late signal means a person has to check all of its output, and that person becomes the bottleneck.
AI-nativeThe session is given a way to check its own work before a person sees it. Run the tests, run the build, take the screenshot. Claude iterates until the check passes, so what reaches the engineer has already passed it. Setting the loop up falls to the engineer running the session, and the steps below are written for them.
Getting started
Prerequisites
None.
Infrastructure
A test suite and a build that run locally with one command each. For the UI work, a way for Claude to see the result is crucial, either a browser tool or a screenshot utility wired in via MCP.

How to execute it

  1. If checking the work today takes a sequence of commands and some environment knowledge, wrap it in a single target such as "make test" or "npm test" that exits non-zero on failure.
  2. In the CLAUDE.md's Commands section, list each command with an example of a healthy output.
  3. State a target and make it quantifiable so Claude can check the work without asking you, for example: "All tests in test_status.py pass," "the screenshot matches the attached mock," or "the endpoint returns 200 with the new field".
  4. For bug fixes, write the failing test first. Ask Claude to reproduce the bug as a test, run it, and confirm it fails for the reason you expect. Commit that test. Only then ask Claude to make it pass without editing the test, with the test-file hook from the final step enforcing the restriction. A test that existed before the fix, and that the agent couldn't rewrite, is proof the bug is gone.
  5. For UI work, close the loop with a visual check. Give Claude a browser or screenshot tool, give it the mock, and let it iterate. Implement, screenshot, compare, and adjust. Two or three rounds is normal, and the result should improve with each one.
  6. Make verification part of "done." Instruction lives in CLAUDE.md. Run the tests before reporting a task complete, and show the output.
  7. Finally, the loop itself needs protecting, because an agent fixing code must not be able to weaken the check on that code. A hook that blocks edits to test files during a fix task does this. The alternative is to check the diff in review and reject any change that touches a test.

What it looks like (CLAUDE.md verification block)

## Verifying your work

- Build: make build (must finish with "Build succeeded")
- Test: make test (all green; never skip or delete a failing test)
- Lint: make lint (zero warnings)

Run all three before reporting any task complete, and paste the output.
If a test fails, fix the code, not the test.
Governance considerations
What is enforced
Verification before a task is reported done, and the block on the agent editing test files during a fix, both implemented as hooks where the organization wants them guaranteed.
What the evidence is
The literal output of "make test," the build log, or the screenshot diff that Claude ran and pasted, so the evidence comes from the toolchain.
Where it is logged
In the session transcript, which the OpenTelemetry export forwards to the organization's observability stack, and in the PR's check run, where the reviewer and any later auditor can both see it.
Who approves
The code owner reviewing the PR, who can concentrate on intent and risk because the mechanical evidence is already attached.
How to measure it
Leading indicator
First-pass CI success rate for agent-written changes, which the CI system already supports.
Lagging indicator
Review time per PR (from the PR metadata), which should fall once the tests catch what reviewers used to catch, and the change failure rate from an incident tracker.

Continuous evals in CI

Evals are the AI-native equivalent of stage-gate QA. In practice that means a suite that runs whenever the agent's configuration changes. When a new model is swapped in or a prompt is rewritten, the eval suite says whether the agent still does the work to the same standard.

The evals should be seen as a live suite. As models improve, cases that once discriminated stop doing so and new ones must be added that arise from ongoing monitoring.

Depending on the use case, some teams may prefer to run these evals offline on a set cadence rather than on every change. The steps below are for continuous evaluations.

Getting started
Prerequisites
The CLAUDE.md and feedback loop (Stage 4: Test).
Infrastructure
CI that can run Claude Code non-interactively, and an API key with budget for eval runs.

How to execute it

  1. The platform engineer collects 20 to 50 real tasks from recent work with its expected/accepted outcome.
  2. Write each task as an eval, meaning the prompt plus the checks that define acceptable (tests pass, lint clean, behavior unchanged, policy followed).
  3. The suite runs non-interactively in CI on a schedule and on any change to CLAUDE.md, skills or hooks, since that configuration steers the agent and deserves the regression testing that code gets.
  4. Gate configuration changes on the results. A skill change that drops the pass rate gets reviewed before it merges.
  5. Each production incident gets an eval, written by the team that owned the incident, and stays in the suite as a regression test.

What it looks like (.github/workflows/agent-evals.yml)

name: Agent evals
on:
  pull_request:
    paths: ['CLAUDE.md', '.claude/**']
  schedule:
    - cron: '0 2 * * *'
jobs:
  evals:
    runs-on: ubuntu-latest
    steps:
      - uses: actions/checkout@v4
      - run: npm install -g @anthropic-ai/claude-code
      - name: Run eval suite
        env:
          ANTHROPIC_API_KEY: ${{ secrets.ANTHROPIC_API_KEY }}
        run: |
          for eval in evals/*.json; do
            claude -p "$(jq -r '.prompt' $eval)" \
              --allowedTools "Read,Edit,Bash(make test)" \
              --output-format json > result.json
            ./evals/check.sh "$eval" result.json
          done

Governance considerations

Evals give QA a gate that keeps up with agent output. The pass-rate threshold is enforced as a merge check, runs are logged so results can be compared over time, and the team that owns the configuration change approves it.

How to measure it
Leading indicator
The eval pass rate over time, reported by the suite on every run, and how long a production incident takes to become a permanent eval.
Lagging indicator
Regressions caught in CI compared with regressions found in production derived from the incident tracker.
05

Deploy

Review runs in both directions, and governance is enforced as the agent acts. The agent does everything up to the production gate and nothing past it.

AI in the PR review loop

Claude both gives and receives reviews. It reviews incoming PRs against the organization's policies and addresses review comments on its own PRs. This allows engineers to focus on behavior in their PR review, which boils down to judging intent and risk.

TraditionalReview capacity was planned around human output. A PR waits for a reviewer to read all of it, review quality varies with the reviewer's load, and the author chases while the backlog grows.
AI-nativeAll PRs get an identical set of review passes, with findings ranked by severity. Human attention moves up a level, to whether the change does what the plan intended and whether the risk is acceptable.
Getting started
Prerequisites
An updated CLAUDE.md file from Stage 3: Build; skills if the review passes enforce written policies, defined subagents.
Infrastructure
A repo with the Claude integration installed, either the managed Code Review service enabled by an admin or the claude-code-action running in your own CI, with model calls through AWS Bedrock, Google Vertex or Microsoft Foundry where needed (the CI/CD play covers the deployment options). Branch protection policies that require a code owner's approval are also worthwhile.

How to execute it

  1. The managed Code Review service is the fastest start. An admin enables it and selects repositories. Run the review in your own CI with the claude-code-action when you need control of the pipeline or want API calls routed through your own cloud agreement (the CI/CD play covers that plumbing).
  2. The tech lead writes the review policy as REVIEW.md at the repo root, divided into the passes the organization cares about: bugs and logical errors; security and vulnerabilities; compliance against the spec (spec.md from the requirements play), the implementation plan (plan.md from the plan mode play) and design principles. REVIEW.md also defines what counts as Important as opposed to a Nit, and what to skip.
  3. The tech lead sets the human threshold. Findings do not approve or block a PR on their own, and branch protection still requires approval from a code owner. A platform engineer who wants to gate merges on findings can read the severity counts that the check run publishes as a machine-readable tally.
  4. When a reviewer or the author tags @claude on a review comment, Claude addresses the comment and pushes the fix. The PR thread records both the request and the change. This fix loop runs through the claude-code-action. In the managed service, commenting @claude review requests a fresh review instead. For PRs Claude opened, go further and let Claude babysit the PR to merge. Teams wrap the loop in a custom slash command that sweeps the unresolved review comments and failing checks on the PR, addresses them and pushes the fixes, until the PR is green and waiting only on code owner approval.
  5. Review findings feed back into CLAUDE.md. When a review flags a mistake for the second time, the correction goes into CLAUDE.md as part of that review, and because review reads CLAUDE.md the mistake is caught from the next PR onwards. Review also flags when a change has made CLAUDE.md outdated.
  6. Once a month the tech lead tunes the setup by rating findings so the reviewer improves and by capping Nit volume in REVIEW.md. Generated paths and anything CI already enforces are excluded.

What it looks like (REVIEW.md)

# Review instructions

## Passes
Run three passes and tag each finding with its pass:
- Bugs: logic errors, broken edge cases, subtle regressions
- Security: injection risks, authentication gaps, PII in logs
- Compliance: the change matches spec.md, plan.md and our design principles

## What Important means here
Reserve Important for findings that would break behavior, leak data
or breach a policy. Style and naming are nits.

## Cap the nits
Report at most five nits per review; summarize the rest as a count.

## Do not report
Generated files under src/gen/ and anything CI already enforces.

Governance considerations

Separation of duties is preserved, because the agent that wrote the code has no way to approve it. The review policy in REVIEW.md is applied to all PRs, and findings, fixes, ratings and approvals are logged in the PR history, so the PR is the audit record. Approval comes from a human through branch protection, informed by the findings.

For how these controls compose at production scale, see securing an AI-native SDLC at Anthropic.

How to measure it
Leading indicator
Time to first review, which should fall to minutes, and the share of review comments resolved without a human touching the branch with data stored directly on Git.
Lagging indicator
Defects and vulnerabilities caught before merge set against those escaping to production, from the PR history and the incident tracker.

Hooks as approval gates

The build phase used hooks as guardrails, allowing or blocking actions with no human involved (Stage 3: Build). A hook can also ask, pausing the action until a specific person approves, which is what release gating needs.

The play sits in Stage 5: Deploy because the release gate is the clearest case, but hooks are not deploy-specific: they run wherever Claude acts. For example, hooks can block edits to migrations and infra without a change ticket during Stage 3: Build, and stop the agent editing test files during a fix task in Stage 4: Test.

Getting started
Prerequisites
None.
Infrastructure
A written list of the approvals the change process requires.

How to execute it

  1. Engineering leadership, with change management and compliance, lists the human approval gates that must survive, such as change management sign-off, release authorization, and edits to protected paths.
  2. The platform engineer expresses each gate as a hook, a script that runs before Claude acts that can allow, ask, or block.
  3. Team hooks go in .claude/settings.json in git, and non-negotiable hooks go in managed settings owned by the platform or IT admin, where individual engineers cannot switch them off.
  4. A block should explain itself, so when a hook stops an action the reason and the route to approval appear in Claude's output.

What it looks like (.claude/settings.json)

{
    "hooks": {
      "PreToolUse": [
        {
          "matcher": "Bash",
          "hooks": [
            { "type": "command",
              "command": "\"${CLAUDE_PROJECT_DIR}\"/.claude/hooks/production-gate.sh" }
          ]
        }
      ]
    }
}

And the gate itself (.claude/hooks/production-gate.sh)

#!/bin/bash
# Production deploys require a named release authorization
shopt -s nocasematch
if ! cmd=$(jq -er '.tool_input.command'); then
   echo "The release gate couldn't read the command. Is jq installed?" >&2
   exit 2
fi
if [[ "$cmd" == *"deploy"* && "$cmd" == *"production"* ]]; then
   if [ -z "$RELEASE_APPROVAL" ]; then
     echo "Production deploys need a release authorization." >&2
     exit 2 # exit 2 blocks the action; the message goes to Claude
   fi
fi
exit 0

Make the script executable: chmod +x .claude/hooks/production-gate.sh. A hook in project settings doesn’t run if Claude starts in a subfolder, so put any gate that must always hold in managed settings. This gate only checks Bash commands, so deploy tools that Claude calls over MCP need a gate of their own.

Governance considerations

Hooks are the approval gates. The gate condition is enforced every time, for everyone. Allow and block decisions are logged with a timestamp. The gate also defines what counts as approval, whether that's an approved change ticket or the release manager's sign-off.

Worked example

Managed settings for a regulated enterprise

Deployed by the platform team via MDM or the admin console; engineers cannot edit or override any of it.
{ "permissions": { "deny": [ "Read(.env*)", "Read(./secrets/**)", "WebFetch", "Bash(curl *)", "Bash(wget *)" ], "allow": [ "Bash(git *)", "Bash(make build)", "Bash(make test)", "Bash(make lint)" ], "disableBypassPermissionsMode": "disable" }, "allowManagedPermissionRulesOnly": true, "sandbox": { "enabled": true, "failIfUnavailable": true, "allowUnsandboxedCommands": false, "network": { "allowedDomains": ["git.internal.example.com", "registry.npmjs.org"] }, "credentials": { "files": [ { "path": "~/.ssh", "mode": "deny" }, { "path": "~/.aws/credentials", "mode": "deny" } ], "envVars": [ { "name": "GITHUB_TOKEN", "mode": "deny" } ] } }, "allowManagedHooksOnly": true, "disableSideloadFlags": true, "allowManagedMcpServersOnly": true, "strictKnownMarketplaces": [ { "source": "github", "repo": "example-corp/approved-plugins" } ], "requiredMinimumVersion": "2.1.193" }
What each line buys, in control terms
permissions.deny keeps secrets out of the agent's context and blocks arbitrary network egress through tools; permissions.allow pre-approves the safe inner loop so the deny list doesn't turn into prompt fatigue.
disableBypassPermissionsMode plus allowManagedPermissionRulesOnly means no engineer, project file or command-line flag can widen the rules.
sandbox closes the gap permissions cannot. A tool-level deny on WebFetch doesn't stop a shell command reaching the network; the OS-level domain allowlist blocks egress outright.
failIfUnavailable and allowUnsandboxedCommands make the sandbox a gate: Claude Code refuses to start when the sandbox cannot initialize, and a command that fails inside the sandbox cannot be retried outside it.
credentials closes the gap the deny rules leave open. permissions.deny governs Claude's file tools, but a sandboxed shell command could still read ~/.ssh or ~/.aws/credentials by default; this block denies those reads and strips the named secrets from the environment of every sandboxed command.
allowManagedHooksOnly means only managed hooks, Agent SDK hooks and hooks from plugins that managed settings force-enable run; hooks in user, project, and local settings are blocked, including the .claude/settings.json example above. To keep this play’s approval gate enforced, define it in the managed file’s own hooks block.
disableSideloadFlags and strictKnownMarketplaces mean every skill, agent, hook and MCP server on an engineer's machine arrived through the organization's approved plugin marketplace, never from a home directory.
allowManagedMcpServersOnly makes the agent's tool surface an allowlist owned by the platform team.
requiredMinimumVersion refuses to start on a version below the approved floor, so the controls are enforced by a build the organization has actually assessed.
Consider the above a starting point to tailor, rather than a recommendation to copy. Every deny trades against capability, and the right balance depends on the data classification of the repo. The settings reference documents every key, including the managed-only ones: code.claude.com/docs/en/settings
How to measure it (for the hooks themselves)
Leading indicator
Time spent waiting on each approval gate. Every hook decision is written to the OpenTelemetry export with a timestamp and an allow or block verdict, so the wait is visible per gate.
Lagging indicator
Gate violations reaching production before and after hooks from the incident tracker.

CI/CD integration and deployment

Run Claude Code non-interactively inside the CI/CD pipeline, sandbox the execution so long-running agents run safely, expose deployment through MCP integrations, and rehearse the rollback paths before the agent ever needs them.

TraditionalPipelines run deterministic scripts, and anything that needs judgment waits for a human. For example, triaging the flaky test, writing the changelog, or working out why the build broke. Deployment and rollback are runbooks a human follows under pressure.
AI-nativeClaude runs non-interactively inside the pipeline for the judgment steps, in a sandbox with scoped credentials. Deployment tooling is exposed to the agent through MCP, so the workflow that wrote and tested the change can also ship it and roll it back, inside gates the organization defines per environment.
Getting started
Prerequisites
Claude in the PR review loop and hooks as approval gates, because the gates must exist before automation accelerates anything through them.
Infrastructure
A CI platform with the claude-code-action installed, or any runner that can call claude -p; model access through the API, or Bedrock, Foundry, or Vertex where traffic must stay on the organization's cloud agreement; MCP servers for the deployment targets; a sandbox profile for agent jobs with no standing production credentials.

How to execute it

  1. The platform engineer starts with read-only judgment steps. Use claude -p in a pipeline job to triage a failed build, summarize a flaky test, or draft the changelog.
  2. Add write steps behind the existing gates for jobs like fixing lint, updating generated docs, or addressing review comments via the @claude mentions. Anything the agent writes arrives as a PR through branch protection, and the agent has no route to push to main.
  3. Execution is sandboxed. Agent jobs run in containers under a network policy with short-lived scoped tokens, and hold no production credentials by default.
  4. Expose deployment through MCP. Deploy, status, and rollback become tools, scoped per environment, so the agent's deployment powers are an allowlist rather than a shell script with credentials.
  5. Tier the autonomy by environment. In development, the agent deploys freely. In production, the agent prepares the release and the release manager authorizes it, and a hook enforces the production gate. Staging sits somewhere in the middle.
  6. Rollback should be the most rehearsed path in the pipeline, a single command that the agent can run and that is exercised regularly in staging. The closing the loop play (Stage 6: Maintenance) calls this rollback when a control band is breached, so it has to be proven in advance.

What it looks like (pipeline step)

- name: Triage failed build
  if: failure()
  run: >
    claude -p "Read the build log at out/build.log. Identify the most
    likely cause, say whether the failure looks flaky or real, and write a
    three-line summary for the PR thread." >> triage.md

Governance considerations

The governing principle is that the agent may act up to the production gate and cannot pass it. The controls below enforce this principle.

  • Branch protection turns anything the agent writes into a PR, with no direct path to main.
  • The production deploy hook blocks the release until a named release manager authorizes it. Each non-interactive run acts under the agent's own identity, so the pipeline log separates what the agent did from what the engineer who triggered it did.
  • Per-environment permission tiers set how much the agent may do on the way to the gate.
How to measure it
Leading indicator
The share of pipeline failures triaged without paging a human taken from the CI/CD pipeline logs.
Lagging indicator
DevOps Research and Assessment (DORA) measures, which the CI system and deployment tooling already emit.
06

Maintain

The loop closes. A trigger invokes Claude with no person in the invocation path, and what it finds re-enters the pipeline as intent.md.

Maintenance and closing the loop

So far, we've discussed how to add Claude to each stage of the SDLC process, with each stage requiring a human to launch the initial steps. This stage, however, shifts the focus to autonomous running of Claude to close the loop.

For example, a continuously running monitoring agent could, off the back of a bug ticket being raised, create an intent.md, and flow through the requirements, plan, build, test, and review phases. Stage 6: Maintenance runs headless, with an independent confidence gate between stages, a deterministic check or an adversarial reviewing agent, deciding whether the previous stage's output continues or is escalated to a human.

TraditionalMaintenance is a reactive phase. All tickets or incidents wait on a person to act on it and restart the process. An alert fires at 3 a.m. and can be missed, a ticket can sit in the backlog until someone picks it up, and post-mortem actions may not reach the codebase at all if another fire starts first.
AI-nativeA trigger such as a control-band breach, a ticket, a channel message or a schedule invokes Claude without a person in the path. Claude diagnoses, acts only through gated routes, and writes what it finds as intent.md, which then goes through the stages described above. People triage and review that work, and no longer have to start it.

Closing the loop

A deterministic script watches production and invokes Claude when a control band is breached. Monitoring of a breach is a helpful example of the pattern for the loop running autonomously, while the Claude Tag section at the end of the stage covers work arriving through different channels.

Getting started
Prerequisites
Intent.md which gives the loop a structured output to restart. Claude accelerated PR reviews, hooks as an action boundary, and a rollback path for CI/CD (which the highest autonomy tier invokes).
Infrastructure
A metrics store the detection script can query (Prometheus, the CI system's API, or equivalents), read access to the repository, a way to run Claude Code non-interactively in CI, or the Agent SDK for a service that receives webhooks.

How to execute it

  1. The service owner or platform engineer picks one metric with a stable rolling baseline, such as CI test failure rate, post-deploy 5xx rate, or PR cycle time.
  2. They write the detection script, typically mean and standard deviation over a rolling window with rules (Western Electric or similar) so the bands catch slow drift as well as spikes. The script is version controlled and unit tested, and detection stays entirely deterministic, with no model involved.
  3. Response tiers are defined in version-controlled config (bands.yaml below). At 1σ the script only logs, at 2σ it invokes Claude read-only to diagnose, and at 3σ Claude may act, though only by opening a PR into the review gate or triggering a pre-approved runbook.
  4. The trigger layer can be a scheduled workflow in GitHub or GitLab, a webhook from the existing monitoring stack, or a Cron Job inside the network. Claude runs stateless, either as a non-interactive step on a CI runner or as an Agent SDK service in a sandboxed container, and the CI/CD play covers the deployment and model-access options. Because the run is stateless and non-interactive, a loop can begin and end without anyone starting it.
  5. The agent writes its diagnosis as intent.md in the Stage 1: Plan format, covering the anomaly and its evidence, a proposed outcome, the affected systems and any open questions. From there the finding goes through the pipeline like anything else.
  6. The service owner or on-call engineer triages the queue, routing product-facing findings to the product owner. Fix now, schedule, or dismiss. Dismissals tune the bands and help to reduce noise.
  7. When a fix ships, add an eval for the incident (the continuous evals play) to ensure that such issues are protected against going forwards.

What it looks like (for example, a bands.yaml monitoring CI test failure rate)

metric: ci_test_failure_rate
baseline: rolling_30d
rules: western_electric
tiers:
  1sigma: { action: log }
  2sigma: { action: diagnose,
            tools: "Read,Grep,Bash(gh run view *)" }
  3sigma: { action: propose,
            routes: [pull_request, runbook:rollback-deploy] }

Governance considerations

The tier boundaries are enforced from version-controlled config, with permissions and managed settings denying production access. Invocations, findings and triage decisions are logged with a timestamp. A service owner triages and approves findings, resulting changes go through the normal PR review gate, and the runbooks the agent may trigger were approved in advance.

How to measure it
Leading indicator
Time from band breach to an intent.md in the triage queue, against the old time from incident to post-mortem action. The detection script's log has the breach timestamp and tier of incident.
Lagging indicator
The share of findings that become merged fixes (triage queue against actual PR history), and repeat incidents of the same class, which should fall as the fixes add cases to the eval suite.

Examples

  • When the CI test failure rate breaches 3σ, the agent quarantines the flaky test or opens a revert PR, and the review gate decides.
  • When the post-deploy 5xx rate breaches 3σ with a deployment in the window, the agent triggers the existing rollback pipeline.
  • When PR cycle time trips a drift rule, the agent writes a report for engineering leadership, which shows the harness works for process metrics as well as production ones.
Detection stays deterministic. Claude is invoked once a band is breached, and the tier sets what it may do.

Recurring codebase scans

A security scan is a point-in-time statement about a codebase under a particular model, and both halves go stale: the code changes every week, and each model generation finds vulnerabilities the previous one missed. The AI-native answer is to run the scan on a schedule, without a human in the invocation path, and to send what it finds through the same gates as any other change to the codebase.

Claude Security is the hosted form of scheduled scanning. Connect a GitHub repository, and scans run on Claude Mythos 5 in Anthropic's infrastructure, with each finding validated before it is reported and a confidence rating attached. Suggested patches are reviewed and applied in Claude Code on the web. The organization gets the findings without needing access to the model itself.

TraditionalSecurity scanning is an event with a scan launched before a release or an audit. The report goes to a tracker, and the backlog is worked down by hand until the next event. Code written in between is covered by whatever the PR review caught.
AI-nativeScans run on a schedule against every connected repository, on the most capable model available, with findings validated before anyone reads them. Each finding is handled the way a breached control band is: a fix that fits in one PR goes through the review gate, and anything larger becomes an intent.md. Coverage is dated from the last run, not from the first
Getting started
Prerequisites
The PR review gate and hooks as approval gates (Stage 5: Deploy), so that findings go through review like any other change. The intent.md format from Stage 1: Plan for findings too large for a single PR.
Infrastructure
Claude Security is available to Claude Enterprise organizations in public beta. It needs the Anthropic GitHub App installed on the target repositories (cloud-hosted github.com), Claude Code on the Web enabled, Extra Usage turned on with a spend limit set, premium seats for the people who run scans, and the feature switched on by an admin at claude.ai/admin-settings/claude-code. Scans are billed on consumption at Mythos 5 rates, so the spend limit should match the size and number of repositories.

How to execute it

  1. The security lead connects the repositories and organizes them into projects by repo, service, or team, so ownership of findings is clear from the start.
  2. Run a first full scan of the most critical repositories, including ones that have been scanned before by other tools or by earlier models. Treat the first scan as the baseline. The first scan will likely surface findings in code that was considered clean.
  3. Set a schedule per project. Weekly is a sensible default for actively developed services; scope scans to a directory or branch where a repository is large or mixed.
  4. Triage findings with the confidence rating in hand. Dismiss with a reason, so the dismissal is recorded and the same finding does not return as new on the next run.
  5. For a bounded finding, open the suggested patch in Claude Code on the Web, review it, and send it through the PR review gate like any other change. The agent that proposed the fix has no route to approve it.
  6. For anything wider than one patch, such as an architectural weakness or a pattern repeated across services, write it up as intent.md in the Stage 1 format and start it at Plan.
  7. When a fix is released to production, add an eval for the vulnerability class to the suite from the continuous evals play, so the configuration that steers the agent is tested against that class from then on.
  8. Export findings as CSV or Markdown, or use webhooks, to keep the organization's existing tracker and audit systems as the system of record where auditors already expect them.

Governance considerations

The scan runs under the organization's admin controls meaning what repositories are connected, who holds a scan seat, and the spend limit are all set centrally. Every finding has a validation result and a confidence rating, and every dismissal has a reason, so the scan history is an audit record of what was found, fixed, and consciously accepted.

Fixes reach production through the PR review gate and branch protection rather than from the scan itself. Claude Security augments existing static analysis and dependency scanning. The deterministic checks stay in CI, and the model-driven scan covers the context-dependent vulnerabilities those checks are not built to find.

How to measure it
Leading indicator
Share of connected repositories on a schedule, and time from a finding being reported to its patch entering the PR review gate, read from the scan history and the PR metadata.
Lagging indicator
Vulnerabilities found by the scheduled scan set against those found in production or by external report, from the incident tracker; and the trend in findings per scan on repositories that have been through several runs, which should fall as fixes and evals accumulate.

Claude on call with Claude Tag

Incidents can also arrive via other means such as workplace communication apps, like Slack or Teams. Incidents can look like a 10pm Slack message for an urgent fix on an incident channel and can now be actioned immediately. Claude Tag (currently available in Slack) makes Claude a member of those channels under its own identity, so each new incident gets a first responder and the response itself becomes part of the loop and memory for future incidents.

The conversation and institutional knowledge stay in the channel, with anyone in the channel able to guide and action the response. Any team member can test hypotheses, explore new options and investigate in real time with the channel history adding to the auditability. Through access to MCP Claude verifies the metric is back at baseline and confirms it in the thread, writes the post-mortem to a version-controlled lessons file that future investigations can read.

Incidents are not the only work Claude Tag picks up. Tagged on a ticket over MCP or asked in the channel, Claude triages the work the same way. A small, well-bounded fix arrives as a PR through the review gate, and anything larger is written up as intent.md for Stage 1: Plan, at which point the loop starts feeding itself. See: how Claude Tag runs on-call for CI/CD at Anthropic.

The channel is the audit trail: request, diagnosis, human authorization and fix all stay where the incident was handled.

Closing thoughts

Models and harnesses have become more advanced, allowing organizations to not just transform how they produce code, but the entire software development lifecycle.

This transformation keeps human judgement central to the process and considers the governance and regulation requirements of large enterprise organizations.

This guide consolidated many of the real best practices our Applied AI team executes on a daily basis for our customers, and we hope you found it a practical and actionable resource.

The loop keeps running. Human judgement stays above it.

Resources and acknowledgments

The documentation below is what a platform team needs to set those controls up, in roughly the order you would roll them out.

Thanks to Jim Blackhurst, Will Steuk, and Jamal Arif for their contributions to this guide, which was inspired by and built on much of their previous work.

Transform how your organization operates with Claude

Get the developer newsletter

Product updates, how-tos, community spotlights, and more. Delivered monthly to your inbox.

Please provide your email address if you'd like to receive our monthly developer newsletter. You can unsubscribe at any time.