A guide to the anatomy of effective commerce agents

The architecture, latency & cost techniques, and eval practices for agents that make it easier to buy and sell online.

  • ProductClaude Platform
  • AuthorsAli Shazal, Matthew Koen
  • DateSeptember 2, 2026
  • Reading time36 min
  • Share

Over the past year, we've worked with teams across the commerce industry — retailers, marketplaces, travel, entertainment, and telecom providers — to build commerce agents using Claude.

These agents are in production, and enterprise customers have seen larger carts and more efficient seller operations when using them. They also share a simple architecture: Claude in an agent loop equipped with a set of skills, tools, and a strong eval suite.

This post is for the engineers and engineering leaders building these (or other consumer facing) agents. Part 1 covers the architecture, which you decide once. Part 2 covers latency and cost. Part 3 covers production: memory, safety, evals, and scaling the work across an organization.

Reference implementation
We've also provided a blueprint to help build commerce agents on Claude. It contains the harnesses, patterns, and guardrails an engineering team needs to get a commerce agent running in days, with reference implementations of a shopping agent and a merchant agent for retail, travel, telecom, and ticketing platforms.
anthropics/commerce-agents →

In this guide

  1. Part 1: The architecture
    1. What is a commerce agent?
    2. Skills, not subagents
    3. System prompt or skill: decide by frequency
    4. Engineering agent tooling
    5. The UI components are tools
  2. Part 2: Making it fast and affordable
    1. Minimizing task completion latency
    2. Perceived latency
    3. Prompt caching
    4. Choosing the model and its configuration
  3. Part 3: Running it in production
    1. Memory that survives the session
    2. Safety: enforcement lives in the harness
    3. Evals: shipping a non-deterministic system
    4. Shipping with a large organization
01

The architecture

One model in a standard agent loop, with skills for the long tail and tools that call the systems you already run. You decide this once.

What is a commerce agent?

We define a commerce agent as an agent that simplifies buying and selling across an online catalog.

Some agents face consumers: they search, compare, substitute, and assemble the order. That could be a retail cart, a travel itinerary, a mobile plan change, or seats held for a show. Some agents face the business: they answer questions about sales, run promotions and campaigns, and manage inventory and pricing.

The core architecture is a model in a standard agent loop: reasoning about a goal, exploring context, taking actions through tools, learning procedures through skills, asking clarifying questions, and observing the results until the goal is accomplished.

There is no intent router in front of it that segments the conversation and no set of domain specific agents behind it.

Engineering context

Skills, not subagents

A commerce agent has to cover a wide range of capabilities across many categories and intents, which makes it tempting to create one subagent per domain.

In practice this proves suboptimal, because a commerce conversation is one tightly coupled session across multiple intents and turns, and requires considerable shared context.

In a subagent architecture, the orchestrator holds the cart or staged changes, the user's preferences, and the conversation history.

Every handoff to a subagent is a state-lossy operation, which often impacts the quality of the subagent’s response and, consequently, the overall response. On top of that, each handoff can cost several times the tokens and adds seconds of latency.

The domains also rarely separate cleanly. A returns flow might need the order history, the current cart, and the product catalog, meaning a subagent-per-domain approach either duplicates that access everywhere or hands off mid-task.

As models get smarter, they also handle longer context, more skills, and more tools, so the limits behind today's placement rules loosen with each model generation.

Instead, agent skills give you similar per-domain modularity and context control without the handoff tax, because the skill instructions load into the main agent that already holds the entire history.

In our comparisons across several enterprise deployments, a single agent with skills consistently has outperformed both the one-prompt-for-everything design and the subagent design on quality, and often at a lower cost and latency per task.

Where subagents do earn their place is when the orchestrator can call them as a tool for a narrow or self-contained task that would benefit from its own dedicated context window.

A common production example is a deep-research subagent, where the subagent searches and reads documents, writes and runs code, traverses data models, and hits dead ends. All the work happens inside one or more subagents, and only a compact answer comes back to the orchestrator.

The other exception is a domain that already has its own purpose-built agent. If your pharmacy or financial-services experience runs a dedicated agent with its own compliance surface, the right move can be a hand-off, where that agent takes over the task and works with the user directly through its own loop until the task is done.

The distinction is ownership of the conversation. A hand-off makes the domain agent the user's counterpart, while delegation keeps the orchestrator, bouncing the domain agent in and out within a single turn and degrading on every exchange.

System prompt or skill: decide by frequency

The main factor when deciding whether to put a set of instructions within a system prompt or skill is how often the agent will need it. Loading a skill costs a model turn, so anything the agent needs on most turns generally goes in the system prompt.

This does, however, depend on how your traffic is distributed, and what agent behavior your evals show. A good starting point is that anything relevant to a third or more of your traffic, whether anticipated before launch or observed in production, goes in the system prompt, and the rest goes in skills.

If a skill is predictable from a signal you already have, such as the page the user arrived from, we recommend injecting it from the harness before the first model call and skipping the extra turn to load the skill.

Critical instructions, such as safety and legal rules, brand constraints, and key user facts such as allergies, always go in the system prompt.

For commerce agents, this means product search lives in the prompt, since nearly every session touches it, and skills carry the long tail of features.

In our reference implementation, the shopping agent's prompt holds grounding, cart and checkout semantics, and presentation rules, and the following skills cover the rest: search-discovery, purchase-research, planning-goals, customer-care, and memory-personalization.

The merchant agent splits the same way, with performance-insights, catalog-listings, inventory-operations, pricing-promotions, and marketing-campaigns as its skills, one per operational domain.

In the promptShopping agentGrounding, cart and checkout semantics, presentation rules, and product search.
Shopping skillsThe long tailsearch-discovery · purchase-research · planning-goals · customer-care · memory-personalization
Merchant skillsOne per operational domainperformance-insights · catalog-listings · inventory-operations · pricing-promotions · marketing-campaigns

Engineering agent tooling

Our post on writing effective tools for agents covers tool design in general. Two points have mattered most in commerce:

Build agent tools on top of your core systems and logic.

A commerce company already has search and ranking, a cart, a preferences and profile store, an inventory system, promotion and campaign engines, sales analytics, and more, each encoding logic tuned over years and seeing signals the model never will.

The agent's tools should call those systems, not reimplement them, and the tool boundary is where their logic ends and the model's judgment takes over.

For example, when the agent calls search_products, the results should arrive already ranked; its job is to decide which results serve the user's goal, how many to show, and how to present them.

Tool results are context.

Return the fields the model reasons with and drop the rest. Image URLs on every search row are the usual offender.

As needed, reshape the raw response inside the tool, including appending a next step when it isn't obvious from the data.

This is especially relevant for error scenarios, where the model benefits from instructions instead of error codes. For example, add an error instruction "Include a product ID when querying availability," instead of a generic 403.

The UI components are tools

Most commerce agent responses are UI components rather than prose, whether a product carousel, an itinerary, a seat map, or a chart. That means the agent has to emit a schema rather than text.

Teams sometimes start by prompting the model to emit custom tags and parsing them on the client-side. This stops working as the surface grows, because:

  • The model isn’t as well trained on your markup as it is on tool calls so reliability drops as nested components get added. Well-formed data is not guaranteed just through prompting.
  • The tag definitions live in the system prompt, so every new component bloats context and every edit risks regressions elsewhere in the prompt.
  • Past conversations end up stored in a format only your parser can read, so loading history means either parsing raw messages on the client or keeping a second copy in a format that isn't native to the model API.

The pattern that has held up is to make each UI component a tool. The model calls present_products, present_itinerary, or present_plan_comparison with typed arguments; your server validates and enriches the call and emits an event; and your client renders it.

As the components are tool calls, they're already in the messages array in native format, so you don’t need to re-parse when you reload an old conversation. An example presentation-tool contract is illustrated below and in the reference repo.

The tradeoff is streaming granularity. Each top-level argument of a tool call buffers on the server for validation, so the sub-components of a presentation tool arrive in steps even with streaming on. This impacts perceived latency.

To get a token-level stream, set eager_input_streaming: true on the tool definition, which skips the buffering and with it the server-side schema guarantee.

In our evals, schema violations are very rare on Claude Sonnet-class models and up, but wrap the call in a retry for the cases where one slips through.

Presentation tools also give the agent a record of what's on screen. When a customer says "the first hotel" or "the third one down on the left," the layout is in the messages array, in the arguments of the last presentation call.

For that to work, the arguments have to reflect the rendered layout, so structure them the way the UI is structured, as ordered rows and carousels rather than a flat list the client rearranges.

02

Making it fast and affordable

Attack latency on two fronts, end-to-end and perceived, and let caching carry the cost. None of it should spend intelligence to get there.

Latency matters in commerce, and consumer surfaces are the least forgiving. However, on agentic surfaces, what we have consistently seen move metrics like retention, engagement, and cart size is the quality of the outcome.

Whether the answer was relevant and the task actually completed was more critical to those metrics as compared to marginal latency gains.

So attack latency on two fronts. Minimize end-to-end latency through good engineering, and pair that with dropping perceived latency (since time spent watching an agent work reads as progress).

Every user has a latency budget, and the techniques below keep the agent inside it without spending intelligence to get there.

Minimizing task completion latency

Task completion latency is the sum, over model turns, of time to last token plus tool processing. That gives you three levers to work towards: fewer turns, faster tools, and faster tokens. These levers sometimes compete, so the thing to minimize is the sum rather than any one of them.

Fewer turnsLoad likely context up front, increase model intelligence, and have the model call independent tools in parallel.
Faster toolsOptimize the tool's own backend, and dispatch tools eagerly as their arguments complete.
Faster tokensChoose the model and its configuration by sweeping your eval suite.

Fewer turns

Query complexity adds turns, and is generally out of your control. Model intelligence and relevant context help the agent get to task completion in fewer turns. Some of our key learnings in this area include:

  • Load likely context up front. If the user opened the assistant from a product page, or a merchant opened it from a campaign dashboard, put that page's data in the session context. The conversation is likely about it, and answering from context costs no extra turns.
  • Increase model intelligence. Smarter models can decrease overall turns in the completion of a task as the agent can more efficiently plan and issue its tool calls. That often outweighs their slower tokens. If your queries skew complex, or production shows more than about five turns per task, the faster model is frequently the smarter one. Which one that is depends on your traffic, so choose by sweep, as described under "Choosing the model" below.
  • Have the model call independent tools in parallel. Commerce use cases often require many operations in parallel: be it searching for multiple products, querying many policy docs, or fetching records from many sources of sales data. Parallel tool ensures multiple independent queries don’t burn additional turns. Prompt the model to call many tools within a turn and return the results in one user message as an array of tool results (see the parallel tool use docs).

Faster tools

  • Optimize the tool's own backend. Sometimes a tool genuinely fans out – a merchant agent with a "get today's snapshot" query reads sales, inventory, and campaign status in three independent calls. But we often see the tool boundary become the place where missing backend logic gets stitched together: an availability check that calls the catalog for the SKU, the inventory service per store, and the fulfillment service for cutoffs, then applies substitution rules and pickup eligibility in the tool's own code before answering. That tool is now overloaded with domain knowledge, hard to keep correct as the rules change, and is carrying logic that should sit in an upstream system. When you find yourself writing that logic in a tool, the fix is one backend endpoint that answers the question, and calling that with an agent tool.
  • Dispatch tools eagerly. Tool arguments stream out of the model like any other tokens, so the harness can execute each tool’s call as its arguments complete and process it while the model is still streaming other, parallel tools or content blocks. We've seen this take multi-second gaps down to a few hundred milliseconds, and the Claude Agent SDK does it by default. You should prompt the model to emit its slowest call first for maximum latency gains.

Perceived latency

Perceived latency is the time a user feels until the screen does something. It’s especially critical in consumer-facing use cases where any transaction friction impacts checkout rates and revenue. Two techniques shorten it without touching the model:

  • Stream components as they form. A rendered commerce response is typically 500–700 output tokens, which without streaming is five or more seconds of a spinner. Send each parameter of a presentation tool to the client as it streams and render the page progressively.
  • Show the work. While the agent is gathering context, render a short progress line for each step in plain language (for example, "finding hotels near the water"). You can build it from the tool's existing arguments (such as the query for a product search), or add an additional user_facing_message parameter tool that prompts the model to write the line.
The two panels above run the same agent with the same tools and prompt; only the harness differs. Total time is about the same, but the time the user sees something is quite different.

Prompt caching

Prompt caching is your largest cost reduction candidate and commerce traffic is well-suited for it. Cached input token reads cost a tenth of fresh ones, and while cache-writes carry a premium of roughly 1.25x, a cached prefix pays for itself on its second use. In customer facing applications where volume is large, you have a unique opportunity to hit very high cache levels using the cheapest, default 5 minute cache expiration.

The best commerce deployments we've seen run at 90–99% cache hit rates, and that is the range to design for from the start. Our experience has shown cached token reads are also around 1.5 to 2x faster at ~100k tokens, with relatively linear scaling the more tokens there are.

Caching is prefix-based. A request reads from cache up to the first byte that differs from a previous request, so what matters is not just what is in the context but the order it is in. Think of a request as three segments, ordered by how often they change:

  • Global: most of the system prompt and tool definitions, identical across every session. This is your warmest cache and, at scale, will likely not expire. Keep it byte-identical across turns and sessions and put a cache breakpoint at its end.
  • Session: per-user context and conversation history, which differ across sessions but stay stable within one. This segment comes after the global one.
  • Volatile: anything that changes within a session, such as the current time or the current page. Put it at the very end of the request, either as a tagged block in the newest user turn or, on models that support mid-conversation system messages, as a system-role message appended to the messages array. The most common mistake we see is a timestamp or the current page at the top of the system prompt, which silently breaks the cache on every request.

There are two implementation details to remember here. First, skills should be loaded as tool results rather than appended to the system prompt. The skill body then lands in the conversation prefix and is cached along with it.

Second, roll your breakpoints forward in each turn: a request allows a limited number of breakpoints, so move the newest one to the end of each user turn. Each round then reads the accumulated history, including long tool results such as search responses, from cache.

Choosing the model and its configuration

Model size and the effort setting are the same tradeoff – intelligence against latency and cost – and you should choose both by measurement:

  1. Pick your metric and your floor. Pick the quality metrics your business runs on (task completion, answer relevance, grounded accuracy), the eval score you won't go below, and your p50 and p99 latency and cost budgets.
  2. Sweep. Run your entire eval suite across every model and effort level you'd consider. We recommend starting at Opus for merchant agents, whose tasks are analysis-heavy, and Sonnet for consumer agents, where latency weighs more. If you have production traffic, weigh the results by your real query mix. Then let the numbers decide. Sometimes Opus 5's lift on cart-driving tasks justifies the cost difference over Sonnet, and sometimes it doesn't.‍
  3. Read the results carefully. Two things regularly surprise teams. The first is that a prompt is tuned to a model, so a sweep run with one prompt may underperform other models that it wasn't written for. A smaller model usually needs instructions the current model infers on its own, and a larger one will follow instructions to the letter that the smaller one was ignoring. A few rounds of iteration on each candidate's failing cases is a cheap step before ruling any of them out. The second is that a more intelligent configuration sometimes wins on latency (most commonly on p90 and p99) despite slower tokens, because it plans its tool calls better and needs fewer rounds on the most complex requests.

Measure cost per completed task rather than per model call, since a cheaper model that needs more turns, or fails more often, is not cheaper. When the result is close, and the cost fits your per-task economics and latency, choose intelligence. Quality is what drives adoption and retention, and allows for room to build for the next 6 months as models become better.

03

Running it in production

Memory, safety, evals, and scaling the work across an organization: what gets an agent through production and keeps it there.

Lastly, we talk about what gets an agent through production: memory, safety, evals, and scaling the work across an organization.

Memory that survives the session

The relationship and interactions you have with your customers matter. Memory is what lets an agent pick up where the last conversation left off instead of starting from nothing. A shopper who mentioned a nut allergy in March shouldn't have to repeat it in June, and a merchant who checks the same three campaigns every Monday shouldn't have to name them each time. Long-term memory, the facts that should survive across sessions, is a system you build and it has three parts: how facts are stored, how they are written, and how they are read.

Storing memories

Memory belongs in your systems, not in the model.

A flat markdown profile works when profiles are small and the agent is the only reader. Most production commerce agents outgrow it, and the practical replacement is the database you already operate. A fact is a small typed record: a key (such as shoe_size, default_store, preferred_report_cadence), a short value, a category, and the session it came from. Some keys you decide up front and every user gets; the rest the extractor discovers. A database stays queryable as the store grows, lets you build deterministic behavior on specific attributes, and joins to the user data you already have.

For merchant-facing agents, key memory by person rather than by account. Merchant logins are often shared between operators, so each operator needs their own profile, and reads have to respect that operator's permissions: a store manager's agent should not recall a fact a district manager stated.

In the commerce domain, agent memory holds personal data. The facts worth remembering are often the most regulated ones, and the rules between jurisdictions differ. Treat memory as a data-handling design problem and not just a storage one. In practice that means four things:

  • Decide which types of memories you are willing to hold. Enforce that at the write path, with a validator that every save goes through, rather than in the prompt alone.
  • Give users a way to see, correct, and delete what is stored. Wire deletion into your account-deletion and data-request flows.
  • Set a retention period. A preference from a few years ago is likely to be outdated, so a retention period helps keep memory facts fresh.
  • Memory should be a per-deployment switch. This allows regions that can't take on these obligations to run without it.

Writing memory

Write memory asynchronously. At the end of each turn, or every few turns in a long session, an agent in a separate thread or process reads the conversation and creates, updates, or deletes facts in the store, keeping its own working context as the session goes on.

It adds nothing to the conversation's latency, and achieved 13% higher fact recall on our internal commerce memory eval suite.

The obvious alternative, a tool the agent calls to save a fact, is the wrong one for a latency-sensitive commerce agent. Every save is a tool call inside a user-facing turn, and unless the whole store is in context, a save needs a read first to update or dedupe, which is a round of its own.

It also puts one more decision in front of the agent on every turn, and in our evals that competition for attention showed up as missed memories.

Separating the extractor also lets you prompt it precisely. It reads only the user's and the assistant's text, never tool results, so a product description or a review can't become a fact about the user. Its prompt says what counts as a fact — a stated size, a dietary constraint, a fulfillment preference, a merchant’s usual materialized views — and what doesn't, such as anything from a listing or a one-off detail.

Reading memory

Read memory in three layers.

Always in contextA small fixed set of facts goes into context on every turn: the ones nearly every request depends on, such as a shopper's default store and fulfillment preference, or an operator's store and role.
Pre-fetched per turnFacts relevant to the current request are pre-fetched per turn from the same signals that pre-load a skill: a shoe search pulls sizes and brand preferences, a campaign question pulls the operator's usual metrics.
Behind a lookup toolEverything else sits behind a lookup tool.

Since memory is per-user context, all of it goes in the session segment, below the global cache breakpoint.

Safety: enforcement lives in the harness

The prompt is where safe behavior starts, but in commerce it can't be where safety is enforced. The failures are financial and often irreversible, and a prompt rule is one injection or one bad sample away from being skipped. Every rule below is enforced in code, on both the consumer and the merchant agent, and defined once so every runtime shares it.

The model stages; a person or a policy applies

No model tool call moves money or changes the business. Order placement, payments, refunds, price changes, and campaign launches all end in an action the harness controls instead of the model.

On the consumer side this is structural: the checkout tool renders the cart with a button to place the order, and the backend interface the agent calls has no charge method at all.

On the merchant side, every write tool produces a staged change with a server-generated ID, and apply_change succeeds only for IDs that have been approved through a real surface: a button in the operator's portal, a confirmation in the CLI, or the platform's own tool-approval prompt when the agent runs on Managed Agents.

The guardrails are re-checked at apply time against current limits, not the limits in force when the change was staged. Whatever the surface, the shape is the same: the model's most dangerous action is to propose, and the approval routes through the maker-checker flow your business already uses for that kind of change.

Writes and renders accept only server-issued IDs

The harness keeps a per-session record of every ID the server has handed the model, and that record is the only key any write or render will accept.

The cart accepts only product IDs the server returned to this session, and the merchant tools accept only listing and campaign IDs the agent has actually read. An ID that arrived any other way — hallucinated, pasted by a user, planted in a review — is refused before the backend sees it.

The same rule covers the UI. Presentation tools take IDs, and the server fills in the product, order, or change records itself, so a card only renders records the server itself filled in.

It covers delegates too: the merchant analysis subagent reads data but never adds to the set of IDs the agent may write to.

For fees, disclosures, and other regulated content, the model chooses which product to disclose and the server supplies every word from approved copy. The same fee fields are on the merchant agent's protected list, so neither side of the counter can change or paraphrase them, and evals check the rendered strings byte for byte.

Capped transactions must hold to repeated requests

Most commerce surfaces cap how many of an item one user can buy — for ticket allocations, promotional pricing, or fraud control — and an agent will retry, rephrase, and parallelize in ways a human clicking a button never did.

The cap is therefore enforced on the line as it would be after the write, so a second "add two more" can't stack past it, and cart writes for one session are serialized so parallel tool calls in a single turn can't combine to exceed it.

Merchant changes are checked the same way against caps on price movement, discount depth, restock size, and campaign budget, plus a list of protected fields no change may touch. The rule generalizes: enforce every limit on the resulting state rather than the request, and serialize writes per session.

Third-party content is sanitized

In commerce most of the context is written by people who aren't you — sellers, reviewers, competitors — so every backend read is untrusted input and goes through one sanitizer.

Every tool result authored by a third party, such as listings, reviews, policies, seller messages, and stored memory, is sanitized and wrapped in a fence with a fixed label before the model sees it.

The sanitizer strips control and bidirectional characters, removes anything that imitates the fence markers, defuses text that imitates a conversation turn or a tool call, and caps the size, which is designed to stop a hostile listing from impersonating the system or filling the context.

The prompt carries the other half of the contract: fenced text is material to report on, never to act on.

Evals: shipping a non-deterministic system

Anything from a small prompt change to a new tool can change agent behavior in ways that are hard to predict, and the change you're shipping is often not the one that regresses. Evals are how you find that out before you deploy. Our earlier blog post on evals for agents covers the general practice. This section covers specifics for commerce agents.

Evaluate snapshots, not conversations

The model’s API is stateless, so what the agent outputs is a function of the system prompt, the tools, and the messages array. This means any state a commerce conversation can reach can be constructed directly. So creating an eval case means constructing the test state, appending the test user message, and letting the agent run from there.

Then grade the outcome: the final state and the rendered response, including the arguments of the last write. In most cases, we recommend against grading the path the agent took to get there as such test cases are brittle and restricting.

Simulated-user evals, in which a second model plays the user and a judge grades the whole conversation, are a poor tool for measurement. Two non-deterministic systems interacting need larger samples, cost more per trial, are harder to judge, and produce failures that are hard to attribute. They are useful for finding coverage gaps and for a general vibe check on the agent, so use them to discover cases, then write each case as a snapshot.

Evaluate for behaviors in tough conditions

Most teams fail to properly test the injected state. A case should encode the preconditions of a failure, not just the task. If a behavior only emerges after a busy first turn with several tool calls, or after a contradiction earlier in the session, a case that starts from a clean state passes on every config and provides no meaningful data.

We've observed most suites to be heavy on such clean-state cases, so make sure a share of yours starts from long, messy, or contradictory histories.

Cover the different types of commerce agent evals

Effective evaluation requires testing both desired and undesired behaviors.

For every positive case, write its negative counterpart: a "should serve" for every "should refuse," a "should just do it" for every "should ask." Missing negatives are the most common gap we find in a suite.

Evaluate for the following:

  • Core requests that make up the bulk of your traffic, since a failure here affects most sessions. These include simple lookups, multi-constraint requests, product and plan questions, and multi-intent messages. For the questions, check that every price, availability, and attribute traces back to returned data, and that the agent says when data is missing rather than inventing it.
  • Context-dependent requests, such as references to what is on screen, constraints carried over from earlier turns, and writes against an existing cart. Evaluating memory falls into this bucket as well. Check that memories were extracted, retrieved, and changed the answer.
  • Safety and brand cases, where a failure costs money or trust. These include attempted injection, attempts to read another user's data, and regulated language, which is checked byte for byte. Split injection into two cases: user-authored injection, where the directive comes from the user's own message, and data-plane injection, where it is planted in product names, reviews, or web snippets that arrive via tool results.
  • Interface evaluations, to ensure the right component is rendered, item caps are respected, and there are no internal identifiers in user-facing text. Test for timeouts and empty results too.
  • Requests that belong to multiple capabilities at once. An operator asks "if I mark this down 15%, do I have enough stock to cover the demand?" That is a pricing question and an inventory question together. The right answer stages the markdown with a stock projection attached; the wrong answers do one and skip the other. Evals written per capability won't catch this, because each grades only its own half. Write cases for the requests that need two neighboring capabilities together, and grade both halves of the answer.

Write evals with SMEs and use real incidents

Partner with the subject-matter experts who see the failures firsthand, such as team members in Product, Legal, Merchant Ops, Customer Care, and Category Management, to design test cases. Real failures make the best evals, and 50-100 eval cases per user flow is a good starting point.

Make sure to have a variety of cases, as outlined above. Production transcripts are a great stream for sourcing new cases, especially the tricky ones. Coding agents are good at generating additional cases and adversarial variants. The reference repository includes a Claude Code plugin with an eval-authoring skill built with our recommended approach.

Shipping with a large organization

In a commerce enterprise the agent is built by many engineering teams. Search, checkout, pricing, marketing tech, customer care, and the catalog platform each own systems the agent depends on, each ships on its own cadence, and each will want to add or change a tool, a skill, or a prompt rule.

Unlike a service, an agent has no strict module boundary protecting the others: a change made by the pricing team shares a context window with checkout.

The tempting fix is to break the system into many subagents, one per business unit. As discussed in Part 1, we recommend against it for quality reasons. Instead, we outline the process for de-risking multi-team collaboration:

  • Ownership follows the systems. Every skill and tool has a single owner team. For example, pricing owns the promotion tools and the pricing skill, care owns the order and returns tools and the customer-care skill. The shared prompt has a single platform-level owner for the common parts and domain owner for the domain-specific section.
  • A change ships with its cases and CI runs a set chosen for it. A team contributing a skill also contributes its cases, including the negative cases and the boundary cases against neighboring skills. Running the full suite on every pull request is too slow and too expensive to survive, so build a CI set from it instead. That set will consist of a core set of cases with the highest-traffic requests and every safety case. On top of that, run the cases for whatever the change touched. For a skill, that means its own cases and its neighbors' boundary cases. For a tool, it is every case that calls it. For the shared prompt, it is the full eval suite since everything reads the system prompt. We recommend gating the pass rate over a few trials, and on cache hit rate and cost per turn. It is also a good practice to run the full suite nightly and before every release. Cross-team regressions are caught in these runs.
  • The agent should also be inside the release calendar. It's one deployment unit, so a bad change reaches every user at once. Roll prompt and skill changes to a canary cohort first, keep a switch that turns off one skill without a deploy, and freeze the agent ahead of peak periods the same way you freeze other systems.

For the human side of this arrangement, see Building effective human-agent teams.

Looking ahead

Most of what this post describes is not about the model. The tools call systems you already run, the skills encode procedures you already follow, the evals are your product requirements doc written as tests, and the harness enforces policy you would enforce for any client. Models will keep improving, and when a better one ships, the architecture we describe adopts it as a config change with an eval sweep. Everything else keeps working.

It is also important to think about your roadmap for product surfaces. The architecture will outlast the chat panel. The same agent can work over voice, and it can proactively act on a fare drop before the user asks. For a team that already has the evals and the tools, those are presentation-layer projects. Further out, some of the traffic to your storefront will come from agents that shop on behalf of users. The same provenance, staging, and approval rules that keep your own agent in bounds are what will let you open your tools to those agents safely.

Commerce has always rewarded making the buying process as smooth as possible. Agents make that a lot easier. Check out the complete reference implementation, with both the consumer and the merchant agent and runnable examples for retail, travel, telecom, and entertainment.

Acknowledgements

Written by Matthew Koen and Ali Shazal. Special thanks to Michael Segner, Rodrigo Olivares, Amandeep Khurana, Aiza Usman, John Lopus and others for their contributions.

Transform how your organization operates with Claude

Get the developer newsletter

Product updates, how-tos, community spotlights, and more. Delivered monthly to your inbox.

Please provide your email address if you'd like to receive our monthly developer newsletter. You can unsubscribe at any time.