The Claude Cowork product guide

We share how to get started with Claude Cowork, including the workflows, habits, and plugins that turn your ideas into polished deliverables.

  • ProductClaude Cowork
  • DateJune 5, 2026
  • Reading time3 min
  • Share

Most AI tools are conversational. You ask a question, you get an answer, and the work of turning that answer into something useful—a deck, a doc, a spreadsheet, an email—is still manual.

Claude Cowork, our new knowledge work agent, lets you delegate this work to Claude so you can focus on solving more the strategic and creative problems that's occupying your time. Running in the Claude desktop app, Claude Cowork reads and writes local files, works across connected apps like Slack and Google Drive, and carries multi-step tasks through to real deliverables, with citations back to the actual files and messages. You describe the goal, desired outcome and cadence, and Claude lays out the steps and does the work, ensuring that you're along every step of the way.

To help you get started, we put together a practical product guide for Claude Cowork. We share:

  • What makes Claude Cowork different from conversational AI tools and its core capabilities, including local file access, subagents, long-running work, and scheduled tasks
  • A product matrix for understanding when to use what tool: chat for conversational drafting, Claude Code for coding, and Claude Cowork for cross-app knowledge work
  • Setup and system requirements, the permissions model, and what to try first
  • Seven common Claude Cowork workflows, including research briefs, meeting prep, and recurring reports
  • How to use plugins for specific knowledge work like marketing and product management

Check it out, here.

Get started with Claude Cowork today.

Transform how your organization operates with Claude

Get the developer newsletter

Product updates, how-tos, community spotlights, and more. Delivered monthly to your inbox.

Please provide your email address if you'd like to receive our monthly developer newsletter. You can unsubscribe at any time.

The Claude Cowork product guide | Claude by Anthropic