The full Claude Desktop experience on AWS, Google Cloud, and Microsoft Foundry

  • ProductClaude Enterprise
  • DateJune 22, 2026
  • Reading time4 min
  • Share

Organizations that use Claude Desktop through AWS, Google Cloud, and Microsoft Foundry now get the full Desktop experience — chat, Claude Cowork, and Claude Code, all in one app.

Now IT teams can keep inference inside their own environment across products, and deploy Claude Desktop organization-wide with per-user SSO, MDM policy templates, an offline installer option, and an M365 connector that can run entirely on the device.

Inference runs on your cloud in the regions you configure and conversation history is stored locally. You control the endpoints data connectors reach and the aggregated telemetry Anthropic receives.

One surface for the entire organization

Until today, customers using Claude Desktop through AWS, Google Cloud, and Microsoft Foundry only had access to Claude Cowork and Claude Code. Now, one deployment covers every role, and each surface has its own policy key, so you decide who gets what, and when.

Chat for quick answers and thinking through a problem. Claude Cowork for the work your people would rather hand off: Claude researches across approved sources, works with the files already on the device and builds the deliverable, surfacing results when it’s done. Claude Code for engineers who want agentic coding without living in a terminal.

Deployment controls

Deploying Claude Desktop organization-wide means working within the systems you already have.

Sign in like any work app. Employees use the same work account they use for everything else: IAM Identity Center, Workforce Identity Federation, Microsoft Entra ID, or any OIDC provider like Okta. No shared keys to rotate, no cloud credentials on end-user machines.

Deploy like any app you already manage. Export policy templates from the setup UI and push them through Intune, GPO, or Jamf. An offline installer covers air-gapped environments.

Know it works before anyone sees it. Test every connector, confirm which Claude models your provider serves, and verify the connection, all before rollout. A model guard keeps routing on Claude, including in GovCloud, even if a setting is misconfigured.

Start small, expand as adoption grows. Chat, Claude Cowork, and Claude Code each have their own policy key, so you can give non-technical teams chat and Claude Cowork, engineering Claude Code, and then broaden access as teams adopt each surface. Your hard-deny rules apply across every tab.

Bring Claude to where the work lives. A Microsoft 365 connector gives Claude access to mail and documents through your own Entra app, with tenant allowlisting and beta support for GCC High/DoD endpoints. For the strictest residency requirements, use our local connector, and the connection stays between the device and Microsoft.

“"We rolled out Claude Desktop fast through our existing cloud environment — no separate vendor contract. Our own LLM Gateway let one team deploy it to hundreds of users worldwide, with no heavy infrastructure build-out." - Sarang Oh, Analytics/AI Team Leader, Hanwha Solutions”

Getting started

For admins, the deployment guide walks through SSO, policy templates, and pre-rollout validation. Or contact your account team and we'll help you plan the rollout.

Transform how your organization operates with Claude

Get the developer newsletter

Product updates, how-tos, community spotlights, and more. Delivered monthly to your inbox.

Please provide your email address if you'd like to receive our monthly developer newsletter. You can unsubscribe at any time.