The path to an AI-native SDLC: where and how to start

The prerequisites and three steps for getting started: agree on targets, find your biggest bottleneck, and fix it with one team.

  • Product Claude Code
  • Authors Louis Claxton, Reshmi Krishna, Bernard Park
  • Date December 17, 2026
  • Reading time 16 min
  • Share

The most popular article on Claude.com, the AI-native SDLC playbook, lays out a comprehensive and practical blueprint for what an enterprise software development lifecycle looks like when each stage (plan, design, build, test, deploy, maintain) is fully enabled by AI. The goal is to ensure acceleration at one stage isn't bottlenecked by another.

Animated diagram of work flowing through the six SDLC stages. Code is written in minutes at Build, then waits for days at Deploy, held up by review queues, change boards, and release windows.

Speeding up one stage isn't enough. AI-assisted coding gets more work moving, but it backs up at code review and release evidence.

It was written based on our experience at Anthropic, which moves fast, as well as our work with large, regulated enterprises undergoing ambitious transformations. Governance and auditability were essential components within each step.

Since its publication two things have prompted us to expand on its guidance:

  1. We've worked with more teams with different levels of maturity, tech debt, budget, and organizational structures.
  2. We've launched Claude Ship and made significant updates to Claude Security, which provide additional options that teams can adopt to streamline their processes from build to maintain.

The original article and free Claude Academy course remain the best place to understand the final state—this article will go deeper into the question we've heard most frequently from technical and business leaders on this topic, "how do we get started?"

We'll cover the pre-requisites for this evolution and the three steps you can take to determine where to start so you can show meaningful progress (and continue to build on that progress).

Diagram of three steps from first use of Claude Code to an AI-native SDLC. Before you begin: make it a team habit. Step 1: agree on your target. Step 2: find your bottleneck. Step 3: fix the bottleneck you picked. After the first change ships, clear one bottleneck, then find the next.

You don't have to change everything at once. Find the stage where work waits the longest, fix it with one team, then move to the next one. Let's start with the prerequisites.

Before you begin: the pre-requisites

You are ready for Step 1 when these statements are true for at least one team:

1. The team uses Claude Code on real work every week. In other words the build phase starts first. If you are rolling Claude Code out for the first time, make setup easy. Stripe deployed Claude Code to 1,370 engineers with a zero-configuration setup that worked immediately on every developer's machine.

2. Agents can read and check your codebase and ticket systems. Start with a repo where it's easier for Claude to act with full context. For example, one with a corrected and merged repo map and a short, shared CLAUDE.md. Make sure you can track all sessions there so you can produce evals to iterate downstream. Claude should also be able to connect to the tools your coding team uses whether internal tools or third-party plugins.

You'll also want to review how different features work with your stack. For example, Code Review is part of Claude Ship, which needs GitHub repositories and a Claude Team or Enterprise plan. Claude Ship isn't available with Zero Data Retention, the HIPAA configuration or customer-managed encryption keys. Find out if your teams use Claude directly or through a cloud provider. Identify what must stay in your network. Some features depend on the provider, so decide this before you choose tools.

Animated diagram of Claude Ship. Code Review finds issues on a PR, PR Steward (beta) pushes fixes, and Claude Approvals (beta) approves under team policy until the PR is ready to merge.

3. Claude Code sessions export telemetry to a system you already monitor. You can see usage, cost and tool failures for each team. This data helps you identify bottlenecks, build the business case, and quickly catch technical issues.

4. Set limits on what agents can reach before you give them more autonomy. Claude Code's sandbox limits where shell commands can write and which sites they can reach. In our internal use, the sandbox cut permission prompts by 84%. Anthropic's engineers code on remote virtual machines (VMs), where agents can reach only an approved list of destinations. The enterprise guide to securing coding agents provides detailed best practice guidance.

5. You are set up technically for success. Tests and the build run with one command, so Claude can check its own work. If you repeat a code check by hand, make it a verification skill. Claude can query at least one internal system through a tool your team designed, such as an MCP server. This gives Claude the internal knowledge of your stack, company, and domain.

6. A directly responsible individual (DRI) or a specific team owns the rollout and a senior leader has agreed to serve as champion of the overall initiative.

Step 1: Agree on your overall targets

Engineering, security, product and release must be aligned on the same targets and desired outcomes or teams can start working at cross purposes. While you can also have stage specific goals, overall targets help focus efforts and scope.

Set goals you can measure

Pick one number for speed and one for quality. The first identifies the bottleneck and the second ensures additional speed doesn't come from reducing the integrity of the final output.

The target for the Claude Code team was for most PRs to merge with at most one person involved (inclusive of the author) without an increase in reverts or incidents.

From June to September, merged PRs to the Claude Code codebase more than doubled while the share we had to revert fell by more than 40%.

Intercom used slightly different speed and quality metrics: averaged PRs merged for everyone in R&D and downtime from breaking code changes.

Set your risk levels

Each organization will have different approaches to measuring and tolerating risk. This is an essential step because, like a quality target, it creates a necessary constraint on what bottlenecks you can remove.

Ask a senior engineer and your control owner to sort recent changes into three lists with rationale: exploration, routine, and critical. These ideally should be decisions driven from a review of industry regulations and the scope of the impact as well as from data on past incidents, issues, reverts, and fix forwards.

At the risk of stating the obvious, if the team doesn't work to move more changes toward requiring fewer human approvals then the bottlenecks will remain. This should be the stated goal. The common misconception, however, is that this means having the enterprise take on more risk.

If every change gets the same level of review, the bottleneck will remain. The goal is to focus reviewers on the changes that carry the most risk, and to lighten review on lower-risk changes as your data supports it.

Getting there starts with stronger safeguards. Put guardrails in place to monitor changes, and use AI to reduce the burden on reviewers (e.g. with code review) before you reduce approvals.

As described in Our PRs doubled every 45 days. Here's how code review kept up, the Claude Code team used a classifier to identify risky changes based on their description of the product and risks (you can use Claude Approvals for this currently in beta). They also made design choices like starting to reduce the Claude Code CLI's startup path to isolate risk in smaller components.

Diagram of three risk tiers for a team's code, from lower to higher risk. Exploration, such as prototypes and throwaway scripts: people review the output. Routine, such as small, well-tested changes: people review test results and findings. Critical, such as payments and authentication: people review every step, spec to release.

Build a small eval set

Evals are test cases that define correct results for your team. Look for them in your repos. We built our reviewer's eval set from past PRs that caused incidents, with their reverts and fix-forwards. Engineers who knew the code confirmed each bug. /eval-builder (beta) can help you build one from your own PRs. Start with:

  • Incidents, reverts and fix-forwards
  • Bugs that review missed
  • Review comments that found real problems

If you save session transcripts, point Claude at them and ask how engineers actually used the skill or workflow you want to evaluate. It can pull out the tasks people gave it, where they corrected it, and which models, settings, and costs were involved. The corrections make good test cases.

Use a small sample as your first eval set. Test Claude's work against your own code and reviewers. Keep this step short.

Assign your owners

Most organizations need:

  • An executive sponsor for engineering, security and assurance. This person is the DRI for priorities and agrees to one approach for all teams.
  • A product owner for the specs and the intent. The intent states what to build.
  • A tech lead who writes the review policy.
  • A security lead, from the start. Claude Code's security tools run in addition to your current scanners. If you can't use our managed products, the practices still apply. You can run /security-review and the open-source security review GitHub Action yourself.
  • A platform engineer and a release or change manager who build and run the approval gates.

Step 2: Find your bottleneck

At the end of this step, you should have identified one bottleneck with an owner and a baseline.

Map your current state and find your longest wait

Identify the path from idea to production for the work produced by the team. Gather data from the last month to three months at each stage.

StageMeasure the time from…Data source
PlanRequest created → requirements approvedTracker
DesignRequirements approved → spec approvedTracker or design docs
Build and testReady to build → PR ready for reviewTracker and PR history
Deploy: CICI triggered → final result, including queue time and rerunsCI history
Deploy: reviewPR ready for review → required approvals completePR history
Deploy: releasePR merged → live in productionPR history and deployment logs
MaintainProblem detected → fix live in productionIncident tracker and deployment logs

Identify the stage with the longest wait. Make sure it has a willing owner with time reserved each week.

Chart asking which stage to fix first. Of one change's 20 days, 15 were spent waiting: Plan 2 days, Design 2 days, Build no wait, Test 1 day, Deploy review 7 days (the longest wait), and Deploy release 3 days. A second column shows how much agents do at each stage on a crawl, walk, run scale, with Deploy review moving up one level.

Then determine what maturity stage you are at currently and your desired end state. Generally:

  • Crawl: People prompt
  • Walk: People approve
  • Run: People set limits and/or policies

Diagnose the issue and plan your AI native solution

Diagram of who does what in an AI-native SDLC. Claude drafts the intent, writes the spec, plans then writes code, runs tests and fixes failures, reviews every PR, and diagnoses incidents. A person accepts the intent, signs off the spec, approves the plan, checks the results, approves the PR and release, and decides what to fix. Production issues feed back into planning.

The implementation details of each stage and solution can be found in the AI-native SDLC playbook, but at a high level:

StageCommon issuesSuggested progression
PlanIdeas, including those from customers and the field, lose context or stall before product owners can decide on them.Crawl: A product owner works with Claude to draft a PRD.Walk: A person asks Claude to draft intent.md using a governed skill. Accepted or closed by the product owner.Run: Your product organization defines what an intent looks like, and distributes the definition as a plugin. The intent.md is automatically drafted by Claude as the product owner brings in business context and requirements, and is merged into the feature branch of the git repository for Claude Code to reference as a source of truth.
DesignTime and detail is lost between the plan and design stages. Security, compliance, brand or UX assessments are lengthy and issues still arise later in the process.Teams spend too long debating how something should work before they have anything to try.Crawl: An engineer works with Claude to produce a design doc. Security, compliance, and privacy impact assessments are separate.Walk: Claude uses the accepted intent.md as a trigger to write one spec.md covering requirements and design. Claude applies policies maintained by security, compliance and privacy teams as it writes the spec.Run: For Claude Code, we now plan more in PRs and prototypes and less in design docs. Many internal users try the prototypes, and we act on their feedback. If Claude rates a launch low risk, the team can approve its own project security review.
BuildEngineers have to guide and approve each step, so they can only manage a few tasks at once.Code quality and consistency vary.Crawl: An engineer agrees the approach with Claude before any code is written, including which files will change and which tests to run. They review each edit and command as Claude works.Walk: Claude builds from spec.md in auto mode using shared skills, hooks, and a well-maintained CLAUDE.mdRun: Engineers run several sessions at once, each in its own environment within the limits you set, with a clear definition of done.
TestDefects are found late so people have to check Claude's work multiple times.Crawl: Engineers run some checks before opening a PR but it's not consistent or systemic.Walk: CLAUDE.md tells Claude to run the build, tests and lint before saying the work is done. Claude fixes any problems and shows the results. Engineers step in if Claude gets stuck or needs a decision.Run: Before a PR opens, Claude also uses verification loops with skills like /code-review to find bugs and /verify to check that the change works in the app. Evals use real tasks to show whether changes to Claude's setup make its work better or worse.
DeployCI takes long because it runs more tests than necessary or jobs wait for available machines.There are more PRs than people can review.Crawl: CI runs the same tests on every PR. An engineer reviews their peer's PR manually and with Claude. Authors revise, then ask for another review.Walk: Claude helps diagnose CI failures and reviews every PR using the team's REVIEW.md. Engineers run a slash command like /ship to open a PR and have Claude work on review comments and failed checks. A code owner approves every PR. A hook blocks Claude’s Bash deploy commands until a release manager approves.Run: Teams use test impact analysis to choose which tests to run on each PR. PR Steward (beta) works on review feedback and failed CI checks. Claude Approvals (beta) uses rules and risk levels set by the team to decide who needs to approve each change and when Claude can approve it.
MaintainUrgent incidents wait for someone to respond.New vulnerabilities are found between scans.Crawl: People respond to alerts and incidents as they come in. Security scans run before releases or audits.Walk: When a metric goes outside its normal range, a script starts Claude with read-only access. Claude investigates and writes an intent.md, then the service owner or on-call engineer decides whether to fix the problem now, schedule it or dismiss it. Claude Security (beta) scans code regularly, checks its findings and suggests patches for people to review.Run: For serious problems, Claude can open a PR for review or start a pre-approved runbook. Claude Tag is the first to respond to incidents in Slack. People guide it and authorize its actions. Teams add an eval for each incident they fix and each type of vulnerability they find.

Step 3: Fix the bottleneck you picked

Apply the solution you chose to one real change using your own code and controls. At the end of this step, the change is in production and you can compare results to your baseline.

Prepare for the new process

One option is a workshop where your team builds a feature together. Start these items early, because some take longer than the workshop:

Check this list together two days before the workshop. If documents or test cases are missing, change the use case. You won't have time to create them during the workshop.

Run the change

Follow the progression in Step 2 for the stage you picked. Prompt each step by hand, then automate the steps that work reliably. Write a policy as a skill before you enforce it. Use a hook for each rule that has no exceptions.

Diagram of three ways to test an agent before you automate. By hand: you prompt each step, until it catches your past bugs. In shadow: Claude reviews without acting, until it misses nothing serious your reviewers catch. Automated: Claude reviews before you approve, and you pause if reverts rise.

Run a new agent in shadow mode first:

  1. Grade it on your eval set.
  2. Let it assess live changes without taking action.
  3. Compare its output with your team's decisions.

At Anthropic, new AI reviewers start in shadow mode, and people approve their comments until they trust the reviewer. Claude Approvals (beta) has an observe-only mode for the same purpose. Shadow mode can continue after your first change ships. Run the eval set again when you change a rule, a skill or the model.

Compare and expand

Compare your results to the baseline and record the gaps. Then add more teams if you hit your speed target while keeping reverts flat.

Two-by-two grid for checking whether the pilot worked after 30 days live. Ships in 15 days with revert rate not up: roll out to more teams. Ships in 15 days with revert rate up: add tests for missed bugs. Takes longer with revert rate not up: recheck the bottleneck. Takes longer with revert rate up: back to shadow mode.

Share the standard from your first teams. When they agree on a framework, leaders should support it and help new teams adopt it. Without one standard, teams use different methods.

Use the same intent format, review policy and approval gates for all teams. Inside those limits, teams choose how they work and propose changes to the standard.

Record what you learned where the whole company can use it. To do this, move private laptop setups into shared skills, plugins and managed settings.

Give shared plugins clear owners. We suggest two or three engineers from different teams, who approve the content and keep it current. At minimum, give one person authority over settings and plugins. Managed settings can install the plugins for everyone.

Your reward for all this hard work? A new bottleneck.

After you fix one bottleneck, a new one often appears. Our Deputy CISO writes that, in his experience, test and CI is the most painful bottleneck for engineering teams that make this change.

That doesn't mean your work was for naught. Each bottleneck is one step closer to completing your evolution to an AI-native SDLC.

Acknowledgements

Thanks to Andrei Korchagin, Bernard Park, Morgan Westlee Lunt, Tom Deaney and Akshay Surve for reviewing and contributing to this guide.


Addendum: frequent questions

We already track work in other tools. Do we have to move everything to markdown in git?

No. You can use your current tools and markdown together. For each artifact, such as a spec or a ticket, choose one source of truth and link the two copies. Start with a link from each record to its commit.

Will we ever stop reading code?

For some code, probably. Few engineers read assembly today, and some source code can go the same way. There is no one size fits all—each organization and team should decide based on its needs.

How do we make our codebase easy for agents to read and check?

Agents need two things. They need context about your code, and they need deterministic checks, such as tests and lint rules, that show if their work is correct. Pick the approach for your type of codebase.

For modern apps that your team changes often, ask Claude to read the repo and draft the map. The repo owner corrects and merges it for use in later steps. The map should include:

  • The main areas of the code
  • How to build and test each area
  • The team's conventions
  • Common problems for new engineers

A map may not be enough for legacy apps and monorepos. Keep current technical and non-technical documentation where Claude can access it, such as a wiki. This can include:

  • API documentation
  • Business rules and logic
  • How key workflows run

Also measure how long your test command takes. If yours takes more than about two minutes, find a faster subset for the area you plan to change.

Our codebase is decades old. Where do we start?

This is the hardest case we see. Don't start on your most fragile system. Start with a small task, such as test coverage, on-call triage or one migration. Our guide to preparing for AI-driven code modernization covers the larger job.

We have one very large monorepo. Will Claude Code work on it?

Yes, but a larger repo needs more careful setup:

  • Start with one package or subsystem. Launch Claude from that directory, so it loads the local CLAUDE.md and the shared root file.
  • Give each area its own test and lint commands.
  • Prevent reads of generated and vendored code.
  • Add a code intelligence plugin, so Claude can find symbols without a file scan.
  • If a change crosses packages, plan it first and keep it in one session.
  • Give the shared setup one owner.

The large codebase guide has the settings. Our post on large codebases covers rollout and ownership.

Our work is in many repos and tools. How does Claude find what it needs?

Before you adjust review, connect Claude to the systems that a change uses:

  1. Take one real change. List each place that has information about it, such as repos, the tracker and design documents.
  2. Let Claude query each place under your current access rules.
  3. Test Claude with questions your senior engineers can answer. If an answer is wrong, fix the tool or remove the old document.

What if one change spans several services and teams?

Give the spec one owner. Each team writes a sub-spec that links to the spec and states the team's responsibility. Compare the sub-specs for gaps and overlaps before the build starts. The playbook suggests a dedicated intent repo only when intent spans many repos.

Transform how your organization operates with Claude

Get the developer newsletter

Product updates, how-tos, community spotlights, and more. Delivered monthly to your inbox.

Please provide your email address if you'd like to receive our monthly developer newsletter. By submitting, you acknowledge the Anthropic Privacy Policy(opens in new tab) and can unsubscribe at any time.