Think through hard problems in voice mode

Starting today, voice mode runs on Claude Opus, Claude Sonnet, and Claude Haiku, reaches the tools you’ve connected like Gmail and Slack, and speaks many more languages.

  • Product Claude apps
  • Date July 23, 2026
  • Reading time 4 min
  • Share

Some problems you can't type your way through. Voice mode is for practicing for an important pitch meeting, deciding between multiple offers, reviewing your own process out loud, or brainstorming new ideas.

A sounding board that keeps up

After we added hands-free conversation earlier this year, people started using voice mode for more than quick questions. They began working through real business problems across longer sessions, out loud rather than through text. But until now, voice mode only ran on our Claude Haiku model, which we chose for speed. It kept conversations quick, but not always deep.

Claude Opus and Sonnet, models designed for hard problem-solving, are now available in voice mode. You can switch models mid-conversation from the model picker. Voice mode uses the fastest version of whichever model you’ve selected, so the conversation runs smoothly. It defaults to the last model you used in text chat, so you can move between voice and text without starting over.

With more capable models, you can talk through a half-formed idea and work out what you actually think. Claude asks follow-up questions and builds on your thinking rather than handing you an answer. Voice mode takes turns, meaning Claude listens, pauses to think, and then responds.

A few things to try:

  • Practice for an important conversation and ask Claude for feedback on your communication style.
  • Talk through a client pitch and ask Claude to find gaps in your logic.
  • Brainstorm ideas for your product roadmap and ask Claude to validate them with competitive research.
  • Ask Claude to help you evaluate a few different hypotheses for why your last video went viral.

From talking to doing

When you’ve decided what to do, ask Claude to do it. Some examples of what you can achieve in your tools:

  • Running late? Ask Claude to push a meeting on your Google Calendar by 30 minutes.
  • Turn a conversation about a client pitch into a one-pager in Canva.
  • Ask Claude to summarize the emails you’ve received today and draft responses to the most critical ones.

Claude will ask for permission before using one of your connected tools. You can connect a new tool in Settings > Connectors on the Claude mobile, desktop or web apps.

Converse in many more languages

With many more languages now available in voice mode on every plan, you can talk with Claude in the language you think in, switching mid-conversation. Available languages include:

  • English
  • French
  • German
  • Hindi
  • Indonesian
  • Italian
  • Japanese
  • Korean
  • Portuguese (Brazilian)
  • Spanish (Latin America)
  • Spanish (Spain)

Tell Claude out loud to switch from English to your language of choice, or select your language from the language picker in voice settings.

Claude doesn’t automatically detect your language, so you’ll need to ask out loud or select your language to make the switch from English. You will need to set your language specifically for voice mode, as your previous language settings will not carry over.

Getting started

The latest update to voice mode is available in beta to all chat users on mobile, desktop, and web, but works best from your phone. On the Free plan, you get Claude Haiku, one connected tool, and all available languages. Paid plans can access expanded models and all your connected tools. Voice conversations count toward your regular usage limits.

Try voice mode in the Claude mobile app by tapping the sound wave icon, or download the app to get started.

Transform how your organization operates with Claude

Get the developer newsletter

Product updates, how-tos, community spotlights, and more. Delivered monthly to your inbox.

Please provide your email address if you'd like to receive our monthly developer newsletter. You can unsubscribe at any time.