Token-saving updates on the Anthropic API

Claude now offers cache-aware rate limits, simplified prompt caching, and token-efficient tool use to help developers increase throughput and cut costs.

  • ProductClaude Platform
  • DateMarch 13, 2025
  • Reading time6 min
  • Share

We've made several updates to the Anthropic API that let developers significantly increase throughput and reduce token usage with Claude 3.7 Sonnet. These include: cache-aware rate limits, simpler prompt caching, and token-efficient tool use.

Together, these updates will help you process more requests within your existing rate limits and reduce costs with minimal code changes.

Increase your throughput with prompt caching

Prompt caching allows developers to store and reuse frequently accessed context between API calls. This lets Claude maintain knowledge of large documents, instructions, or examples without sending the same information with each request—reducing costs by up to 90% and latency by up to 85% for long prompts. We’ve released two improvements to prompt caching for Claude 3.7 Sonnet that work together to help you scale more efficiently.

Cache-aware rate limits

Prompt cache read tokens no longer count against your Input Tokens Per Minute (ITPM) limit for Claude 3.7 Sonnet on the Anthropic API. This means you can now optimize your prompt caching usage to increase throughput and get more out of your existing ITPM rate limits. Your Output Tokens Per Minute (OTPM) rate limit remains the same.

A bar chart showing additional throughput with cache-aware ITPM.

This makes Claude 3.7 Sonnet particularly powerful for applications that benefit from extensive context while requiring high throughput, such as:

  • Document analysis platforms that need to maintain large knowledge bases in context
  • Coding assistants that reference extensive codebases
  • Customer support systems that leverage detailed product documentation

Cache-aware ITPM limits are available for Claude 3.7 Sonnet on the Anthropic API.

Simpler cache management

We've updated prompt caching to be easier to use. Now, when you set a cache breakpoint, Claude automatically reads from your longest previously cached prefix.

You no longer need to manually track and specify which cached segments to use as we automatically identify and use the most relevant cached content. This not only reduces your workload, but also frees up more tokens.

A comparison of prompt caching with and without automatic use of the largest cached prefix.

This feature is available on the Anthropic API and Google Cloud’s Vertex AI. Explore our documentation to learn more.

Token-efficient tool use

Claude is already capable of interacting with external client-side tools and functions. This update lets you equip Claude with your own custom tools to perform tasks—like extracting structured data from unstructured text or automating simple tasks via APIs. Claude 3.7 Sonnet now supports calling tools in a token-efficient manner, reducing output token consumption by up to 70%. On average, early users have seen a reduction of 14%.

To use this feature, simply add the beta header token-efficient-tools-2025-02-19 to a tool use request with Claude 3.7 Sonnet. If you are using the SDK, ensure that you are using the beta SDK with anthropic.beta.messages.

Token-efficient tool use is currently available in beta on the Anthropic API, Amazon Bedrock, and Google Cloud’s Vertex AI.

Text_editor tool

We also introduced a new text_editor tool, designed for applications where users collaborate with Claude on documents. With the new tool, Claude can make targeted edits to specific portions of text within source code, documents, or research reports. This reduces token consumption and latency, all while increasing accuracy.

Developers can easily implement this tool in their applications by providing it in their API requests and handling the tool use responses.

The text_editor tool is available on the Anthropic API, Amazon Bedrock, and Google Cloud's Vertex AI. See our documentation to get started.

Customer Spotlight: Cognition

Early users, like Cognition, are leveraging these updates to improve token efficiency and response quality. Cognition is an applied AI lab and the maker of Devin, a collaborative AI teammate that helps ambitious engineering teams achieve more.

“Prompt caching allows us to provide more context about the codebase to get higher quality results while reducing cost and latency. With cache-aware ITPM limits, we are further optimizing our prompt caching usage to increase our throughput and get more out of our existing rate limits,” said Scott Wu, Co-founder and CEO at Cognition.

Get started now

These features are available today to all Anthropic API customers. You can implement them immediately with minimal code changes:

  1. Take advantage of cache-aware rate limits: Use prompt caching with Claude 3.7 Sonnet.
  2. Implement token-efficient tool use: Add the beta header token-efficient-tools-2025-02-19 to your requests and start saving tokens.
  3. Try the text_editor tool: Integrate it into your applications for more efficient document editing workflows.

Transform how your organization operates with Claude

Get the developer newsletter

Product updates, how-tos, community spotlights, and more. Delivered monthly to your inbox.

Please provide your email address if you'd like to receive our monthly developer newsletter. You can unsubscribe at any time.