Claude can now use tools

Claude now connects with external tools and APIs to perform tasks, manipulate data, and deliver more accurate responses.

  • ProductClaude Platform
  • DateMay 30, 2024
  • Reading time6 min
  • Share

Tool use, which enables Claude to interact with external tools and APIs, is now generally available across the entire Claude 3 model family on the Anthropic Messages API, Amazon Bedrock, and Google Cloud's Vertex AI. With tool use, Claude can perform tasks, manipulate data, and provide more dynamic—and accurate—responses.

Tool use

Define a toolset for Claude and specify your request in natural language. Claude will then select the appropriate tool to fulfill the task and, when appropriate, execute the corresponding action:

  • Extract structured data from unstructured text: Pull names, dates, and amounts from invoices to reduce manual data entry.
  • Convert natural language requests into structured API calls: Enable teams to self-serve common actions (e.g., "cancel subscription") with simple commands.
  • Answer questions by searching databases or using web APIs: Provide instant, accurate responses to customer inquiries in support chatbots.
  • Automate simple tasks through software APIs: Save time and minimize errors in data entry or file management.
  • Orchestrate multiple fast Claude subagents for granular tasks: Automatically find the optimal meeting time based on attendee availability.

Improved developer experience

To make it easier to leverage the intelligence of the Claude 3 models with tools, we’ve also built in features that help developers further customize the end-user experience.

  • Tool use with streaming reduces wait times to create more engaging interactions: Streaming enables real-time responses in applications like customer support chatbots for smoother, more natural conversations.
  • Forced tool use allows developers to instruct Claude on tool selection: Developers can specify which tools Claude should use or leave the choice with Claude, helping create more targeted and efficient applications.
  • Tools also work with images: Claude can incorporate image inputs in live applications.

During our beta many developers used Opus to build sophisticated user-facing assistants. To further enhance this experience, Opus will now include <thinking> tags in its outputs, clarifying Claude’s reasoning and simplifying the debugging process for developers. Our Claude 3 models are currently unable to support parallel tool calls.

Customer spotlight: StudyFetch

AI-native learning platform StudyFetch uses Claude's tool use capabilities to power its personalized AI tutor, Spark.E. By integrating tools to track student progress, navigate course materials and lectures, and create interactive user interfaces, StudyFetch has created a more engaging educational environment for students globally.

"Claude with tool use is accurate and cost-effective, and now powers our live voice-enabled AI tutoring sessions. Within just a few days, we integrated tools into our platform,” said Ryan Trattner, CTO and Co-Founder at StudyFetch. “As a result, our AI tutor, Spark.E, acts agentically—displaying interactive UIs, tracking student progress in context, and navigating through lectures and materials. Since implementing Claude with tool use, we've observed a 42% increase in positive human feedback."

Customer spotlight: Intuned

Intuned, the browser automation platform, uses Claude to power data extraction within their cloud platform. With AI-powered data extraction, Intuned is able to drastically improve the developer experience in building and executing more reliable browser automations.

"Claude 3 Haiku with tool use has been a game changer for us. After accessing the model and running our benchmarks on it, we realized the quality, speed, and price combination is unmatched,” said Faisal Ilaiwi, Co-Founder at Intuned. “Haiku is helping us scale our customers' data extraction tasks to a completely new level."

Customer spotlight: Hebbia

Hebbia is building the AI knowledge worker for leading financial and legal services firms. They use Claude 3 Haiku to help power several complex, multi-step customer workflows.

"We leverage Claude 3 Haiku for generating live suggestions, automating prompt writing, and extracting key metadata from long documents,” shared Divya Mehta, Product Manager at Hebbia. “Claude 3 Haiku's tool use feature has unlocked capabilities and speed for our platform to generate reliable suggestions and prompts in real-time."

Get started

You can get started with tool use today on the Anthropic Messages API, Amazon Bedrock, and Google Cloud's Vertex AI. To learn more, explore our documentation, tool use tutorial, and Anthropic Cookbooks on tool use.

Transform how your organization operates with Claude

Get the developer newsletter

Product updates, how-tos, community spotlights, and more. Delivered monthly to your inbox.

Please provide your email address if you'd like to receive our monthly developer newsletter. You can unsubscribe at any time.

Claude can now use tools | Claude by Anthropic