Claude 3.5 Haiku on AWS Trainium2 and model distillation in Amazon Bedrock

We're bringing faster inference to Claude 3.5 Haiku through AWS Trainium2 optimization and enabling model distillation in Amazon Bedrock to help you achieve frontier-level performance at lower costs.

  • ProductClaude Enterprise
  • DateDecember 3, 2024
  • Reading time5 min
  • Share

As part of our expanded collaboration with AWS, we’ve begun optimizing Claude models to run on AWS Trainium2, their most advanced AI chip.

To preview what’s possible with Trainium2, Claude 3.5 Haiku now supports latency-optimized inference in Amazon Bedrock, making the model significantly faster without compromising accuracy.

We’re also adding support for model distillation in Amazon Bedrock, bringing the intelligence of larger Claude models to our faster and more cost-effective models.

Next-gen models on Trainium2

We are collaborating with AWS to build Project Rainier—an EC2 UltraCluster of Trn2 UltraServers containing hundreds of thousands of Trainium2 chips. This cluster will deliver more than five times the computing power (in exaflops) used to train our current generation of leading AI models.

Trainium2 enables us to offer faster models in Amazon Bedrock, starting with Claude 3.5 Haiku which now supports latency-optimized inference in public preview. By enabling latency optimization, Claude 3.5 Haiku can deliver up to 60% faster inference speed—making it the ideal choice for use cases ranging from code completions to real-time content moderation and chatbots.

This faster version of Claude 3.5 Haiku, powered by Trainium2, is available in the US East (Ohio) Region via cross-region inference and is offered at $1 per million input tokens and $5 per million output tokens.

Amazon Bedrock Model Distillation

We’re also enabling customers to get frontier performance from Claude 3 Haiku—our most cost-effective model from the last generation. With distillation, Claude 3 Haiku can now achieve significant performance gains, reaching Claude 3.5 Sonnet-like accuracy for specific tasks—at the same price and speed of our most cost-effective model.

This technique transfers knowledge from the "teacher" (Claude 3.5 Sonnet) to the "student" (Claude 3 Haiku), enabling customers to run sophisticated tasks like retrieval augmented generation (RAG) and data analysis at a fraction of the cost.

Unlike traditional fine-tuning, which requires developers to manually craft training examples and continuously adjust parameters, Amazon Bedrock Model Distillation automates the entire process by:

  1. Generating synthetic training data from Claude 3.5 Sonnet
  2. Training and evaluating Claude 3 Haiku
  3. Hosting the final distilled model for inference

Amazon Bedrock Model Distillation automatically applies different data synthesis methods—from generating similar prompts to creating new high-quality responses based on your example prompt-response pairs.

Distillation for Claude 3 Haiku in Amazon Bedrock is now available in preview. Learn more in the AWS launch blog and documentation.

Lower prices for Claude 3.5 Haiku

In addition to offering a faster version on Trainium2, customers can continue to access Claude 3.5 Haiku on the Anthropic API, Amazon Bedrock, and Google Cloud’s Vertex AI.

To make this model even more accessible for a wide range of use cases, we’re lowering the price of Claude 3.5 Haiku to $0.80 per million input tokens and $4 per million output tokens across all platforms.

Get started

Starting today, model distillation and the faster Claude 3.5 Haiku are available in preview in Amazon Bedrock. For developers seeking the optimal balance of price, performance, and speed, you now have expanded model options with Claude:

  • Claude 3.5 Haiku with latency optimization, powered by Trainium2, for general use cases
  • Claude 3 Haiku, distilled with frontier performance, for high-volume, repetitive use cases

To get started, visit the Amazon Bedrock console. We can’t wait to see what you build.

Transform how your organization operates with Claude

Get the developer newsletter

Product updates, how-tos, community spotlights, and more. Delivered monthly to your inbox.

Please provide your email address if you'd like to receive our monthly developer newsletter. You can unsubscribe at any time.