Turning conversation into knowledge: how Slack builds human-agent teams

A conversation with Jaime DeLanghe, Chief Product Officer at Slack.

‍

This is the second post in our series on building human-agent teams. The first shared what we've learned building teams with multiplayer AI at Anthropic. In this article, we share best practices from a company that was thinking about human-agent teams long before AI arrived.

Jaime DeLanghe joined Slack in 2017 to work on search and machine learning, with a mission to turn workplace conversation into institutional knowledge. Now the company’s Chief Product Officer, she has believed from the start that to achieve this goal, people need to work in the open, keeping conversations, decisions, and work in progress in channels anyone at the company can read and search. In her recent essay The Work is the Conversation, she makes the same case for agents: The conversation around the work is the context that agents need to be useful and finally help us achieve this decades-old goal of turning scattered knowledge into productivity.

To learn what this looks like in practice at Slack, we talked with Jaime about her best practices for building effective human-agent teams and spreading these new ways of working.

Treat your conversation history like a knowledge base

For years, the promise that workplace conversation—the "exhaust" of people working together—would compound into organizational knowledge never materialized.

"I have so many research papers from the early days at Slack that showed that, actually, no, conversation doesn't turn into knowledge," Jaime says. "You wish it did, but really it's just a lot of stuff that just hangs out there and people still have to repeat themselves."

Making sense of all that exhaust simply wasn't humanly possible. Now it's an agent's job.

How to put this into practice

  • Default to public channels: Agents can only learn from what they can see. Decisions made in DMs or private threads are invisible to them—and stay lost to the organization.
  • Ask agents for the reasoning, not just the record: Instead of searching for what was decided, ask an agent to reconstruct why it was decided, and how the context has shifted since.
  • Widen the surface area: Tools like Slack and Claude are stitching meetings, emails, calendars, and document repositories together—the more of that context you connect, the less your team repeats itself.

Learn when to hand off tasks between agents and humans

The core rhythm of a human-agent team is a cycle of handoffs. Powered by Claude in Slack, agents handle the production work—drafting, summarizing, monitoring, preparing—and pass the results to a person. The person reviews, decides, and redirects, then hands the work back for agents to carry out the next step.

To see all this in practice, look no further than how Jaime starts her week.

"It’s Monday morning, and I’ve just had my daily briefing that an agent has built for me,” Jaime says.

Also waiting for her review is a recap of the previous week's product workshops with flagged escalations, a report on AI developments across the web, briefings for the day's meetings, and a stale bio she'd handed to an agent to rewrite. At the end of each loop, humans review and make decisions based on the agent’s actions.

How to put this into practice:

  • Start the day with agent-built briefings. Recaps, escalations, meeting prep, and web roundups are great tasks for agents to drive, with human review.
  • Anchor the work in a shared channel. Share all work in a shared channel so that humans and agents can triage it together, with humans leading the charge on prioritization.
  • Make lightweight signals actionable. In Jaime's channel, an emoji reaction adds an item to the list and an agent picks up the task.

Delegate clear roles for agents

Working with a fleet of specialized Claude agents can feel disorienting if your mental model is a one-on-one chatbot. Jaime's approach is social rather than technical: "I like to think that agents are kind of like coworkers."

In the same way that human teammates have roles and responsibilities, agents should also have clear goals and focus areas. "If the value of the agent feels mandated rather than very clearly felt and understood by the people using it, it's really hard to remember what the thing is for,” she says.

How to put this into practice:

  • Route routine, transactional tasks to a general agent. Rather than asking people to remember a specialized tool, train an agent to tackle a repetitive task, like filing a help desk ticket or pulling last week's metrics into a status update.
  • Let value be felt, not mandated. If people can't articulate what an agent is for, it may be time to retire it.

Default shared channels to public; go private on purpose

Slack has recommended public-by-default channels since its earliest days: "You're building a shared understanding, a shared context for all of the work that's going to come next,” Jaime says.

She suggests keeping channels public unless there is a specific reason to gate context and knowledge. The more information agents have to pull from and inform their work, the more effective teammates they’ll be.

Open context compounds—new people onboard into history instead of an empty inbox, and no one repeats themselves. Now agents benefit too, and that context and working memory flows back to humans.

How to put this into practice:

  • Keep business-as-usual work in the open. Make non-sensitive projects, announcements, and Q&A channels public so that agent coworkers can gain the knowledge they need to be most useful.
  • Remember your agents read what your team reads. A private channel is a blind spot for every agent that reports on it.
  • Let psychological safety drive the line. Once genuinely sensitive material is walled off, the main reason work retreats into DMs isn't secrecy—it's discomfort with being seen mid-process. People should feel confident doing everyday work in the open, rough drafts and half-formed questions included, trusting their coworkers to meet it in good faith. And that openness compounds: "you gain trust by giving trust."

Spread adoption by showing the art of the possible

The fastest way to learn a new way of working is to watch a teammate do it. Jaime has seen this at Salesforce, where employees share skills, debugging tips, and workflow tricks in a company-wide channel called How I Slackbot, which by her count has thousands of members. In that channel, which is public by default, a trick from a sales process can end up reshaping an engineering process.

Inside Slack, a push to get product managers using Claude "was the most self-organized thing you could possibly imagine." One PM got the developer experience lead to help him get set up, then he wrote up a canvas showing what he did and how he did it. Other PMs copied the format. Teams organized workshops and built their own git repos.

How to put this into practice:

  • Stand up a company-wide show-and-tell channel. Give employees one public place to share skills, debugging tips, and workflow tricks, so a trick from one function can reshape another.
  • Encourage write-ups others can copy. A short "what I did and how" doc turns one person's setup into a team template or skill.

Measure outcomes, not activity

Since her early days at Slack, Jaime has grappled with the question of how to measure productivity. "Do we want people to send more messages?” she says. “Maybe not. Sending messages might not actually mean that they're getting more out of Slack. More messages can mean people can't find what they need, or can't say what they mean the first time."

Now, the question of measuring the value of AI looks quite similar—and with something that complex, simple metrics don’t do the job. Token usage tells you the lights are on, but while that’s important to know, it’s not sufficient.

How to put this into practice:

  • Treat usage metrics as a pulse check, not proof of value. Activity tells you adoption is happening, not that it's working.
  • Be ready to use your own judgment. There's no clean way to prove that how people use these tools leads to better business results. As Jaime puts it, connecting the two still takes "a lot of leaps of faith," and no dashboard or usage stat will prove it for you.

Change how you work, together

Jaime's biggest piece of advice for organizations trying to implement human-agent teams is to reimagine every workflow: "We're going to have to figure out how to change the ways that we're working, not just do more of the same kind of work faster. And that is going to be a team sport."

Her biggest advice for building an effective human-agent team? Start soon, but start small. Bring a group of people into a shared channel with Claude, give them the same set of resources, and let them work. If Slack's experience is any guide, what they build will spread on its own.

Transform how your organization operates with Claude

Get the developer newsletter

Product updates, how-tos, community spotlights, and more. Delivered monthly to your inbox.

Please provide your email address if you'd like to receive our monthly developer newsletter. You can unsubscribe at any time.