Uber's CISO on building an insider threat program for AI

Uber's CISO, Philip Martin, on the importance of monitoring and observability for AI agents, and how Uber's open-source tooling works alongside Enterprise Frontier Safeguards.

  • Category Perspectives
  • Date October 13, 2026
  • Reading time 7 min
  • Share

Uber runs one of the world's largest real-time marketplaces, with over 40 million trips and delivery orders a day. Philip Martin, Uber's Chief Information Security Officer (CISO), leads the team that protects Uber's data and the riders, drivers, and couriers who use the platform in the real world. His team started working with Claude on threat modeling before Claude Code existed, assembling context by hand. Now, with Claude Fable, Claude gathers that context itself from code, design docs, and ticket history.

Martin thinks AI agents need the same kind of insider threat program companies already run for their employees. We spoke with him about that idea, why he thinks so much about accidental misuse, and how Uber's open-source monitoring tools work alongside Enterprise Frontier Safeguards.

How are frontier models changing your security team’s work?

The really big difference between prior models and today’s frontier models is their ability to incorporate additional context over long time horizons, and as a result, generate really specific outputs. When we're doing security reviews or threat modeling for a given service application, we can let the models consume a lot more context about the service, whether that's the code itself, design documents, issues in Jira, or historical context on what the service is supposed to do and what it interacts with.

I see the same thing emerging with teams of agents. I can imagine a world in the not-too-distant future where each service has an agent associated with it that understands that service very well, and those agents can talk to each other, the same way the services might in production, about the threat model: this is my threat model, this is where my data comes from. That team-of-agents effect will take us to the next level of efficacy.

Uber worked with our team Enterprise Frontier Safeguards. Why was this important for Uber?

One thing Anthropic and Uber have in common is a bone-deep focus on safety, albeit in very different contexts. When Uber thinks about safety, we think about rider safety, protecting personal data. Anthropic wants to prevent the misuse of its frontier models, but Uber needs to protect our customer data, our trade secrets, and any other proprietary information. Enterprise Frontier Safeguards allow us to strike this balance: the safeguards are in place, but our data is not accessible to Anthropic without our permission.

It gives us control of our data and control of the risk mitigation and the actions we decide to take after a safeguard is triggered. I think we share a responsibility to make sure these models are used safely and effectively in the world.

When your team walked us through the design, it was clear that you heard our feedback. You put us in the driver's seat. This allows us to protect our data while still being responsible stewards of the capabilities of these models.

How does Enterprise Frontier Safeguards fit with the safety monitoring you already run on AI deployments Uber?

We've done a ton of work since the very beginning on how we deploy AI safely within Uber. We recently open-sourced a product called AI Detection and Response (ADR) (opens in new tab), designed to gather real-time telemetry and take real-time action in the agent harnesses we deploy.

It complements Anthropic's safeguards, because we now have access to enhanced data to detect when an agent is acting outside its bounds and respond in real time. We have our own view of what's going on, plus output from Anthropic's classifier, and we can integrate both into our overall detection environment, much like a traditional cybersecurity one. It's all about assembling context effectively to reach a decision as fast, and with as much certainty, as possible.

I think we'll see Enterprise Frontier Safeguards feed into ADR as a data source. Together with our LLM gateway, which builds a perimeter and controls how AI is used within Uber, those make up our overall AI security architecture.

Where do you think defenders should prioritize their focus next when it comes to securing AI systems?

Number one is real-time detection and intervention: getting as close as we can to the human entering a prompt in a harness, to be able to tell them, "You probably don't want to do that," or "The tool this model is about to call, the place it's about to connect to, is probably not something you want to happen."

Number two is better understanding emerging patterns. We look at trends in model behavior and detect new behaviors we didn't know were possible. That becomes a cycle. We look at the data, in many cases with the assistance of LLMs, discover these behaviors as they appear, and build safeguards against them back into the real-time platform. Then new behaviors emerge, because constraints create new behaviors, and we find those too.

What would you tell other leaders who are hesitant about the monitoring frontier models require?

AI adoption is a business imperative. It's coming whether we want it or not, and it's going to bring real benefits to businesses and people around the world. But there's also real potential for harm, and the stakes rise as models get more capable and take on more complex, autonomous work.

Every company already runs an insider threat program for its people. Nobody argues about that. We accept the sometimes onerous data retention, and we monitor things we'd rather not monitor, because we know humans occasionally act outside the bounds of their role, for any number of reasons.

Frontier models introduce the same risk. These models may be directed to act outside the constraints we expect them to operate within. So we need the equivalent capability for AI. That insider threat program for models is going to be essential to rolling these systems out safely and securely.

Learn more about Enterprise Frontier Safeguards (opens in new tab).

Transform how your organization operates with Claude

Get the developer newsletter

Product updates, how-tos, community spotlights, and more. Delivered monthly to your inbox.

Please provide your email address if you'd like to receive our monthly developer newsletter. You can unsubscribe at any time.