Understanding the business value of Claude Code

We share findings from the IDC study, sponsored by Anthropic, of how four enterprises use Claude Code across the software development life cycle and the value they have realized.

  • Category Insights
  • Product Claude Code
  • Date December 3, 2026
  • Reading time 4 min
  • Share

As software engineering organizations increasingly adopt coding agents like Claude Code to accelerate and modernize the software development life cycle, leaders need to understand where these tools add value and how to measure it.

To better understand the impact of Claude Code for our enterprise customers, we sponsored an IDC Business Value Solution Brief for Claude Code, a new study that examines how four U.S. organizations use Claude Code across the software development life cycle and estimates its impact in developer time savings, software delivery speed, and code modernization.

As part of the process, IDC interviewed engineering leaders at companies across financial services, manufacturing, healthcare, and professional services about how they use Claude Code, where in the SDLC they're seeing the most value, and how Claude Code is impacting the future of their teams' work. The interviews took place in Q1 and early Q2 of 2026, when most of the organizations were only months into broad production use.

IDC found these enterprises were under sustained pressure to ship software faster, modernize aging systems, and do more with the engineers they have. Each redirected the freed capacity into work such as backlog, technical debt, modernization, and experimentation.

According to an IDC study, software engineering teams using Claude Code reported an average time saving of 46.7% across the four organizations, the equivalent of 18.7 hours of capacity per developer in a 40-hour week. The study reports the savings as spread across the software development life cycle, with time freed on tasks such as repetitive coding, design, debugging, and testing. The study also estimates that time is worth $49.6 million in developer staff-time value per organization per year, based on an average of 1,063 developers per organization.

In this study, IDC shares:

  • How developers redirect their time with Claude Code, with less spent on boilerplate and repetitive coding
  • What changed in the software delivery process, including faster feature development and an increase in releases per application per year
  • How onboarding to legacy or unfamiliar code became faster, with fewer escalations
  • Where DevOps, platform, and site reliability engineering teams found the most time savings
  • Why long-deferred migrations were now in reach, with code modernization and migration initiatives happening over 50 percent faster on average
  • Where human judgment still matters most, including product direction, prioritization, and compliance

The organizations in the IDC study gave Claude Code more of the routine SDLC work and kept product direction, prioritization, compliance decisions, and other critical work with their employees. This study was written for technology, engineering, and finance leaders deciding where agentic coding fits in their organization and what to measure as they adopt it.

Fill out the form below to get the full report, or check out the report snapshot (opens in new tab).

By submitting, you acknowledge the Anthropic Privacy Policy(opens in new tab).

We hope you find this study useful as a reference point for your own evaluations, and test these assumptions against your own numbers via the Claude Code analytics dashboard and its Value tab (opens in new tab), contribution metrics (opens in new tab) (in beta), and, for eligible Claude Enterprise customers, smart reports (opens in new tab).

Get started with Claude Code for Enterprise (opens in new tab) today.

Transform how your organization operates with Claude

Get the developer newsletter

Product updates, how-tos, community spotlights, and more. Delivered monthly to your inbox.

Please provide your email address if you'd like to receive our monthly developer newsletter. By submitting, you acknowledge the Anthropic Privacy Policy(opens in new tab) and can unsubscribe at any time.