Claude Cowork and chat come together for Enterprise

  • Product Claude Enterprise
  • Date October 23, 2026
  • Reading time 2 min
  • Share

Editor's note: Mentions of Max in this post from before October 30, 2026 include what are now the Max and Ultra plans.

Chat and Cowork first came together for Pro and Max plans in September. The same unified Claude experience is now generally available for Claude Enterprise plans.

Chat and Cowork are now one Claude on web, desktop, and mobile, so your team can ask a quick question or hand over a full project in the same conversation. Agentic work runs in a cloud environment that Anthropic manages, and Claude Enterprise admins control access by role and manage usage with a new Efficient mode.

One Claude for every task

Team members no longer choose between chat and Cowork before they start work with Claude. Conversations begin as a chat, and a simple question still gets a quick answer. When a task needs to run code or work with files, Claude continues in the cloud and returns the finished document, analysis, or deck. Because the work runs in the cloud, it keeps going after someone closes their laptop, and they can pick it up on the web, desktop, or mobile. Chats, projects, connectors, skills, and plugins carry over to the new unified experience.

Organizations are already seeing value from the unified Claude experience across their teams:

Maintaining security

If your organization has already approved Claude chat, this builds on the enterprise controls you already use, including single sign-on (SSO) and the Compliance API. Anthropic still encrypts data in transit and at rest and doesn’t use it for model training by default.

Claude does agentic work in cloud sessions, each running in its own isolated virtual machine with network egress off by default for Claude Enterprise and connector credentials kept outside the sandbox. Because that work runs in one environment that Anthropic manages, your security team gets central visibility and controls over it. The security best practices guide on the Anthropic Trust Center covers the full architecture.

Managing cost

Claude Enterprise pricing stays usage-based. The newest Claude models are more efficient than their predecessors: billed through usage, Claude Opus 5.5 costs 40% less to run than Claude Opus 5 on typical workloads, and Claude Sonnet 5.5 costs up to 30% less than Claude Sonnet 5 for most work.

Depending on the task, agentic work can use more tokens than a quick chat. Claude Enterprise admins have four controls for managing this usage. Efficient mode is a new setting that keeps the unified Claude experience on Sonnet and Haiku models. Model entitlements set which models each role can use. Spend limits apply at the organization, group, and member level, and pooled group budgets give a group one shared monthly amount to draw from.

Getting started

The unified Claude experience is generally available today for Claude Enterprise plans. Admins can manage the rollout in Organization settings. Organizations that use zero data retention for Claude Code stay on their current configuration.

Update, December 15, 2026: The unified Claude experience is now available for Claude Enterprise organizations that use customer-managed encryption keys (CMEK) or a HIPAA-ready configuration. With CMEK, an Owner can turn it on today. See what CMEK covers. With a HIPAA-ready configuration, the Primary Owner first applies the unified HIPAA configuration, and then an Owner can turn it on. See what's covered for HIPAA.

See the admin setup guide for details. If you're an existing Claude Enterprise customer, you'll receive an email about the rollout for your organization.

Transform how your organization operates with Claude

Get the developer newsletter

Product updates, how-tos, community spotlights, and more. Delivered monthly to your inbox.

Please provide your email address if you'd like to receive our monthly developer newsletter. By submitting, you acknowledge the Anthropic Privacy Policy(opens in new tab) and can unsubscribe at any time.