Get to production faster with the upgraded Anthropic Console

We've redesigned the Anthropic Console to serve as one place to build, test, and iterate on your AI deployment with Claude and your teammates.

Developers can now share prompts to collaborate with teammates directly in the Anthropic Console. We've also added support for our latest model, Claude 3.7 Sonnet, and the ability to control the extended thinking budget.

Build reliable AI applications

Prompt quality plays a significant role in how successful a model's responses are for a given task. The Anthropic Console already streamlines AI development with tools to write, evaluate, and optimize prompts more efficiently.

Write prompts: Use the Workbench to structure your prompts effectively, incorporate examples, and integrate external tools, in an interactive environment for testing API calls.

A screenshot of the Workbench with an

Automatically generate prompts: Describe what you want to achieve, and Claude will use prompt engineering techniques such as chain-of-thought reasoning to create an effective, precise, and reliable prompt.

A screenshot of the prompt generator with the text

Evaluate model responses: Evaluate your prompts against real-world scenarios with automatic test case generation and side-by-side output comparison. Easily run test suites, grade response quality, and make data-driven decisions about which prompts to deploy.

A screenshot of two prompts being evaluated in a side-by-side comparison.

Improve prompts: Automatically refine prompts using advanced prompt engineering techniques. This is ideal for adapting prompts that were originally written for other AI models, as well as for optimizing hand-written prompts.

After finalizing your prompt, you can click “Get Code” for a production-ready API call you can immediately deploy.

Collaborate with shareable prompts

Developers, domain experts, product managers, and QA specialists often need to collaborate on prompts to achieve optimal results. Previously, teams resorted to copying and pasting prompts between documents or chat applications, leading to version control issues and knowledge silos.

A screenshot of a prompt that has been shared.

Shareable prompts in the Anthropic Console now provide a centralized way to develop, refine, and standardize prompts across your organization. Team members can access and collaborate on a shared library of prompts, making it easier to establish best practices and ensure consistent quality across all your Claude-powered applications.

Optimize prompts for extended thinking

Claude 3.7 Sonnet, our latest and most intelligent model to date, can produce near-instant responses or extended, step-by-step thinking that is made visible to the user.

A screenshot with

While prompting generally works the same with extended thinking enabled, we've made it easy to optimize prompts to make the most of this new capability. Simply specify the prompt will be used with extended thinking on, and Claude will generate the best responses possible. You can also use the Anthropic Console to control the budget for thinking by setting a max number of thinking tokens.

Get started

The upgraded Anthropic Console is now available to all users. Log in to get started or explore our documentation to learn more.

Transform how your organization operates with Claude

Get the developer newsletter

Product updates, how-tos, community spotlights, and more. Delivered monthly to your inbox.

Please provide your email address if you'd like to receive our monthly developer newsletter. You can unsubscribe at any time.