Using Claude Code: session management and 1M context

How you manage sessions, context, and compaction in Claude Code shapes your results more than you might expect. Here's a practical guide to making the right call at every turn.

  • ProductClaude Code
  • DateApril 15, 2026
  • Reading time8 min
  • Share

We released /usage, a new slash command to help you understand your usage with Claude Code. This feature was informed by a number of conversations with customers.

What came up again and again in these calls is that there is a lot of variance in how users manage their sessions, especially with our new update to 1 million context in Claude Code.

Do you only use one session or two sessions that you keep open in a terminal? Do you start a new session with every prompt? When do you use compact, rewind or subagents? What causes a bad compact or bad session?

There’s a surprising amount of detail here that can really shape your experience with Claude Code and almost all of it comes from managing your context window.

A quick primer on context, compaction and context rot

The context window is everything the model can "see" at once when generating its next response. It includes your system prompt, the conversation so far, every tool call and its output, and every file that's been read. Claude Code has a context window of one million tokens.

Unfortunately, using context has a slight impact on performance, which is often called context rot. Context rot is the observation that model performance degrades as context grows because attention gets spread across more tokens, and older, irrelevant content starts to distract from the current task.

Context windows are a hard cutoff, so when you’re nearing the end of the context window, the task you’ve been working on is automatically summarized into a smaller description and the model continues the work in a new context window. We call this compaction. You can also trigger compaction yourself.

Every turn as a branching point

Say you've just asked Claude to do something and it's finished—you’ve now got some information in context (tool calls, tool outputs, your instructions) and you have a surprising number of options for what to do next:

  • Continue — send another message in the same session
  • /rewind (esc esc) — jump back to a previous message and try again from there
  • /clear — start a new session, usually with a brief you've distilled from what you just learned
  • Compact — summarize the session so far and keep going on top of the summary
  • Subagents — delegate the next chunk of work to an agent with its own clean context, and only pull its result back in

While the most natural course is just to continue, the other four options exist to help manage your context.

When to start a new session

When do you keep a long running session vs starting a new one? Our general rule of thumb is when you start a new task, you should also start a new session.

While 1M context windows mean that you can now do longer tasks more reliably, for example building a full-stack app from scratch, context rot may occur.

Sometimes you may do related tasks where some of the context is still necessary, but not always. For example, writing the documentation for a feature you just implemented. While you could start a new session, Claude would have to reread the files that you just implemented, which would be slower and more expensive.

Rewinding instead of correcting

In Claude Code, double-tapping Esc (or running /rewind) lets you jump back to any previous message and re-prompt from there. The messages after that point are dropped from the context.

Rewind is often the better approach to correction. For example, Claude reads five files, tries an approach, and it doesn't work. Your instinct may be to type "that didn't work, try X instead." But the better move may be to rewind to just after the file reads, and re-prompt with what you learned. "Don't use approach A, the foo module doesn't expose that—go straight to B."

You can also use “summarize from here” or the /rewind slash command to have Claude summarize its learnings and create a handoff message, kind of like a message to the previous iteration of Claude from its future self that tried something and it didn’t work.

Compacting vs. launching a fresh session

Once a session gets long, you have two ways to shed extraneous context: /compact or /clear (and start fresh). They feel similar but behave very differently.

Compact asks the model to summarize the conversation so far, then replaces the history with that summary. It's lossy, but you didn't have to write anything yourself and Claude might be more thorough in including important learnings or files. You can also steer it by passing instructions (/compact focus on the auth refactor, drop the test debugging).

With /clear you write down what matters ("we're refactoring the auth middleware, the constraint is X, the files that matter are A and B, we've ruled out approach Y") and start clean. It's more work, but the resulting context is what you decided was relevant.

What causes a bad autocompact?

If you run a lot of long-running sessions, you might have noticed times in which compacting might be particularly bad. In this case we’ve often found that bad compacts can happen when the model can’t predict the direction your work is going.

In the example above, autocompact fires after a long debugging session and summarizes the investigation and your next message is "now fix that other warning we saw in bar.ts."

But because the session was focused on debugging, the other warning might have been dropped from the summary.

This is particularly difficult, because due to context rot, the model is at its least intelligent point when compacting. With one million context, you have more time to /compact proactively with a description of what you want to do.

Subagents and fresh context windows

Subagents tend to work well when you know in advance that a chunk of work will produce a lot of intermediate output you won't need again.

When Claude spawns a subagent via the Agent tool, that subagent gets its own fresh context window. It can do as much work as it needs to, and then synthesize its results so only the final report comes back to the parent.

The mental test we use at Anthropic: will I need this tool output again, or just the conclusion?

While Claude Code will automatically call subagents, you may want to tell it to explicitly do this. For example, you may want to tell it to:

  • “Spin up a subagent to verify the result of this work based on the following spec file”
  • “Spin off a subagent to read through this other codebase and summarize how it implemented the auth flow, then implement it yourself in the same way”
  • “Spin off a subagent to write the docs on this feature based on my git changes”

Putting it together

To help you choose which context management feature to use, we put together this helpful table that outlines common situations, what tool to reach for, and why.

SituationConsider reaching forWhy
Same task, context is still relevantContinueEverything in the window is still load-bearing; don't pay to rebuild it.
Claude went down a wrong pathRewind (double-Esc)Keep the useful file reads, drop the failed attempt, re-prompt with what you learned.
Mid-task but the session is bloated with stale debugging/exploration/compact <hint>Low effort; Claude decides what mattered. Steer it with instructions if needed.
Starting a genuinely new task/clearZero rot; you control exactly what carries forward.
Next step will generate lots of output you'll only need the conclusion from (codebase search, verification, doc writing)SubagentIntermediate tool noise stays in the child's context; only the result comes back.

We look forward to seeing what you build.

‍

Get started with Claude Code today.

About the author: Thariq Shihipar is a member of technical staff at Anthropic, working on Claude Code.

‍

Transform how your organization operates with Claude

Get the developer newsletter

Product updates, how-tos, community spotlights, and more. Delivered monthly to your inbox.

Please provide your email address if you'd like to receive our monthly developer newsletter. You can unsubscribe at any time.

Using Claude Code: session management and 1M context | Claude by Anthropic