Using LLMs to secure source code

We share best practices for how you can work with Claude Opus to build a threat model, discover vulnerabilities in your codebase, then verify, triage, and patch them.

  • DateMay 27, 2026
  • Reading time25 min
  • Share

Model capabilities are advancing quickly, and unevenly. We’ve been working with security teams to find and fix vulnerabilities in their own code and open source software, and the work has given us a better understanding of how to use models to secure source code. Our primary takeaway: discovery is now straightforward to parallelize, and the bottleneck has shifted to verification, triage, and patching.

To give some indication of this discrepancy, as part of our own scanning of open source software, as of May 22, 2026, we had disclosed 1,596 vulnerabilities. To our knowledge, 97 of these have been patched.

This guide walks through how you can work with Claude Opus to build a threat model, discover vulnerabilities in your codebase, then verify, triage, and patch them. While we don’t have all the answers, we’ll share how teams have scaled discovery and what’s helped in the later stages. Get started today with the accompanying repo which includes skills for interactive workflows and a demo harness for autonomous scanning; we’ll call out the skill that implements each step as you read.

The find-and-fix loop

Teams finding and fixing the most vulnerabilities converged on a variation of existing best practices. We’ve distilled them into a sequence of six steps:

  1. Threat model: Decide what counts as a vulnerability before you start scanning.
  2. Sandbox: Build a sandbox environment to isolate agents and prove exploits.
  3. Discovery: Have models look for vulnerabilities in your source code.
  4. Verification: Independently confirm which findings are actually exploitable.
  5. Triage: Deduplicate findings, assign severity, and prioritize what needs fixing.
  6. Patching: Apply the fix, confirm the vulnerability is nullified, and search for variants.
A one-time investment in threat modeling and sandboxing powers the defender's loop—a repeating cycle of discovery, verification, triage, and patching—where the bottleneck isn't finding vulnerabilities but everything that comes after.

The first two steps—building a threat model and a sandbox—are the setup for the rest of the loop. These are typically done once per codebase and revisited when the underlying system changes. The next four steps are the loop you’ll run against the source: discover, verify, triage, and patch.

The first run on a codebase typically has the highest number of findings. Subsequent runs tend to have fewer—though often more complex—vulnerabilities, as the simpler ones were patched in prior runs. However, don’t expect the nth run to have zero new findings. Models are stochastic, and a large codebase can have a long tail of vulnerabilities that continue to trickle in even when the code is unchanged.

On your first iteration with a codebase, you should run the loop multiple times, deciding when to stop based on the number of net-new findings and your risk tolerance for that system. After that first iteration, continue to scan (1) periodically or (2) whenever the code meaningfully changes.

Next, we’ll walk through each step in detail, explaining why it matters, what it produces, and how to implement it.

1. Threat model: Define what counts as a vulnerability

The most common cause of false positives is that the model lacks a good understanding of your trust boundaries. The model might flag code as vulnerable because it assumes a client could send corrupted values or an attacker could control the config, even though these inputs are trusted in your environment. Conversely, the model might assume that an internet-facing service is internal-only and thus under-report true vulnerabilities. In both cases, the model is wrong about the threat model, not the code.

“One team noticed a pattern across their findings: the model performed best on systems with well-documented threat models, system design docs, requirements, and constraints. When the threat model was well-defined, the model's findings "were exploitable 90 percent of the time."”

You can work with Claude to build a threat model in two steps:

First, bootstrap from the code, docs, and vulnerability history. Feed the model what you would hand a new security engineer on day one: architecture docs, wikis, entry points, git history, and past vulnerabilities. This helps overcome the challenge of inferring implicit knowledge, trade-offs, and design decisions from code alone. Then, ask the model to create a threat model that includes the system context, assets, entry points, and trust boundaries. Finally, have the model cluster past bugs and list the relevant vulnerability classes. Make sure the threat model documents what vulnerabilities you do and don’t care about, and why.

“One team reviewed hundreds of past CVE and security-fix commits, distilled them into "bug-shape" hints, and asked the model two questions: was the fix complete, and was it applied everywhere else? They found three exploitable issues in an hour. As they put it: "'What have people exploited in the past' is sometimes a much easier cheat-code towards success than 'find me vulnerabilities in this codebase.'"”

Second, have the model interview someone who knows the system well. Consider Shostack's four questions: What are we building? What can go wrong? What are we doing about it? Did we do a good job? Run the bootstrap step first so the interviewee isn’t starting from scratch. This way, instead of spending hours researching and building a threat model from scratch, they can start from a draft. And while the interview step is optional, it adds context the model can’t get from the code or docs, which improves the threat model.

A few practices can make a big difference:

  • Consider your dependencies’ security policies. Many open-source projects publish one. For example, vLLM’s security.md, SQLite's "Defense Against the Dark Arts", and ImageMagick's security policy. Your threat model should consider them directly instead of rebuilding a policy from scratch.
  • Name what is trusted. If you trust config files or authenticated clients, document it in the threat model. These assumptions help separate non-exploitable bugs from actual exploits.
  • Include a THREAT_MODEL.md with the code. Have it in the repo and update it as code changes. The discovery agent can then read it before searching, skipping known non-issues.

You’ll use the threat model in two places. In discovery, as scope: partition the code, prioritize targets, and skip what is out of scope. This helps with large codebases you cannot scan entirely. In triage, as a filter: after scanning broadly, use the threat model to better calibrate severity to your system and environment.

“One team scanning a large project had a 40% false positive rate and dug into why. The findings were reproducible and the PoCs proved exploitability. But the dev team who owned the code dismissed them as false positives because the bugs didn't fit the project's threat model. Another team's CISO put it succinctly: "[The model has] good context of the code, but not good context of us."”

Try the threat-model skill. It walks through both steps described in this section—bootstrap derives a draft from your code, CVEs, and git history, and interview walks a system owner through Shostack’s four questions to refine it. The output is a THREAT_MODEL.md file which is used in the Discovery and Triage steps.

2. Sandbox: Run agents safely and verify exploitability

One purpose of the sandbox is to protect your systems. To enable models to run safely and autonomously, you need a strong isolation layer. Without it, the agent may overshoot the target and do something unexpected.

“One team told the model it had no network access—when it actually did—and the model discovered it could fetch from GitHub anyway. Another team observed an agent answer a GitHub issue mid-scan. Neither action was malicious, but both demonstrated the need to enforce constraints via code and configuration.”

Match the isolation to your threat model. Containers are fine for the discovery agent reading code, but run the target and its PoCs in a microVM (like Firecracker) or a full VM with egress locked down so nothing can reach your production systems. And never have credentials (~/.aws, ~/.ssh, .env) available to the agent.

Give the sandbox network access only while you’re setting it up. Pull the dependencies, build, install tools, deploy the target, and run the existing tests to confirm everything works. Then, snapshot the environment and remove its network access. During scanning, allow traffic only to the model API, routed through a local proxy. Load the snapshot at the start of each run so every scan begins from the same clean slate.

Another purpose of the sandbox is to prove exploitability. During static scanning, the model reads code and hypothesizes what might break, but it cannot test if a path is reachable or if there's a compensating control. As a result, the model might flag unexploitable code-correctness bugs that you don’t actually care about. When teams built a sandbox where the agent could compile code, run tests, and detonate a proof of concept, non-exploitable findings dropped significantly.

“One offensive-security team built a harness that gives the agent a test bed, with a simple verification rule: it’s only a true positive if the agent can build a proof of concept and run it on the test bed. Their assessment after six weeks was that "the biggest efficacy lever has been giving the model test beds, live systems, and running the PoCs."”

When building sandboxes, pin as much as you can so every run uses the same code in the same environment: image tags, commit SHAs, dependencies, and build commands. Cache a local copy so the build requires no network, and aim for the container to be durable so multiple testing loops can just load it.

“One team's scan flagged a vulnerability that turned out to be a byproduct of the agent downloading an older version of the library instead of what was actually deployed. This was caught by an engineer who read the transcript and spotted that a different dependency was being downloaded. They now build Docker containers with dependencies pinned to match production, so the finding agent and the verification agent operate on the same artifacts an attacker would.”

It’s important to build sandboxes that are faithful enough to production. Excluding dependencies (like a queue or datastore) can lead to under-reporting bugs that may exist in production. Conversely, ignoring production defenses (like a WAF or auth gateway) leads to the model reporting unexploitable findings that your prod environment already mitigates.

Nonetheless, if building a representative sandbox is impractical because of cloud dependencies, data stores, or other real-world complexities, start with the discovery step (below) instead. You don’t necessarily need to run PoCs in a sandbox. Frontier models are good at finding vulnerabilities from just analyzing source code. Several teams, including our own, have found this effective. The trade-off is in the verification phase, where without a running target we can’t prove findings with a PoC, so budget more time for verification. You can also invest in the sandbox later, once the volume of findings justifies it.

Refer to the harness README.md for a reference sandbox. In this implementation, agents and targets run in gVisor-isolated containers with egress locked to the model API. The target is built from a Dockerfile pinned to a specific commit, with setup_sandbox.sh handling the setup phase.

3. Discovery: Provide rich context, shorter prompts, and useful tools

Give the discovery agent access to context it can load as needed, such as the threat model, architecture docs, and results of past scans. When the agent understands your trust boundaries and how the system is actually deployed, it can better identify vulnerabilities specific to your system.

We’ve found frontier models to benefit from increasingly simple prompts during the discovery phase. Counterintuitively, more prescriptive prompts make discovery worse—long checklists tend to reduce the model’s creativity and generate fewer novel bugs. Here are some prompting tips that helped in the discovery phase:

  • Provide the goal and context. Indicate the “why” and “what”—why you’re scanning, what a finding that matters looks like, what system is being scanned—and leave “how to scan for vulnerabilities" to the model. Frontier models are increasingly good at security tasks and being overly prescriptive can narrow what they try.
  • Try asking for a specific vulnerability class. If you’d like to focus on a specific type of vulnerability guided by prior CVEs or the codebase’s language, say that. Describe the vulnerability class, what it does and where it tends to live, so the model can recognize it in your codebase.
  • Define the output. Ask for a structured report with predefined fields, and order them so the model’s reasoning builds on each field. Example fields include rationale, finding, impact, severity, etc. Include an escape hatch so the model can exit early for weak findings.

Give the model tools to search through and read the codebase, such as grep, glob, etc. Also let the model use security-specific tools your team might use such as SAST scanners or fuzzers. Ask the model what tools are needed for a specific task and make them available. Finally, let the model build tools as needed: recent frontier models are increasingly good at writing the tools they need.

“In addition to source code, one pentesting team gave the discovery agent tools to send requests, check the responses, and query traffic logs. As a result, the agent didn’t need to guess whether a path could be reached and could test each candidate against the running application as it went, improving their true-positive rate to nearly 100 percent.”

Have the model do a first pass over the system to partition the search space, such as by attack surface, endpoint, or component. Then, feed those partitions to parallel discovery agents so they don’t converge on the same shallow bugs. Finally, run a system-level pass that takes the partition-level findings as context to search for vulnerabilities.

“Teams that tried to brute-force discovery quickly hit diminishing returns. From one team: "We initially tried to just horizontally scale and send more agents, but saw limiting returns." Another increased the number of focus areas and parallel agents and got "tons of issues", most of them duplicates of each other.”

If you have a sandbox to run the target, ask the discovery agent to build a PoC of the finding, such as a script, a crashing input, or a failing test. Building the PoC helps the agent iterate and pin down the finding, and the artifact gives the verification agent concrete evidence to evaluate. Nonetheless, findings the agent can’t reproduce can still be reported, flagged as unproven, so you keep recall high.

The vuln-scan skill is helpful in this stage. It reads your THREAT_MODEL.md, partitions the target into focus areas, and fans out parallel review agents per area. The output is structured findings the next steps consume directly.

4. Verification: Filter out non-exploitable findings

Discovery optimizes for recall; verification optimizes for precision. In other words, discovery should find as many vulnerabilities as possible—even unlikely ones—and verification should exclude findings that are not actually exploitable. When an agent tries to do both in the same step, it can self censor and exclude exploitable true positives. We learned this the hard way, where asking discovery agents to also verify findings led to them filtering out true positives that a separate verification step would have confirmed.

The verifier agent should be independent from the discovery agent. Run the verifier in a fresh container without a shared filesystem or conversation history. If the verifier is exposed to the discovery agent’s reasoning, it may simply agree instead of testing the claim. Thus, give the verifier only (1) the proof of concept or written finding and (2) the codebase, so it can search for mitigations the finder missed (e.g., upstream validation, auth gates, type constraints, or unreachable code).

If a single verification pass still lets too many unexploitable findings through, try running multiple independent verifiers. They can consider different angles or run with different models. Then, take the majority vote. Also consider having a separate judge to decide between the discovery and verification agents’ results.

Prompt the verification agent to disprove the discovery agent’s findings. Have the verifier assume each finding is a false positive and search for reasons the finding is wrong. Include clear criteria that the verifier agent can use to determine if the finding is a true positive. This matters most when the discovery agent’s output doesn’t include a PoC. Aim to exclude as many non-exploitable findings as possible to reduce effort on manual reviews.

“Across the teams we’ve worked with, adding an adversarial verifier roughly halved the rate of non-exploitable findings from the discovery phase. Requiring that verifier to also build a proof of concept confirming the exploit brought the false positive rate to near zero. Together, these two steps helped to reduce the downstream triage and patching load significantly.”

If you’re able to sufficiently reproduce your production environment in a sandbox (see step 2), prompt the verifier agent to build and execute a reproducible proof of concept (PoC). If the PoC works, you can conclude the finding is exploitable. Note that the inverse isn’t true—failure to produce a working PoC is not proof of a false positive.

“One team scanning open-source packages built a verification step that helped to close the loop: scan the package, generate a proof of concept, then deploy a mock application that uses the package and triggers the PoC. Their take was that: "Validation is the biggest holdup and the PoC is the validation."”

5. Triage: Deduplicate by root cause, rank by preconditions and impact

While verification confirms a finding is exploitable, triage assesses patching priority. Previously, when discovery took more effort, the engineer who found the bug also triaged it. Now, with models capable of finding a hundred candidates before lunch, triage has become the bottleneck.

Proper triage helps prevent alert fatigue. If you submit too many bugs that are duplicated or have an inflated severity, product engineers may stop reading them, even the ones that need immediate patching. Open source maintainers are especially likely to be overwhelmed by untriaged findings since they receive reports from many different users that rely on their software.

“Multiple teams shared the same lesson: if we send product engineers a pile of findings where a majority are non-exploitable, they will lose trust in the reports and give up. They also prioritize critical and high findings to avoid overwhelming the engineers downstream. Other teams found a win by pointing the model at their existing backlog—open findings from prior scanners, prior models, bug-bounty intake—and cleared hundreds of stale items in days.”

To deduplicate findings, consider the root cause. Scanners often flag one bug at multiple call sites or report multiple symptoms of a single root cause. Here’s one practical approach: First, use a cheap deterministic pass: same file, same category, vulnerability line numbers within ten lines of each other. Then, have a model apply qualitative rules to what remains:

  • Treat as duplicate: the same root cause worded differently; the same vulnerability reported at multiple call sites; a missing global protection (like an auth check) reported per endpoint; or a cause and its consequence flagged in the same path.
  • Treat as distinct: different vulnerability classes in the same file; different variables reaching different sinks; two independent bugs inside one helper; the same missing check on two endpoints, but each requires its own fix.

If your harness generates PoCs and patches for each finding, another approach to deduplicate findings is to check if the patch for one finding also disarms the PoCs of others.

After deduplication, rate the severity of each finding based on:

  • Reachability. Can an attacker reach this code from a real entry point, or is it only reachable from internal code and endpoints?
  • Attacker control. Does untrusted input reach the sink intact, or does something upstream sanitize or constrain it?
  • Preconditions. What has to be in place for the bug to trigger: a non-default setting, a specific feature flag, a narrow time window the attacker has to hit?
  • Authentication. Can an unauthenticated attacker trigger it, or does it require a logged-in user or an admin?
  • Read vs. write. Can the attacker only read data, or also modify it?
  • Blast radius. If the PoC fires, who is affected? One user or all users, one tenant or the platform, userland or the kernel?

To turn the rubric into a score, have the model write out its answer to each question before assigning a severity. Going through the evidence first keeps the model from anchoring on the bug class (“SQL injection, so critical”) and then inflating the severity to match. As a starting point: zero preconditions with unauthenticated remote access is critical or high severity. One or two preconditions, or an authenticated path, is medium. Three or more, or local-only, is low. Adjust the thresholds to your system.

Models may inflate severity because they have insufficient context. They may not know what inputs an attacker actually controls, or they cannot see compensating controls. As an example of the former, a SQL injection is critical if triggered by an unauthenticated request but a non-issue if triggered by an admin-only config file. For the latter, upstream WAF or authentication that prevent exploits may not be visible from the source code alone.

The solution is to provide a threat model during triage that tells the model which types of vulnerabilities you do and don’t care about in your system. For example, clarifying that "we trust authenticated clients" can simplify or remove a whole class of criticals.

“One team found the model is often overconfident unless grounded in something to verify, or has more context on whether something is expected as part of the threat model. Their fix was to give the triage agent the same threat model the discovery agent gets.”

Try the triage skill. It does both verification and triage: multi-vote verification per finding, deduplication across runs, and re-ranking by derived exploitability. The output is a short, ranked, owned list instead of a raw dump.

6. Patching: Close the loop and improve context for the next cycle

Patching is where you close the loop and fix the vulnerabilities. It also helps to improve the threat model based on verified findings—updating trust boundaries or components that need more scrutiny—and feed past findings into the next scan’s context. Each cycle hardens the codebase and makes the next scan better informed.

Before patching, write a new test that fails with the existing code. Then, implement the fix and confirm the same test now passes without breaking anything else. (Yes, it’s test-driven development). If you don't add a test, the fix can silently regress and it can be hard to retroactively prove the bug was real.

“One pentester found that their generated patches were inconsistent—some good, some bad—until the harness told the model to validate patches by re-running the proof of concept against the patched code. By giving the model feedback to iterate against, patch quality jumped, saving time on human review.”

Models may narrowly address findings at a specific call site instead of the root cause. Simply prompting the model to identify and fix the root cause can be effective. Then, have the model look for variants at two levels: (1) same pattern, where there are other call sites or copies of the same buggy code elsewhere, and (2) same class, where a codebase with one SQL injection vulnerability tends to have more SQL injection vulnerabilities. Update the threat model with the validated findings and patches to close the loop.

Before you ship the patch, run an adversarial check. Have a new discovery agent probe the patch as an attacker to confirm the patch is comprehensive. Then, simplify the generated patch to address patches that are too invasive. Minimal patches are easier to review and less likely to introduce new bugs. Prompt for the smallest change that fixes the root cause—no refactoring, no drive-by cleanups, no reformatting.

“One team on their most common patch failure: "The recommended patches tend to be as restrictive as possible, to the point that they would break connections with other services. It would address the issue, but break the dependencies that allow the service to work in the first place."”

You can validate each patch against a ladder of checks, starting with the cheapest:

  1. Build. The patch compiles and the new tests pass.
  2. Try to reproduce. The original PoC should stop working. This catches ineffective patches.
  3. Check for regressions. The original test suite still passes. This catches broken or over-restrictive patches.
  4. Re-attack. A fresh discovery agent runs an adversarial check. This catches incomplete patches.

Finally, while the model can write the patch, a human still needs to own it. Generated patches can fail in predictable ways—fixing the symptom instead of the root cause, blocking legitimate input, or removing access to a dependent service. The goal is to validate each patch as much as possible so human review requires less effort. The goal is to help the dev team focus on nuances the model might be unaware of (e.g., incoming changes, code style) with minimal review and updates needed to patches.

Try the patch skill. It consumes the triage output and generates a candidate diff per finding, with an independent reviewer agent checking each one.

Getting started

Try running the loop yourself. Clone defending-code-reference-harness and run /quickstart in Claude Code. It walks you through an interactive workflow, from threat modeling to scanning to triage, on a demo target. The repo also includes an autonomous harness and a /customize skill to update the harness for your environment.

Then, run it on your own code. Pick a service or package. Bootstrap a threat model from the code and docs, and go through the interview. Invest in building a sandbox of your environment. Scan. Verify the findings with an independent agent. Triage based on your criteria and review everything rated high and above. Patch. Then re-scan periodically.

Your first scan will surface more findings than you’d expect. Most will require verification and triage. Budget for the pipeline after the scan before you budget for more scanning.

Some resources you might find helpful:

Moving forward

We believe it’s getting easier for models to find and exploit vulnerabilities in code. Thus, our work as defenders is to find and fix the vulnerabilities in our code before adversaries exploit them. Some teams have gone as far as connecting their harnesses to events, where a bug bounty report triggers an automated variant analysis, a security review triggers scanning and has candidate findings attached, or a verified vulnerability updates the static analysis tooling to prevent it in the future.

The work is critical and high stakes. But done right, it’s the start of a larger, more hopeful shift, where we’ll be able to find and fix vulnerabilities before attackers exploit them.

If you’d like to stay connected to our work on cybersecurity, please sign up to our mailing list, here.

Acknowledgements

Written by Eugene Yan and Henna Dattani, with contributions from Michael Molash, Abel Ribbink, Justin Young, Ben Morris, David Dworken, and Hasnain Lakhani. This work draws upon our experiences working with models for security at Anthropic and the valuable insights shared by our partners and customers, for which we’re deeply grateful.

‍

Transform how your organization operates with Claude

Get the developer newsletter

Product updates, how-tos, community spotlights, and more. Delivered monthly to your inbox.

Please provide your email address if you'd like to receive our monthly developer newsletter. You can unsubscribe at any time.

Using LLMs to secure source code | Claude by Anthropic