Claude can now search the web

Claude can now search the web to deliver up-to-date, cited information in conversational responses across all plans.

  • ProductClaude Platform
  • DateMarch 20, 2025
  • Reading time3 min
  • Share

Update:Ā Web search is now available globally on all Claude plans. (May 27, 2025)

You can now use Claude to search the internet to provide more up-to-date and relevant responses. With web search, Claude has access to the latest events and information, boosting its accuracy on tasks that benefit from the most recent data.

ā€

When Claude incorporates information from the web into its responses, it provides direct citations so you can easily fact check sources. Instead of finding search results yourself, Claude processes and delivers relevant sources in a conversational format. This enhancement expands Claude's extensive knowledge base with real-time insights, providing answers based on more current information.

Popular ways to use Claude with web search:

  • Sales teams can transform account planning and drive higher win rates through informed conversations with prospects by analyzing industry trends to learn key initiatives and pain points.
  • Financial analysts can assess current market data, earnings reports, and industry trends to make better investment decisions and inform financial model assumptions.
  • Researchers can build stronger grant proposals and literature reviews by searching across primary sources on the web, spotting emerging trends and identifying gaps in the current literature.
  • Shoppers can compare product features, prices, and reviews across multiple sources to make more informed purchase decisions.

Getting started

Web search is available now in feature preview for all paid Claude users in the United States. Support for users on our free plan and more countries is coming soon. To get started, toggle on web search in your profile settings and start a conversation with Claude 3.7 Sonnet. When applicable, Claude will search the web to inform its response.

Transform how your organization operates with Claude

Get the developer newsletter

Product updates, how-tos, community spotlights, and more. Delivered monthly to your inbox.

Please provide your email address if you'd like to receive our monthly developer newsletter. You can unsubscribe at any time.