Introducing web search on the Anthropic API

Claude can now search the web through the API, giving users access to real-time information with citations for building up-to-date AI applications.

  • ProductClaude Platform
  • DateMay 7, 2025
  • Reading time6 min
  • Share

Update: You can now add the web fetch tool to your requests and Claude will fetch and analyze content from any webpage URL. September 10, 2025

Today, we're introducing web search on the Anthropic API—a new tool that gives Claude access to current information from across the web. With web search enabled, developers can build Claude-powered applications and agents that deliver up-to-date insights.

Power AI agents with the latest information from the web

Developers can now augment Claude’s comprehensive knowledge with current, real-world data by enabling the web search tool when making requests to the Messages API.

When Claude receives a request that would benefit from up-to-date information or specialized knowledge, it uses its reasoning capabilities to determine whether the web search tool would help provide a more accurate response. If searching the web would be beneficial, Claude generates a targeted search query, retrieves relevant results, analyzes them for key information, and provides a comprehensive answer with citations back to the source material.

Claude can also operate agentically and conduct multiple progressive searches, using earlier results to inform subsequent queries in order to do light research and generate a more comprehensive answer. Developers can control this by adjusting the max_uses parameter. Behind the scenes, Claude may also refine its queries to deliver a more accurate response.

With web search, developers can now build AI solutions that tap into current information without needing to manage their own web search infrastructure.

Use cases

Web search enables Claude to power a wide range of use cases that benefit from real-time data and specialized knowledge across various industries. Use cases include:

  • Financial services: Build AI agents that analyze real-time stock prices, market trends, and regulatory updates.
  • Legal research: Create tools that access recent court decisions, regulatory changes, and legal news.
  • Developer tools: Enable Claude to reference the latest API documentation, GitHub releases, and technology updates.
  • Productivity: Build agents that incorporate the latest company reports, competitive intelligence, or industry research.

Build with trust and control

Every web-sourced response includes citations to source materials, enabling users to verify information directly. This is particularly valuable for sensitive use cases that require accuracy and accountability.

A screenshot of the UX showing blocked domains.

Organizations can maintain additional control through the following admin settings:

  • Domain allow lists: Specify which domains Claude can search and retrieve information from, ensuring that results only come from approved sources.
  • Domain block lists: Prevent Claude from accessing certain domains that may contain sensitive, competitive, or inappropriate content for your organization.
  • Organization-level management: Administrators can allow or prohibit web search use at the organization level.

Enhance Claude Code with web search

Web search is also now available in Claude Code, adding the latest information from the web to development workflows.

With web search enabled, Claude Code can access current API documentation, technical articles, and other information on development tools and libraries. This is particularly valuable when working with new or rapidly evolving frameworks, troubleshooting obscure errors, or implementing features that require version-specific API references.

Customer Spotlight: Poe

Quora is bringing web search to its AI platform, Poe.

“Anthropic's web search tool is a welcome addition to the Poe platform. It is cost effective and delivers search results with impressive speed, which will benefit people who need access to real-time information while using Claude models on Poe,” said Spencer Chan, Head of Poe Product, Quora.

Customer Spotlight: Adaptive.ai

Adaptive is an AI tool for consumers to create end-to-end apps.

“Anthropic’s web search delivers consistently thorough results that have outperformed other tools we’ve tested. The depth and accuracy of Claude’s responses and its ability to function as a research agent will make a significant difference in how effectively we enable our customers to build web-enabled products,” said Dennis Xu, Co-founder, Adaptive.

Getting started

Web search is now available on the Anthropic API for Claude 3.7 Sonnet, the upgraded Claude 3.5 Sonnet, and Claude 3.5 Haiku at $10 per 1,000 searches plus standard token costs.

To get started, enable the web search tool in your API requests. Explore our documentation and pricing to learn more.

Transform how your organization operates with Claude

Get the developer newsletter

Product updates, how-tos, community spotlights, and more. Delivered monthly to your inbox.

Please provide your email address if you'd like to receive our monthly developer newsletter. You can unsubscribe at any time.

Introducing web search on the Anthropic API | Claude by Anthropic