We’re expanding the Claude Startups program to help founders build

  • Date October 6, 2026
  • Reading time 6 min
  • Share

Update, October 13, 2026: Our current cohort is now full, and we’re not accepting new applications right now. Visit the Claude Startups page for more details and answers to common questions.

Today we’re expanding Claude Startups, our program for founders building companies on Claude. Member benefits include a year of the Claude Team plan, API credits, special offers on tools that help with running an AI-native company, office hours with Anthropic’s Applied AI team, and more.

Why we’re expanding the program

It’s never been more possible to turn an idea into a product. A small team can build a prototype in record time, and people without a coding background can ship working software. But an idea is only the first step. When anyone can build quickly, it’s harder to know what will set your product apart, especially as the models underneath it keep improving. Founders also have to cover the costs of getting started, and the right tools are hard to find and set up quickly. This is where a close partnership helps: time with the people building the models can make a difference in learning where they’re heading, deciding where to differentiate, and working through these challenges early.

This is why we created Claude Startups. Since launching the program earlier this year, members have gotten Claude credits and tools, connection to a community of builders, and access to ecosystem news and product features. Many fast-growing AI-native companies have joined the program, and in this next phase we’re opening it up to more.

Start building today

We want founders who build on Claude to succeed, and the most useful thing we can do early is give you access to our models and products from the beginning. Claude gets meaningfully more capable every few months, and a company built for what’s coming can put our models to use the day they launch.

Claude Startups members can get up to $7,000 in Claude products and credits to build*:

  • A free year of Claude Team: up to five Premium seats for companies new to Team.
  • A one-time API credit of $1,000 to start building: available as soon as you’re approved, so you can get started right away—wire up the API, test a few ideas, and run early evals.

Tools to run an AI-native company

The new Claude Startup Stack is a set of benefits for the tools a startup runs on, from sales to design to data engineering. Members can receive discounts and credits worth up to $45,000 from companies building with Claude**.

Additional benefits

Members also get a support system for growing their business, from reaching new customers to solving technical problems with our team and learning alongside other founders.

  • Stay close to Anthropic: Members are able to book virtual office hours with Anthropic’s Applied AI team.
  • Reach Claude users: Claude Marketplace is where people using Claude find connectors and plugins, so an approved listing puts your product in front of them across Claude’s apps. Members get hands-on help building theirs and submitting it for review.
  • Connect with community: Get access to events like Founder House, hackathons, and meetups (space is limited), and access to our Startup Newsletter, which includes product and ecosystem news and a chance to be featured.

Apply today

Startups founded in the last five years or funded in the last two are eligible to apply. We created this program because we believe the benefits of AI will reach most people through the companies that build on top of models, rather than through the models alone. That makes partnering closely with founders and developers central to our mission. AI will equip them to bring society faster scientific discoveries, entirely new categories of products, and more capable businesses. Claude Startups is how we’re helping more of those companies get started, and supporting them as they grow.

Visit the Claude Startups page to learn more and apply.

For how startups use Claude Code day to day, see The Claude Code guide for startups

*Based on one year of Claude Team with five Premium seats at $100 per seat per month, billed annually ($6,000), and the one-time credit ($1,000). Actual value depends on your number and type of seats. Credits are subject to our Supplemental Credit Terms.

**Based on the combined maximum value of all Claude Startup Stack offers at partner list prices as of September 2026. Actual value depends on which offers you redeem, your plan, and your team size. Offers are provided by partners and subject to their terms. Your company may not be able to receive or combine all offers.

Transform how your organization operates with Claude

Get the developer newsletter

Product updates, how-tos, community spotlights, and more. Delivered monthly to your inbox.

Please provide your email address if you'd like to receive our monthly developer newsletter. You can unsubscribe at any time.