What 1,000 small business owners taught us about AI

Lina Ochman, Head of U.S. SMB at Anthropic, shares what she learned during our Claude SMB Tour, and what’s next for the program.

  • CategoryPerspectives
  • ProductClaude for Small Business
  • AuthorLina Ochman
  • DateSeptember 10, 2026
  • Reading time13 min
  • Share

Most AI tools and training are built for large companies and venture-backed startups. Small businesses generate 44% of the U.S. GDP and employ close to half the private-sector workforce, and yet they have largely been left to figure it out alone. As a public benefit corporation, part of our job is leveling the playing field for AI, and in this case, that means doing our part to help frontier AI reach small businesses and entrepreneurs on the same timeline it reaches the Fortune 500.

So in May we launched Claude for Small Business: a Claude Cowork plugin, built alongside QuickBooks, PayPal, HubSpot, Canva, DocuSign, and more popular small business tools, that connects Claude to the tools owners already use and does the back-office work that eats up their evenings. We also released our new AI Fluency for Small Businesses course created with PayPal, focused on the workflows, tools, and broader needs of small business owners.

Over the following six weeks, our team and our build partner Tenex ran free, half-day workshops in Chicago, Tulsa, Dallas, Hamilton Township in New Jersey, Baton Rouge, Birmingham, Salt Lake City, Baltimore, San Jose, and Indianapolis. Each stop paired AI fluency training with a hands-on Claude Cowork session where roughly 100 business owners opened their laptops and automated something real in their business. More than 1,000 SMB owners and operators came through, and I had the fortune of hearing their stories.

They shared their excitement, frustrations, and hopes for bringing AI into their work, from helping automate payroll to removing the tedious, manual tasks that distract them from their favorite parts of their job. Most came to learn a new approach to AI fluency and pick up a tangible AI workflow, and many left with a community of peers to learn from and experiment with this powerful new technology.

Here is what they taught us and where we’re taking the program next.

Lesson 1: AI levels the playing field for non-technical entrepreneurs and their employees

Who showed up mattered as much as how many. Eighty percent of registrants run companies with 5 to 50 employees, and the industries skewed toward the physical economy: construction, manufacturing, logistics, trades, and the professional services firms that serve them. A father who built a 100-person commercial cleaning company on paper schedules came with the daughter who is taking it over, to automate scheduling together. Tony Severino, a Chicago-area painting contractor who has run his own firm since 1984, now has Claude read PDF blueprints floor by floor to help him prep bids. At an industrial systems integrator outside Dallas, field technicians photograph an unlabeled part on the shop floor and Claude identifies it in seconds, a formerly manual process that used to take hours.

The pattern that surprised me most is how many owners and operators with no software background are using AI to build creative tooling specific to their pain points.

For example, Mike Teso, owner of Liberty Trailers, a three-plant trailer manufacturer in Indiana, built a reconciliation tool for a newly acquired factory in about 15 minutes; his IT director, who spent years saying he did not need AI, replaced paper production schedules with live dashboards in days rather than months.

In particular, small business owners who launched their businesses before the dawn of AI were eager to use it. They saw AI as a valuable tool for saving time and resources, both by doing technical and operational work and helping delegate it. Many viewed AI as offering a leg up by giving them skills they wouldn’t otherwise have access to.

Lesson 2: Owners are using AI to manage important work, but worry about accuracy

When we asked registrants what they wanted AI to do, they described some of the most important operational jobs: pull the numbers from three systems into the Monday report, or turn this afternoon's discovery call into a new business proposal. About two-thirds of these requests were about running the business and a third about growing it, and reporting was the single most common use case, outside of marketing work.

AI acts like an equalizer for businesses when resources are tight. A five-person trucking compliance shop in Tennessee lost 60% of its clients in a market downturn, then got 30 days' notice from its core software vendor. The team rebuilt the system themselves with Claude, took their fuel tax filing error rate from 7% to zero, and are now set up to handle twice their old peak volume with the same five people.

Still, underneath this excitement sat a common apprehension: something important falling through the cracks. Working with AI was a new motion, and business owners frequently spoke about the experience of learning how to validate its results and not take them at face value.

What resonated most with business owners was treating Claude like a new employee at first — building trust and confidence in its abilities over time. We give tactical guidance on how to build discernment in outputs both in our AI Fluency course and during the workshops themselves.

As a result, Rick Smith, owner of Broadcast Blinds, now prompts Claude to flag when it's assuming versus knowing, and Severino once caught Claude using a floor-area multiplier instead of real wall measurements on an early bid and now asks Claude to “show me your work.”

As the model gains context into their day-to-day workflows and organizational needs, more can be delegated to be handled autonomously.

You can learn these concepts in depth in our AI Fluency for Small Businesses course.

Lesson 3: Data and governance top the list of concerns

In our pre-launch survey of 503 small business decision-makers, data security was the most-cited barrier to AI adoption. At every tour stop, questions about data privacy, security, and governance were the first to be asked: Is my data used to train your models? If I connect QuickBooks, what exactly can Claude see? If an agent browses the web for me, can a malicious page hijack it?

Owners hear conflicting things from vendors, consultants, and headlines, and they want one plain-language source of truth. This confusion has a cost: in our product data, owners who feel confident enough to connect their tools get far more value, and when there’s doubt, adoption stalls.

The business owners furthest along in their AI adoption journey have answered the trust question for themselves by deliberately keeping a person in the driver's seat. At KBSO Consulting, a women-led, 40-person engineering firm in Indianapolis, new hires review every Claude-generated summary, by design, as on-the-job training. A husband-and-wife branding agency in New Jersey automated their entire proposal-to-contract flow but kept a human "send" on every prospecting email. And HireEffect, a 20-person back-office firm in Dallas that handles clients' payroll data, built PII redaction and a registry of every Claude workflow before rolling it out to staff.

It was obvious there was more to do on our end to educate about trust and security.

You control whether your conversations are used to improve Claude, and on Team and Enterprise plans we don't train on them by default. Your existing permissions carry over (if an employee can't see it in QuickBooks today, they can't see it through Claude), and we build strong security and safeguards into our product and our models. You can find more information here and here.

Lesson 4: Building agents can be intimidating–until you kick off the first workflow

The tour opened my eyes to another barrier to AI adoption: AI fluency, in other words, the ability to understand and use AI well. Before launch, 81% of small business owners we surveyed said they were open to new AI tools, and their top pain point was employees being unsure how or when to use them.

The tour confirmed it: many attendees already used Claude chat daily but hadn't tried Cowork, skills, or connectors. Quentin Durr, who left an 18-year banking career to go all in at the growth systems company he co-founded, told us plainly: “I’ve used AI models for years, but it wasn’t until skills and connectors came along that I found real use cases in my actual work.” Others told us features arrive faster than they can track, and that any training they write for their team goes stale almost immediately.

What closed the gap was time on the keyboard with someone nearby to help; specifically, once a small business owner built their first workflow, they felt empowered to keep building, and in turn, deploy production agents. Across 635 exit surveys, the most-cited highlight was the guided build session, and the most common request was more of it. Nearly two-thirds of attendees asked for hands-on help implementing AI after the workshop.

To many, getting started with Claude Cowork was the hardest part; it’s a new way of working that incorporates AI and Agents into common small business tools, like Microsoft 365, PayPal, Intuit QuickBooks, and more, and like picking up any new tool, there is often a steep learning curve. Still, once they actually set up Claude Cowork and implemented their first workflow (i.e., building a virtual chief-of-staff or automating payroll), the impact was near instant.

At our last stop, the CEO of a 30-person manufacturer told me, "You were able to help me do the things I was scared of doing" with AI. For most, a few hours of guided practice was all it took to get the hang of taking AI adoption beyond using a chatbot and actually running multi-step tasks.

To help get you started, we recommend installing Claude for Small Business (available on any plan!) and asking Claude to “help me get onboarded onto the small business plug-in.”

Lesson 5: Small business owners want to learn from their peers

Every room on this tour was filled by a local partner. Chambers of commerce, regional AI hubs, and economic development organizations invited their members.

After the build session, the most-cited highlight in the exit surveys was hearing how other owners had solved the same problem, and attendees asked for a shared repository of peer use cases more often than any product feature. Owners grouped up by industry, traded numbers, and asked for the attendee list so they could keep comparing notes.

Roughly one in five attendees was already a consultant or educator teaching other small businesses, and several owners have become one since. For instance, Pat Miller runs Small Business Owners Community, a nationwide solopreneur group and a daily podcast he says could not exist without Claude Cowork handling production; he now teaches Claude to other solo founders.

After our Birmingham workshop, Carrie Rollwagen, an SVP at the 35-person web firm Infomedia, built a two-hour internal Claude training that has filled four times and moved staff from administrative work into creative roles without shrinking the team.

The most effective teacher for a small business owner is another small business owner using AI to tackle similar challenges.

What's next

The Claude SMB Tour was both inspirational and eye-opening; business owners were excited and empowered by AI, while simultaneously lacking the resources and community necessary to adopt it at scale. We know there’s a need, and we know we can’t do it alone, so we launched the Claude SMB Trainer Program, a new initiative to bring Claude workshops to small and medium-sized business communities across the United States.

We’re kicking off the program with two sessions in San Francisco and New York City focused on giving community and AI partner organizations the tools necessary to help others learn AI fluency best practices (inspired by our SMB-focused course) and hands-on learning.

We’re also excited to share that we’ll be kicking off part two of our Claude SMB Tour this fall, visiting an all new slate of cities, starting with Boston on September 16, and collecting even more feedback and learnings from small businesses and entrepreneurs to improve our product. Stay tuned for more details.

We can’t wait to see you on the road!

Get started with Claude for Small Business today.

Transform how your organization operates with Claude

Get the developer newsletter

Product updates, how-tos, community spotlights, and more. Delivered monthly to your inbox.

Please provide your email address if you'd like to receive our monthly developer newsletter. You can unsubscribe at any time.