What is Model Context Protocol? Connect AI to your world

Connect AI assistants to your tools without custom integrations using Model Context Protocol.

  • ProductClaude apps
  • DateOctober 31, 2025
  • Reading time10 min
  • Share

AI models are only as good as the context provided to them. AI assistants like Claude can answer questions and perform an impressive range of tasks, but if they can't access the data or tools they need, they're limited in what they can do for you. You typically solve this by copying and pasting context from one tab to another, whether it's editing a document in Google Drive, replying to a thread in Slack, or updating code in an IDE. This process is slow, manual, and risks leaving out important context.

The Model Context Protocol (MCP) offers a solution that is open and widely available across all AI apps and assistants. In this article, you'll learn what MCP is, how it works and why it matters, and who it's for. You'll see examples of MCP in action and understand how you can start using or building with MCP today.

What is the Model Context Protocol (MCP)?

The Model Context Protocol is an open standard that defines how LLMs communicate with external systems.

Think of MCP as USB-C for LLMs. Just as USB-C provides a universal connector for your phone, laptop, and other devices, MCP provides a universal format for LLMs to connect with external systems. Before USB-C, every electronic gadget had its own cable: Lightning for iPhone, micro-USB for Android, proprietary connectors for cameras. As more devices adopted USB-C, connectivity became seamless across the ecosystem.

MCP brings this same simplicity to AI integrations. Before MCP, every application and database required custom code to connect with LLMs. Google Drive needed its own integration, Slack needed another, Figma yet another. Now, MCP provides a single, standardized format for connecting these tools to Claude and other AI applications.

Where did MCP come from?

MCP was created at Anthropic by David Soria Parra and Justin Spahr-Summers. The idea originated from David's frustration with constantly copying code between Claude Desktop and his Integrated Development Environment (IDE). Recognizing this as a classic M×N problem where multiple applications need multiple integrations, David pitched building a protocol to solve this to Justin. They designed MCP based on the popular Language Server Protocol and open-sourced it in November 2024 with Anthropic's support to ensure the entire AI ecosystem could benefit.

How does MCP work?

MCP works through a two-sided approach. AI agents and chatbots like Claude create MCP Clients, so they can connect to applications like Notion, Canva, or Figma, who make their tools and data available through MCP Servers.

By building an MCP Client, AI agents and chatbots can access thousands of MCP Servers built by the community, giving them a straightforward path to extend their capabilities. Agents can also reach MCP servers behind your firewall through MCP tunnels. By building an MCP Server, companies and developers can make their products readily available to AI, creating a new avenue to provide value.

As MCP is open-source, anyone can build an MCP Server or Client.

Why is MCP important?

MCP allows LLMs to go beyond chat and perform real-world tasks: reading an email thread and sending a reply, accessing a codebase and deploying an update, or reviewing a design brief and generating a first draft. The protocol creates a foundation for LLMs to connect with external systems, tools, and applications to access data and take actions. This provides:

Universal compatibility for AI

AI assistants gain access to thousands of tools — Once an AI assistant implements MCP (via an MCP client), it can instantly connect to thousands of MCP-compatible applications, from specialized coding tools to enterprise workflow platforms, without building custom integrations for each one.

Tools and applications connect to every AI assistant at once — Companies like Notion, Figma, or Asana build a single MCP server that works with any AI assistant that’s compatible (i.e. has implemented an MCP client). Developers only need to build one integration for all AI connections.

An Open, AI-native ecosystem

Anyone can build and share — As an open standard, MCP servers published by developers or companies are compatible with any MCP client. This openness has created a thriving ecosystem of thousands of community-built servers, accelerating the availability of tools and applications for AI assistants.

Makes software AI-accessible by design — Traditional software is built for humans using web interfaces. MCP provides a parallel interface designed for AI interaction, allowing applications to become truly AI-native. This means better, more reliable integrations between AI models and the tools people already use.

A foundational protocol for agents

MCP creates the infrastructure for AI agents to access any number of services and tools, creating true end-to-end task automation. As more applications adopt the protocol, the vision of AI agents that can independently handle complex, multi-step workflows becomes increasingly practical.

Who is MCP for?

Developers get a standardized way to build integrations once and have them work with any compatible AI. Enterprises gain secure, IT-controlled AI connectivity that scales across their organization. Consumers can connect their favorite tools to AI instantly, with no technical knowledge required.

For developers: one standard for connecting AI to applications

Developers can follow a single standard to connect external products to your AI applications and agents. This simplifies the process of building integrations, grows the number of available products to connect to, and improves the overall quality and security of connectivity in the ecosystem.

Building an agent that will connect to many applications? Building an application that will connect to many agents? MCP provides you with access to an ecosystem of compatible tools with streamlined integration.

For enterprises: secure, scalable AI connectivity across your organization

Enterprises can drive internal adoption of AI tools and applications more effectively, as MCP simplifies the process of connecting your systems to AI. This helps make AI more connected within your organization, expanding its capabilities and usefulness for your staff.

For consumers: instant access to your favorite tools

MCP provides end-users with seamless connectivity between their favorite AI assistants and work tools. It makes it easier to automate tasks and avoid copying and pasting across tabs. In short, MCP gives AI greater access and connectivity to your world.

In Claude, you can instantly connect to MCP Servers, known as Connectors. This provides you with a straightforward way to connect Claude to your favorite work apps.

Connectors (MCP) in action

The real value of MCP becomes clear when you see it in action with the tools you already use. Here are some examples of MCP being used to power integrations in Claude, known as Connectors:

Canva in Claude

The Canva Connector allows Claude to generate new designs directly within Canva. Using MCP, Claude can connect to the tools Canva provides to generate designs on the canvas.

Notion and Linear in Claude

Using the Notion and Linear Connectors, Claude can access your pages in Notion and use them to update tickets in Linear. Here MCP creates a seamless transfer of unstructured context into organized tickets in a separate project management system.

Figma in Claude Code

The Figma Connector allows Claude to access designs within Figma. This lets Claude Code create working prototypes of websites, applications, or user interfaces based on designs created in Figma.

Available Claude Connectors

Claude Connectors include integrations for:

  • Notion for workspace documentation
  • Linear for issue tracking
  • Stripe for payment data
  • Canva and Figma for design assistance
  • Hubspot for automating CRM tasks
  • Sentry for error tracking
  • ...and many more

Each connector takes just a few seconds to configure to become part of Claude's working context. Outside of Claude, there is an ecosystem of MCP servers on the open-source MCP Registry.

Start exploring MCP

Two paths exist based on your needs.

Connectors in Claude

Connectors are pre-built, giving Claude instant access to tools, databases, and applications, and providing you with a new set of capabilities. Open Claude, browse available connectors, and click to add them.

Build custom MCP connections

MCP is open-source, meaning that anyone can adopt MCP to connect AI to applications. The Model Context Protocol documentation walks through how to build with MCP.

Getting started

If you want to try MCP, start by browsing for a Claude Connector you can immediately start using with Claude.

If an MCP server doesn't already exist, creating your own takes some work, but isn't too complex if you know TypeScript or Python. The Model Context Protocol quickstart has working examples you can modify for your needs.

FAQ

No. MCP is an open-source protocol. While Claude pioneered adoption of MCP, other AI providers have now adopted the same protocol, allowing anyone to connect to the same ecosystem of MCP servers.

Not for using connectors. Browse, install, authenticate. That's it. Building custom MCP servers requires TypeScript or Python knowledge, but the growing connector library covers most mainstream tools.

Each server requests specific permissions to allow Claude to access it. You can approve or deny access and revoke permissions at any time.

MCP uses efficient protocols. Stdio transport for local servers provides minimal overhead. Server-sent events (SSE) and Streamable HTTP for remote servers maintain persistent connections. Response streaming prevents timeouts on large data operations. The protocol supports pagination, filtering, and partial responses to handle large datasets efficiently.

Transform how your organization operates with Claude

Get the developer newsletter

Product updates, how-tos, community spotlights, and more. Delivered monthly to your inbox.

Please provide your email address if you'd like to receive our monthly developer newsletter. You can unsubscribe at any time.