New in Claude Managed Agents: run agents on a schedule and store environment variables in vaults
Starting today, Claude Managed Agents can run on a schedule and securely access CLI tools and other authenticated services. Both features are now available in public beta on the Claude Platform.
Scheduled deployments: Run agents on a schedule
Agents can now run on a schedule, completing routine work automatically. A scheduled deployment runs a Claude Managed Agent on a cron schedule. Each time the schedule fires, the agent starts a new session and completes its task, with no scheduler for you to build or host.
Use it for recurring work like a nightly data sync, a weekly compliance scan, or a daily digest. Once a deployment is live, you can pause, resume, or archive it at any time, or trigger additional runs on demand.

Teams are already using scheduled deployments to automate recurring work:
- Rakuten uses scheduled deployments to analyze spreadsheet data and produce reports and decks on a weekly or monthly schedule. Teams also monitor production logs and metrics, allowing product managers to see application health without creating a dashboard.
- Actively AI uses Managed Agents to power cross-account agentic search for sales teams. Scheduled deployments refresh answers regularly, simplifying their stack by replacing scheduling infrastructure the team initially built themselves.
- Ando uses scheduled deployments to keep hiring and sales teams moving. Agents autonomously watch channels for proposed next steps, follow up when they're due, and send meeting reminders.
Vaults: store environment variables to authenticate CLIs and other tools
Vaults securely store environment variables and credentials for Claude Managed Agents. At runtime, agents access secrets like API keys as environment variables, so they can authenticate CLI tools and other services without hardcoding credentials into prompts or code.
Agents connect to external systems through direct API calls, CLIs, and MCP. CLIs let agents drive existing command-line tools directly through a shell, making them a fast, lightweight integration path. Register an API key with an environment variable name and the domains it can reach, and the CLIs installed in an agent's sandbox can use it to make authenticated API calls.
The agent never sees your key because the sandbox only holds a placeholder. The real key is attached at the network boundary, and only on requests to domains you allow, so it only goes where you’ve approved. To change a key, update it in the vault, and running sessions will pick up the new value on their next call. Most CLIs that send their key in an HTTP request work this way, including the Browserbase, KERNEL, Notion, Ramp, and Sentry CLIs. Browserbase and KERNEL give Managed Agents browser capabilities for the first time, so agents can navigate and interact with the web alongside their other tools.

Teams are using environment variables in vaults to give agents secure access to authenticated tools:
- Notion uses environment variables in vaults to roll out its CLI alongside MCP tools, adding file-upload capabilities to its agents without API tokens ever being handed to the model.
- Browserbase built its public catalog of browser skills using the browse CLI, authenticated through vaults. A scheduled deployment periodically validates the catalog to keep it accurate.
- KERNEL uses environment variables in vaults to securely connect agents to the databases where it tracks usage and customer conversations. The agent flags usage surges as they happen, so the team can confirm with customers if the activity is intended.
- Milana uses environment variables in vaults to securely connect its AI product engineer to a customer's codebase. The agent finds and fixes bugs automatically, with large-scale data analysis running faster than before.
“Environment variables in vaults let us securely roll out the Notion CLI, meeting our security team’s strict guidelines by ensuring sensitive API tokens are never handed to agents. The CLI is complementary to MCP tools, enabling file-upload capabilities in Claude Managed Agents.”
“Teams across Rakuten use scheduled deployments to analyze data in a spreadsheet and produce a report or deck on a weekly or monthly schedule. Our power users put it on production logs and metrics, so a product manager can see the health of their application without creating an analytics dashboard.”
“Most of our users prefer to work with fewer agents rather than many. With scheduled deployments, they can bundle more capabilities into one autonomous agent. For example, an agent can watch multiple sales and hiring processes, check in with the right people for updates, and push next steps along.”
“We built a cross-account agentic search system on Claude Managed Agents that lets sales teams ask things like which accounts to reach out to today. Since customers want those answers refreshed regularly, we replaced the scheduling infrastructure we'd built ourselves with scheduled deployments, which greatly simplified our stack and improved our product cycles.”
“With Claude Managed Agents, we grounded our agent on a customer's actual codebase. We found it easy to work with and got high-quality results almost instantly. The key unlock was environment variables in vaults, which let our agent invoke private APIs through a CLI without exposing credentials. Large-scale data analysis is now dramatically faster, and with outcomes we can ensure the quality of every output.”
“Environment variables in vaults enabled our engineering team to combine two major compute primitives: the agent and the browser. At Browserbase, we used Claude Managed Agents with the browse CLI to generate our public catalog of browser skills that help agents navigate the web, and scheduled deployments run periodic validation on our public catalog.”
“Usage on Kernel's browser infrastructure can surge quickly, often right after a customer deploys. With environment variables in vaults, our agent now connects directly to the databases where we track usage and customer conversations. It pulls 30 days of daily usage in seconds, flags surges as they happen, and helps our team confirm with customers that the activity is intended.”
Getting started
Explore our documentation to learn more or visit the Claude Console to deploy your first agent.