Working at the frontier: How Cursor knew Claude Fable 5 was ready for the hardest 1% of problems

Nate Schmidt's job at Cursor is to evaluate frontier models against their ability to tackle long-running, real-world engineering problems. Here’s why–and how–Claude Fable 5 changed the calculus on what coding agents are capable of.

  • Product Claude Platform
  • Date July 17, 2026
  • Reading time 8 min
  • Share

Cursor is an AI coding agent for building professional software. It supports every major frontier model alongside Cursor's own, which makes the company an unusually neutral judge of how each one actually performs.

Nate Schmidt is the engineer who maintains that scorecard. He works on evals and model behavior at Cursor: studying how models succeed, how they fail, and what makes a developer quietly switch away from one mid-task. When colleagues and customers want a read on a new release, they come to him.

Over time, Schmidt's team noticed that public benchmark scores and real developer reception to these models had stopped lining up, so they built their own: CursorBench.

CursorBench was built to capture the messy, underspecified ways engineers actually prompt their models. One eval task is just a stack trace pasted in with the single word "fix," and the model has to infer the intent, find the root cause, and validate the change on its own. Another tells the model the wrong module is broken, to see whether it challenges the user's assumption or follows it into a dead end.

When Claude Fable 5 ran the eval, the model achieved 72.9% at Max effort, setting a new high, and capturing what agentic coding tools were capable of when paired with the right models.

Claude Fable 5 achieved 72.9% at Max effort, setting a new high.

But when Schmidt was using the model on his own engineering workflows and personal tests, he'd stopped having to repeat his goals. The constant babysitting—reminding the model of context, spelling out the solution, auditing the results—wasn't necessary anymore. He could hand over a problem, from the gnarly refactor he was putting off to reasoning about nuanced edge cases, and Claude Fable 5 could solve it.

"I don't feel like I have to bootstrap Claude Fable 5 to understand the world I exist in and the problem I'm trying to solve," Schmidt says. "The model just has a sense of it out-of-the-box."

Reasoning about the entire mission

When Schmidt's team runs a new model through CursorBench, the right answer is table stakes. What they're scoring is whether the model understood what it was being asked.

"Many evals look like this: here's a well-defined problem, here are the constraints, go fix it. But the prompts we get from real users don't really look like that," Schmidt says. "The model has to infer that the user has a problem and what they're trying to convey, identify the root cause, fix it, validate the fix, and report back."

Claude Fable 5 scored so well on these ambiguous tasks, the Cursor team started to feel suspicious.

"One of two things is happening: either the model's very smart, or the model is cheating," he says. So the team looked into the traces, reading the model's actual reasoning on the hardest tasks, the ones where the prompt looks simple but cracking it requires understanding the whole system.

"We just kept seeing the model dig out wins that no other model was doing previously," he says. It was also getting there with fewer operations: token-efficient relative to the work it completed.

Then Schmidt put Claude Fable 5 on one of his favorite personal tests: landing on the moon.

A few weeks earlier he'd wired Claude Opus into a programmable space-flight simulator with a one-line prompt—build a rocket and land it on the moon—and let it run on a second monitor for twelve to sixteen hours. The model would launch, run out of fuel in orbit, add a lot more fuel, then fail to clear the atmosphere because the rocket was now too heavy.

He re-ran the experiment with the same blank-slate prompt, this time using Claude Fable 5. A few minutes in, the rocket went up, parked in low orbit, and came back down. Same failure as before. Then Schmidt read the transcript.

"Fable decided it wouldn’t go to the moon on its first attempt. It wanted to do an initial mission just to go into orbit and collect telemetry, then use that to inform the next trip." A few attempts later, the engine noise on his second monitor stopped. There was a lander on the moon. The whole run took a couple of hours, against Opus's twelve-plus with no result.

"With Opus, it was doing local reasoning—thinking about what just happened and what's immediately about to happen," Schmidt says. "With Fable it's global reasoning. It's thinking about the entire mission."

Cursor runs all models through CursorBench, their internal benchmark for evaluating models on tasks that simulate real developer work.

When to reach for the global optimum

Schmidt has settled on a simple rule for when to use Claude Fable 5 over cheaper, less intelligent models.

"If you have a good sense of what the path from A to B looks like, you might not need Fable. If you're at A and you have no idea where B is, Fable is an excellent choice,” he says. "When I want to build something the right way, Fable is the first model I think of."

Claude Fable 5 has also allowed his team to focus on projects the team had previously shelved—rewrites everyone agreed would be better but nobody could justify spending weeks on—because the model can carry enough of the skeleton. "It lowers the activation energy to work on these types of tasks," Schmidt says. "It lets us move in search of a global optimum rather than a local one."

It also changes how the team coordinates. Cursor runs lean, with intense individual ownership and few standups. Now, before touching shared code, Schmidt has an agent read his teammate's recent commits and flag conflicts, so neither of them has to stop what they’re doing to check in.

To balance cost and performance, his team pairs Claude Fable 5 with faster, lighter models for routine work and brings it in for the problems where capability is the constraint. In that configuration, he says, the combination is the most effective setup they've run.

“If I'm getting into a really gnarly problem–the p99 of problems–the thing I'm trying to optimize for is time to solution,” he says. “And I think Fable is the best model for solving our hardest problems.”

Nate Schmidt tests new models across various evaluations, including putting it through the paces in a space-flight simulator.

What's next

Despite putting the model through its paces on CursorBench and sending it to the moon, Schmidt is still looking for Claude Fable 5’s limits. Next, he wants to see how long the model can manage a back-end system unattended; days-to-weeks runs are his next experiment. Inside Cursor, the team is using the model to hunt performance bottlenecks and user pain points proactively rather than waiting for reports, and to build the more sophisticated, closer-to-reality eval environments that will measure whatever comes next.

"There's a class of problems people weren't even thinking about because it didn't seem approachable," he says. "With Fable, I'm excited to push at that."

Get started with Claude Fable.

Transform how your organization operates with Claude

Get the developer newsletter

Product updates, how-tos, community spotlights, and more. Delivered monthly to your inbox.

Please provide your email address if you'd like to receive our monthly developer newsletter. You can unsubscribe at any time.