Working at the frontier: How Balyasny Asset Management evaluates and governs Claude Fable 5

Balyasny Asset Management (BAM) Chief AI Officer Charlie Flanagan on why the firm uses Claude Fable 5 and the role of safeguards in deploying frontier intelligence safely and reliably across the organization.

‍

  • ProductClaude Platform, Claude Code
  • DateSeptember 17, 2026
  • Reading time9 min
  • Share

Balyasny Asset Management (BAM) is a global, multi-strategy investment firm that manages roughly $38 billion in assets and supports a team of roughly 2,000 investment professionals and staff. Charlie Flanagan, Chief AI Officer, spoke with Anthropic about how the firm evaluates new models on thousands of real financial tasks, why it built its own platform for running agents, and what changed with the launch of Claude Fable 5.

How has frontier AI changed for BAM in 2026?

2026 is the year we moved from AI systems that do search to AI systems that do work.

The key change has been not just the models, but the harnesses around them, such as Claude Code. They allow the AI solutions we build to take on vastly more complex and longer-running tasks. The ability to give an AI an outcome rather than a prompt, and have it keep working until complete, has been a gamechanger.

A practical example is merger-arbitrage analysis. When a deal is announced, agents now build the initial deal-analysis package. They estimate how likely the deal is to close and how long it will take, extract the key economic and legal terms, identify conditions and milestones, and flag the areas that need investor judgment.

A year ago, those steps were fragmented across manual research and separate tools; we did not have an agent that could reliably sustain the full multi-step workflow to a usable conclusion. That work used to take three to five days. Now it takes less than one. The agent runs for approximately 30 minutes, with human review before any material output is relied on.

We use Anthropic's frontier models, but most of the infrastructure is built in-house at BAM, including the execution harness, data access, and review controls.

How did you evaluate Claude Fable 5 before turning it on?

One thing we did years ago which has served us extremely well was invest in robust evaluation systems. We test new models on thousands of real-world financial tasks with verifiable outcomes, across equities, macro, and commodities, rather than relying on general benchmarks or isolated demonstrations. It has allowed us to make data-driven decisions around model choice and routing, and is something I think all enterprises should invest in.

We test both the model on its own and how it performs inside our agentic environment, with the same tools, files, and requirements our users have. Can it plan the work, choose and use the right tools, find and analyze evidence, recover from errors, check its intermediate results, and produce a grounded deliverable? We also look for specific failure modes, like numerical errors, missed coverage, unsupported conclusions, and retrieval problems.

On the relevant subset, Fable achieved 89.4% versus 86.1% for the prior production model, across thousands of tasks. Where it stood out most was complex planning, analysis, and agentic execution.

The surprising result was a set of economics problems we have tested that we have never had a model complete successfully, until Fable. We initially treated the result as a potential evaluation issue because it represented a material step change versus every model we had tested. We reran the evaluation, independently checked the task and scoring logic, and reviewed the result with Anthropic before concluding that the improvement was real. It was a wow moment.

Today, our investment teams use Fable as their go-to frontier model for systematic and coding work. We give them guidance on when to use Fable versus other models, based on efficiency and cost.

How are you thinking about safety with today's frontier models?

We treat safety as a product and operating-model question, not as a one-time model-selection exercise. The relevant questions are not only what the model can do, but what data it can access, what tools it can use, what actions it can take, what must remain human-approved, and how we will know when something has gone wrong.

That means putting controls around the model rather than assuming the model itself is the control. We use approved data boundaries, least-privilege access, tool-level permissions, logging and traceability, human review for material outputs, and clear escalation paths for edge cases. We also test adversarial and failure scenarios before broadening access.

Those controls were a day-one priority, and security did not fundamentally change with Fable. A more capable model does not receive broader authority simply because it can reason or plan more effectively. Models can use only the tools and data sources approved for that user and task, and they cannot grant themselves more access. Investment judgment and accountability remain with people.

Where does BAMAgent fit in?

Looking ahead, the direction of travel is toward more capable agents that can take longer-running, multi-step actions. That makes governance more important, not less. For us, that has meant building BAMAgent, our internal platform for securely deploying agents into approved enterprise workflows. It gives agents the tools and systems they need, but only those tools and systems. We have been building it for six months now and it supports thousands of autonomous agents working 24/7.

BAMAgent is the next step beyond our chat platform. Chat helps people take in and synthesize information. BAMAgent does the work: multi-step research and analysis that can run for hours or days, with agents working in parallel, and it ends in something a person can review. It can build and maintain a company research package, prepare for an earnings or macro event, or turn new evidence into financial scenarios. The agent plans the work, uses approved internal systems, runs the analysis, checks its intermediate outputs, and returns a research artifact, model, or decision-support package.

Fable is our preferred model for the planning and analysis stages. A mistake there flows through every deliverable that follows, so we want the strongest available model deciding how to break down a problem, which evidence matters, and how to reconcile conflicting signals. That is what lets the agent work like a capable coworker.

Every enterprise should be developing a strategy to move toward a hosted-agent model that allows enterprise management and enforcement while maximizing the utility of agents for users.

What has Claude Fable 5 made possible for BAM?

The reaction has been incredibly positive. Ultimately, people care about what this technology can unlock in their day-to-day work.

In one example, a BAMAgent ran a tax-loss harvesting analysis. It explored 90,000 database tables, found the relevant mutual fund holdings data, and built its own weighting system. After a review by our team, the result was more comprehensive than what a traditional approach would have produced.

Separately, our Chief Economist has configured an agent workflow that reduces a recurring central-bank analysis from roughly two days to approximately 30 minutes, with the economist retaining review and judgment.

Fable contributes the reasoning, synthesis, and multi-step problem-solving. BAM's harness provides the workflow design, approved data and tool access, retrieval context, permissions, monitoring, and human-review controls. Both are necessary for a production-quality result.

As models become increasingly powerful, what's next on your AI roadmap?

This is the year we go from people having tools to having teammates. Much like a teammate, agents will become more useful over time as you work with them, complete more complex tasks, and start to do work proactively to help.

We already have some teams running over 300 agents doing analysis over new data and information constantly. It helps the teams both be faster to insights and not miss anything.

It also changes the question we ask. We used to build expert systems and teach people to automate the processes they already had. Now we ask whether there is a better way to reach the outcome.

The limits are really just our own imagination. The tools, data, and models are now at a point where they can do real work for hours on end; it's up to us to continue to reimagine what is possible. It is going to be an incredibly exciting next 12 months.

Get started with Claude Fable.

Transform how your organization operates with Claude

Get the developer newsletter

Product updates, how-tos, community spotlights, and more. Delivered monthly to your inbox.

Please provide your email address if you'd like to receive our monthly developer newsletter. You can unsubscribe at any time.