Working at the frontier: How Cognition trusts Claude Fable 5 to work through the night

Silas Alberti, SVP of Research at Cognition, has tested nearly every Claude model inside Devin, the company's AI software engineer. Claude Fable 5 is the first he'd trust to leave running overnight.

  • Date July 10, 2026
  • Reading time 6 min
  • Share

Cognition is young, even by Silicon Valley standards. It built Devin, its autonomous AI software engineer, in early 2024, at a time when the basic mechanics of an agent barely held together.

Devin takes on the work engineers never quite get to: codebase migrations, the backlog of bugs, the features that keep slipping. With customers ranging from high-growth startups to Fortune 500 companies, the bar is high. Code written by Devin has to be reliable and production-ready; a small bug introduced quietly can cause real problems downstream.

Alberti’s team trains and tests the models behind Devin and has run nearly every Claude generation since the start. He traces the first real jump to Claude 3.6 Sonnet in late 2024. It was the first model that could reliably chain tools and hold a multi-step task. When the team plugged it into Devin, internal usage tripled.

That history is what makes him hard to impress. Cognition has watched models ace a benchmark and then fall apart the moment its engineers tried to use them. "We've been burned like this a bunch of times," Alberti says. So the team trusts its own engineers over any score. Its highest-taste developers put each new model through a real day of work, and the bar is whether the code is something they’d actually keep.

As Alberti puts it, "we trust no eval."

Where earlier models hit their limit

For all that progress, one ceiling remained: how long an agent could run before it lost the thread?

"Before Fable, you could delegate agents that could stay on-task for a couple of minutes, maybe an hour," Alberti says. After that, sessions drifted. Give an earlier model five ideas to weigh at once, and it would lose track and get confused. On one database migration, a prior Opus model technically finished the job but introduced a series of subtle bugs along the way.

Incident triage showed the same shape. Earlier models tended to stay at the surface of the logs instead of digging for the relevant line, and they were trained to give an answer no matter what—so they'd "confidently claim the first plausible thing they discover and then stop." Engineers learned to tune them out.

Cognition evaluates frontier models against a series of benchmarks, including Frontier Code.

Claude Fable 5 clears Cognition's own bar

Cognition grades models on Frontier Code, a benchmark it built because existing ones kept rewarding code that passed tests but wouldn't survive a real codebase. Alberti calls it an "anti-slop" standard. On its hardest subset, the prior Opus model scored around 10%. Claude Fable 5 scored about 30%.

The team's first reaction was suspicion. "Is there a bug? This can't be true." Usually a benchmark jump comes with engineers arguing for weeks over whether the model is actually better in practice. This time the dogfooding agreed with the numbers. "It was kind of a shocker, honestly," Alberti says.

"The biggest thing we noticed was the horizon, how long it can be self-sufficient," he says. "There have been tasks where I was about to go to bed and I was like, 'Okay, just please keep working on this and don't stop until I wake up.' And then I wake up, and it's been working for eight hours straight and actually making real progress. I hadn't seen that before."

The horizon held because Claude Fable 5 stayed clear-headed in messy context. It was the first model to properly use Cognition's internal debugging tools, paging through logs in the browser and drawing conclusions despite the noise. On a migration that had tripped up earlier models, it stated the invariants it would hold itself to, then executed against them. On triage, it pinned down the root cause and said what it didn't know, which Alberti says is what actually rebuilds trust.

He puts the jump in a small class of true step changes, the kind that come roughly once a year.

Silas and his team are building Devin, powered by models like Claude, to tackle more complex, longer running workloads.

What’s next

Cognition's founding bet was that agents should run in the cloud for hours at a time. For the company's first year, the models weren't there yet.

Alberti says Claude Fable 5 makes the full version of that bet viable, and some of it is already in the product. Devin can watch a Slack channel and jump into an issue without being tagged, or monitor production and triage a spike on its own. When it gets one of those right, he says, it feels "like a real engineer on the team."

He expects this to become the default for engineering teams. In a year or two, he says, 90% of agent sessions will be proactive ones that find a problem, scan the codebase, and message you with the fix.

"A lot of these things we've always wanted to build at the company are now possible," Alberti says.

Get started with Claude Fable 5.

More from this series: Rakuten and Hebbia

Transform how your organization operates with Claude

Get the developer newsletter

Product updates, how-tos, community spotlights, and more. Delivered monthly to your inbox.

Please provide your email address if you'd like to receive our monthly developer newsletter. You can unsubscribe at any time.