Working at the frontier: How Hebbia builds AI for financial diligence that can't miss a detail

Hebbia builds research and diligence software for financial professionals, and tests every new model against finance evals tied to expert outcomes. In testing, Claude Fable 5 posted the biggest accuracy gain its research team has recorded, and tracked complex queries that prior models kept dropping.

  • DateJuly 13, 2026
  • Reading time8 min
  • Share

Hebbia is an AI platform built for the rigor of institutional finance, serving more than a third of the top 50 asset managers along with tier-1 investment banks and law firms. Divya Mehta, the company's founding product manager, spends roughly half her time with its largest investment banking, private equity, and credit customers.

Those customers make decisions based on analyses that span thousands of dense documents, where a wrong number can change the outcome of an entire deal.

How Hebbia holds the line on accuracy

A banker or investor weighing an opportunity has to work through all the data that could impact the decision, including the company's public filings, its credit agreements, internal documents, and structured data like information from a CRM. Hebbia's meta-prompting turns plain-language requests into prompts, and then Claude runs each step of the analysis across hundreds of documents. Each answer lands in its own cell on a grid in Hebbia's Matrix, enabling full transparency, traceability, and steerability.

Keeping those answers accurate at scale is the work of Hebbia's applied AI research team, led by Adithya Ramanathan. For Ramanathan, the point of that work is finding signals: getting a model to draw on the right data, in the right context, and surface what a customer wants to know.

"When you're connecting it to the right data and putting it in the right ecosystem," Ramanathan says, "that's when you get the alpha that finance professionals actually chase."

Getting there means running every new model through Hebbia's finance-specific benchmark, head to head against the model it would replace, and expanding what the benchmark measures with each release to keep pace as models improve. The benchmark is built to be hard on purpose.

"The bar is extremely high, and our customers hold us to that extremely high bar—and rightfully so," Mehta says. "At the end of the day, they're making investment decisions at a very large scale based on the analysis and final work product built in Hebbia."

The team at Hebbia runs every new Claude model through finance-specific benchmarks that run head-to-head against the model it would replace.

Clearing Hebbia's evals by the widest margin yet

Joe Renner, a researcher on the applied AI team, runs each new Claude model against that benchmark, with a battery of tests replicating key finance knowledge worker use cases. One such test covers question answering and citation finding over financial documents. Another test runs through Hebbia's agent system, with the tools its chat product uses, on the kind of open-ended, multi-source analysis a customer actually does.

Claude Fable 5 cleared both by the widest margin Renner had measured. On the question-answering and citation test, it posted about a 20% relative gain in accuracy over financial documents, the best he had seen from any new model. Citation match held roughly steady—Renner believes the gain comes from the model better understanding the evidence it finds.

"It comes down to two seemingly fundamental qualities: the ability to find the right information from a dense data set, and then synthesize it correctly," Divya says. "These seem like fundamental model capabilities, but they have massive impact when we think about finance and research workflows." On the agent run, it held every part of a multi-part request at once, answering all of them and citing each answer back to its source.

Claude Fable 5 also showed more reach. On open-ended analysis, it reasoned from a wider cross-section of the data and arrived at conclusions the team thought were worth a closer look. Renner traces that to how the model holds a long task together: it keeps every part of a request in view, prompts its own sub-agents and tools so the right facts come back, and grounds each claim in the source rather than inferring it.

Setting a new standard for deal diligence with Claude Fable 5

The information that gives customers an edge usually sits in unstructured, proprietary documents.

Those have been harder to analyze at scale than the structured, quantitative data finance already models well. Hebbia built Matrix to make that qualitative work systematic, and every model generation widens what it can take on.

That might be a data room with thousands of documents, where the work is finding the relevant signal, citing it, and drafting each section of an investment memo. Or it might be analyzing every document tied to a credit deal (the credit agreement, amendments, side letters, each running hundreds of dense technical pages) and extracting the full covenant package, financial terms and operating restrictions alike, from that unstructured mass.

"These are actually the types of documents that Anthropic models have always done really well at," Mehta says.

With earlier Sonnet and Opus models, Matrix could already pull out and synthesize a credit agreement's covenants—the dense protections a lender writes in for itself. With Claude Fable 5, Hebbia is reaching for the rest of the job: the multi-step analysis on top of those covenants, comparing them against live monitoring data, flagging risks, all the way to a first draft of the covenant review and an internal memo. That review is something credit firms used to pay outside teams a great deal to produce by hand.

Claude Fable 5 enables Matrix, Hebbia's AI platform built for financial professionals, to take on longer-running, multi-step tasks like synthesizing credit agreement covenants.

What's next

Now that models like Claude Fable 5 can carry this work end to end, the comparison is the specialist hours it replaces.

Before AI, when a managing director needed a deck to pitch a CEO, it would take a junior banker 2-3 days to learn the company, pull financials, and build slides. In the pre-Opus days, the timeline to produce a first draft compressed by 12 to 24 hours, and with earlier Opus models on Hebbia, Mehta says, it dropped even further, taking about a day to run end-to-end. Hebbia has since codified the whole job into a Matrix that gathers the data across sources in a set of deterministic agentic steps, does the analysis, and builds the final deck, financial model, and internal research in a couple of minutes, so the banker can spend the time on which buyers to pursue and how to position them. Claude Fable 5 tightens it further, she says.

Decomposing the work into steps still matters, "no matter how brilliant the model is," because firms want control over which documents feed the analysis and how each step is built. So Hebbia is adopting the Claude Agent SDK to compose these jobs as smaller, repeatable, checked steps rather than a single model run.

"Compressing the deal lifecycle has a massive impact on a firm's ability to compete for those investments," Mehta says. She hears it in customer conversations. Two or three years ago the questions were defensive, about hallucinations and whether the math was right. "Today, those conversations have changed completely. They're: how can I automate more of my workflow? How do I sequence more steps together? How can I generate ten, fifteen, twenty slide decks in one click with high fidelity and consistency?"

Get started with Claude Fable 5.

More from this series: Rakuten and Cognition

Transform how your organization operates with Claude

Get the developer newsletter

Product updates, how-tos, community spotlights, and more. Delivered monthly to your inbox.

Please provide your email address if you'd like to receive our monthly developer newsletter. You can unsubscribe at any time.