Working at the frontier: How Thomson Reuters builds AI for high-stakes professional work

Joel Hron, CTO at Thomson Reuters, has spent years putting AI inside products trusted by lawyers and accountants. Here is why he considers Claude Fable 5 a critical evolution in what’s possible with AI for knowledge work.

‍

  • ProductClaude Platform, Claude Enterprise, Claude Code
  • DateJuly 8, 2026
  • Reading time9 min
  • Share

Thomson Reuters, a global content and technology company, has spent more than 175 years building trusted content and technology for professionals and institutions making consequential decisions. Today, that same mission is shaping how the company builds AI for legal, tax, accounting, compliance, and other high-stakes professional workflows.

"We're a technology company focused on professions that demand accuracy and precision," says Joel Hron, CTO of Thomson Reuters.

Its products are the reference tools those professions run on: Westlaw and Practical Law for legal research and practical guidance, CoCounsel Legal, Thomson Reuters' professional-grade legal AI platform, is designed to make legal professionals better at their jobs, with answers they can defend and outcomes that provide real value. Hron joined Thomson Reuters four years ago when his startup was acquired by the company, working at the intersection of product, technology, and strategy. In that time period, he says, AI has reshaped what it means to build software. Choosing the right technology partners has never been more important.

The bar for selecting which LLMs to use to power these products is unusually concrete. Hron and his team evaluate a new model by asking whether its work can withstand the level of professional review lawyers apply before relying on it in their work.

Evaluating models for legal work

Plenty of companies can build a legal AI tool, but far fewer can build one a lawyer would put their name on. Thomson Reuters brings three advantages to professional AI that general-purpose systems cannot easily replicate: authoritative content, deep domain expertise, and workflow integration.

The reason a lawyer can rely on a Westlaw answer is not the model on its own, says Hron. It is decades of curated case law, the work of 2,700+ domain experts across the globe who annotate and enhance that content every day, and the evaluations Thomson Reuters builds on top of models like Claude. "That human professional is still the one who is accountable for the end work product."

Claude is a valuable model partner, but the professional-grade system comes from the combination of Anthropic's frontier models with Thomson Reuters' authoritative content, deep domain expertise, workflow integration, and evaluation infrastructure.

Thomson Reuters describes this approach as Fiduciary-Grade AI™: AI grounded in authoritative content, shaped by deep domain expertise, and embedded directly into professional workflows, so outputs are transparent, verifiable, and defensible when the stakes are high.

That accountability is why verification matters more here than fluency. Thomson Reuters rebuilt legal research around agents tuned for "not just search and not just retrieval, but citation validation and verification." The requirement is a system that helps validate citations and surface sources clearly, so professionals can review, verify, and apply their judgment with confidence.

The change shows up in what customers report. Research that "would take dozens of hours," Hron says, now arrives "in a matter of minutes," giving professionals a high-quality starting point they can evaluate, refine, and act on. "Deep research has been a profound shift in how to think about legal research."

Building an agent-first product

For Thomson Reuters, building agents isn't about creating a smarter chatbot. It reflects a new way to deliver existing products. Hron and his team set out to teach an agent to use all the tools the company used to offer as standalone software. A single agent now has access to hundreds of company tools — simultaneously.

That shift changed how Thomson Reuters evaluated models. "Our big test for Claude is to really assess how good it is at making plans and using these tools effectively and correctly," he says.

CoCounsel Legal shows what that looks like. It used to run separate skills one after another. Rebuilt on the Claude Agent SDK, it now plans, delegates, and orchestrates across tools and content sources in real time, so a professional can define the outcome instead of dictating every step. Customer data remains protected and is not used to train third-party models.

Hron traces the choice back to how the two companies started working together. Thomson Reuters was one of Anthropic's earliest enterprise customers, and the deciding factor wasn't a benchmark. "The number one thing that spoke to us was Anthropic's approach to building enterprise AI," he says, citing transparency, safety, and responsible AI development. The first proof point was deep research in legal, built together as both teams noticed how Anthropic's engineers used the tools the way Thomson Reuters was already shipping them.

What knowledge work demands of a model

Product, operations, and business teams across the company use Claude Cowork for process automation and light prototyping.

Across those projects, Hron's team has settled on four things a model has to do before Thomson Reuters trusts it.

First, the model, as part of the CoCounsel Legal system, has to check its own citations. Rather than retrieve a source and move on, the system has to validate what it cites before presenting its findings to a human for final review and verification.

In this system, the model also has to hold steady across long chains of tool calls. Longer tasks demand better context management and dependable tool use over an extended run. A model has to keep the thread across many steps and many systems, so an agent finishes real work instead of stalling halfway through.

It also has to bring a person into the work, not just the answer. For the hardest jobs, Hron wants a model that will "bring the human into the loop of developing a work product rather than just relying on the agent to one shot an answer."

And finally, it has to free up time for work the Thomson Reuters team didn't have bandwidth to tackle before. Thomson Reuters is developing advanced drafting capabilities for complex legal work, including motion drafting, filings that professionals would otherwise "spend days or weeks perfecting," he says. The task "always required far too much context and precision" for earlier models. With Claude Fable 5, it's now within reach.

The ROI of AI

Hron takes a contrarian view on AI's return on investment, one other leaders rolling out models might find useful. "If you try to optimize too much for the rate of return calculation, you miss the forest for the trees," he says. He wants teams to feel the cultural and mindset shift before they tune for cost per task. Once that mindset shift happens, the returns follow on their own.

He still tracks traditional engineering measures like DevOps Research and Assessment (DORA) and time from idea to production, and he points to an internal error-remediation tool built on Claude that turned a production issue from three hours of root cause analysis into a four-minute fix. "The ability to get back to health within minutes versus hours is a material difference."

The deeper change, according to Hron, is to the work itself.

"The act of writing lines of code is no longer the job," Hron says of his engineers; the skills that matter most now are systems thinking, judgment, and taste. He sees the same pattern spreading past engineering, with AI making people "more T-shaped," able to reach across product, design, and finance rather than staying in one lane.

What's next

Employees at Thomson Reuters use Claude Code to get up to speed on code bases and build long-running agents.

Hron and his team are eager to push the boundaries with Claude Fable 5 and future Claude models: longer-horizon work, better context management, and tool calling they can count on across the chain of tasks an agent runs.

He is just as eager to use these models in his own work. Claude Code has let him "be far more technical again," coming up to speed on a codebase he hasn't touched in months within minutes rather than a day, and he turns to Claude Cowork to take on the perspective of a CFO or strategy officer and pressure-test ideas.

Those are the directions models like Claude Fable 5 are being built around, and for work that ultimately has to hold up in court, Hron sees that as the frontier worth pushing on next. After all, professional AI has to work in environments where being almost right is not good enough.

Get started with Claude Fable 5.

Transform how your organization operates with Claude

Get the developer newsletter

Product updates, how-tos, community spotlights, and more. Delivered monthly to your inbox.

Please provide your email address if you'd like to receive our monthly developer newsletter. You can unsubscribe at any time.