Working at the frontier: How Rakuten builds agents overnight with Claude Fable 5

Yusuke Kaji, General Manager of AI for Business at Rakuten, has been testing Claude models since Sep 2024. Here’s why he thinks Claude Fable 5 is a step change for long-running enterprise agents.

  • ProductClaude Code, Claude Cowork, Claude Platform
  • DateJuly 20, 2026
  • Reading time9 min
  • Share

As General Manager of AI for Business at Rakuten, Yusuke Kaji’s job is to “find the seeds of transformative innovation and scale them across the company.”

One of those seeds was Claude.

Since March 2025, Rakuten has used Claude to speed up software development with Claude Code, stand up agents across its business functions, and power AI features for millions of customers. According to Kaji, Rakuten chose to partner with Anthropic for its enterprise focus, leadership, and product taste.

Across nearly a dozen model launches, he's watched the work he can hand to an agent keep growing: first using Claude Code to ship production software, then building custom Claude Managed Agents for teams across the company. He likens testing out new models with embarking on a “new quest.”

“The way a good leader prepares stretch goals for their people, we prepare stretch tasks for a new Claude,” he adds. “Maybe Claude is nudging us to stretch, too."

When he tested Claude Fable 5, he knew something felt different. The model could run on its own for far longer than its predecessors, and for the first time, checking its own work and completing nuanced tasks overnight while Kaji slept.

That extra autonomy is what lets Rakuten hand its agents bigger, longer-running jobs, and transform the way they work.

Building an AI-native workforce

Rakuten is remaking itself around AI, a project it calls AI-nization – their company-wide effort to infuse AI into everything they do for customers, business partners, and employees. When Claude Managed Agents arrived, Rakuten deployed agents across product, sales, marketing, and finance inside a week, plugged into Slack, Microsoft Teams, and the company's own task system.

For Kaji and his team, the constraint about building agents used to be who could write code; now, it's who understands the business problem.

"The modern corporation is designed to minimize the cost of communication," he says. "I believe agents like Claude Code can shine when we work with them to minimize the cost of new innovation as well, like a quick transition from idea to production." Give a capable person agents that hold context and taste, and "it allows the hidden talent to unlock their potential and scale their potential 100 times more."

But running agents in every function around the clock surfaces a new constraint: human judgment. While Rakuten's agents close issues roughly 10x faster across every domain, the number of tasks the organization takes on keeps rising. Adding more agents doesn't add judgment. So the faster the agents run, the more the organization's progress depends on a person closing the loop.

Powering agents that run for hours, unattended

For most builders, the hardest part of building long-running agents is setting them up to succeed with minimal oversight. Connecting it to the right tools and context is one thing, but in Kaji’s experience, there were always limits to how long an agent could go without needing a human in the loop to validate its work.

Before Claude Fable 5, setting an agent loose on a multi-hour task without human oversight was always a gamble. "If they choose the right path in the first step, everything is fine," Kaji says. "But if they choose the wrong direction in the first pass, the agent spends significant time to fix the path, or even fails to reach the destination." On a job meant to run five hours or a full day, one early wrong assumption could burn the entire run, and the only way to catch it was a person checking in.

The failure mode was a lack of self-verification. Any model can take a wrong first step. The problem with earlier models was that they didn't check their own work as they went, so an early wrong turn went unnoticed. It compounded over the run and produced a suboptimal result hours later.

According to Kaji, Claude Fable 5 changes the calculus for days-long agentic runs because it checks its own work as it goes, far more often than any prior model.

"We tested Fable, and we love its capability for self-reflection and self-verification," Kaji says. "Compared with previous models, it understands its mistake before I point it out at 2 a.m. or 3 a.m.—so that I can sleep."

What sets Claude Fable 5 apart

Kaji’s team cite three behaviors that distinguish Claude Fable 5 from its predecessors, and signal a step-change in frontier intelligence:

  • It re-checks its own assumptions. When the state of the task changes midway, Fable 5 notices and corrects a wrong assumption before acting on it, rather than committing to a bad path and discovering it hours later.
  • It returns to first principles at each step. It re-validates against the original intent without being told, the course-correction Kaji used to have to make himself when a run started down the wrong path.
  • It matches the team's taste. Even with minimal guidance, its judgment on ambiguous calls lines up with theirs. Kaji has a name for this, a term he coined: taste alignment. "Taste alignment is smoother with Fable than any previous model from your company, or any other model we’ve used."

Most importantly, longer autonomy changes the unit of work Kaji can delegate.

“Before Fable, we had to break work into well-defined chunks for the agent to execute," he says. Now he can hand over a whole task and run several at once.

Claude Fable 5 changes what happens in between. It reflects at each step, catches a bad early assumption, and finds its own way back to first principles — re-navigating to the right outcome without anyone steering it. Because the model self-corrects mid-run, sign-off becomes feasible for the first time, and the unit of work Kaji delegates shifts from the task to the decision. The agents also carry memory between runs: "Our agents with memory remember what went wrong in past sessions and avoid repeating those mistakes."

As a result, the absolute number of tasks keeps climbing, but the ones that truly need a human stay at a focusable level. Not having to jump in and steer mid-run is, he says, is the biggest productivity win of all—it lets his team spend its time on the decisions only people should make, and keeps an AI-native organization accelerating instead of stalling on human course-correction.

Balancing cost and efficiency

Frontier capability comes at a frontier price, and Kaji is direct that cost decides how widely he can deploy.

"As a large enterprise, we want to balance intelligence and cost," he says. His team measures task completion ratio alongside cost per task, then sends Fable 5 the work where the extra capability changes the outcome and lets smaller models keep the rest.

For Kaji, two things make the math work in Fable 5's favor: it gets more done with fewer tokens and fewer wrong turns, and it needs less hand-holding.

What’s next

The frontier Kaji is testing now isn't individual speed. It's getting agents to coordinate people. Claude Code has sped up his own work and his colleagues', but the hard part of any organization is the alignment between people, matching one person's context and taste to another's. He's exploring agents that "coordinate or organize, more like a manager," holding the nuance that usually gets lost between team members.

"We do not see AI agents as future colleagues or competitors. They are systems around us." And he holds Anthropic to its own advice, that you should build for the model coming in three or six months rather than the one in front of you.

"I think we as a society still haven't found the model–task fit yet for Claude Fable 5," he says, "but it already stands out as a model that crossed the line and came over to our world.

Get started with Claude Fable 5.

Transform how your organization operates with Claude

Get the developer newsletter

Product updates, how-tos, community spotlights, and more. Delivered monthly to your inbox.

Please provide your email address if you'd like to receive our monthly developer newsletter. You can unsubscribe at any time.