Working at the frontier: Why Base44 trusts Claude Fable 5 with their most challenging engineering work

Yoav Orlev, Head of Product at Base44, joined the vibe coding platform as its first employee and has seen his team build on every Claude model since Sonnet 4. Here's why he thinks Claude Fable 5 is the first model that reasons about software the way a senior engineer would, and what that frees the rest of his team to build.

  • Product Claude Platform
  • Date July 15, 2026
  • Reading time 6 min
  • Share

Base44 is a vibe-coding platform that allows anyone, regardless of technical ability, to build full stack applications and websites. Its customers range from small businesses with no developers to companies using it to build full SaaS products.

Yoav Orlev, who joined Base44 as its first employee and now runs product, says one of the most satisfying parts of his work is seeing what small businesses can do with the platform for which they otherwise lacked the time, budget, or knowhow, whether that’s building a digital storefront or a shift-management application for restaurant staff. His team’s mission is to keep widening their product’s capabilities while keeping it usable for everyone.

The Base44 product and engineering teams have always moved quickly, especially when shipping small or medium-scope features. But any changes to the platform’s core that touch multiple interdependent parts could only be entrusted to the most senior engineers.

One such bottleneck was Base44's system prompt and its hundreds of permutations, which vary by whether someone is on their first app or their fifth, a free user or a subscriber, and by the category and features of the app being built. Another was changing the native mobile infrastructure, which only engineers with mobile expertise could do.

Earlier Claude models, which have powered Base44’s app generation engine since it launched in early 2025, couldn't be trusted with that work, Orlev suggests. When a model got stuck on an error, for example, it would keep working the spot in front of it instead of recognizing the fix probably already existed elsewhere in the code and searching for it.

“The decision on what to do next is a crucial one and most of the time [earlier] models would take, I would say, a naive approach,” he says.

Claude Fable 5 was the first model the team tested that could reason as if it had an understanding of how software is built, Orlev says.

Trusting Fable 5 with the most complex product and engineering jobs

Base44 runs each new Claude model through evals across different app types, measuring latency, cost, and build errors. The team also runs tests like building a Minecraft clone to see how a model handles game physics and mechanics.

With Claude Fable 5, two things stood out: it finished tasks in far fewer turns, and it built more complete apps from the first prompt, including the edge cases that earlier models skipped.

So the team pointed it at a task they had previously reserved only for the most senior engineers: rebuilding the Base44 system prompt. After about an hour of back-and-forth questions, Claude Fable 5 ran on its own for four hours and returned 90% to 95% of what they needed. Using its A/B testing infrastructure, the team was then able to measure and ship these changes that afternoon. And while Claude Fable 5 worked, it even flagged a gap in Base44's own evals: the team wasn't testing for cache hits, even though a prompt change can break the cache, and at the scale of millions of users that drives up cost. The model raised a blind spot and corrected it.

When Claude Fable 5 got stuck on a change to the harness behind Base44's in-app agent, it reasoned that the same problem had probably been solved elsewhere in the codebase, went to investigate that part, and came back with the fix. "This reasoning of 'this probably has been solved somewhere else, so I should go there to investigate' is something we haven't seen so often in other models," Orlev says.

Orlev compares working with Claude Fable 5 to working with a senior engineer. While a junior engineer needs every step specified and constant checking, you only need to brief a senior one on the goal and the why.

This type of work extends beyond the engineering team, too. When a product manager wanted to bring native mobile app building inside Base44, he pointed Claude Fable 5 at the job and after roughly two and a half hours had a working environment that was about 90% of what the team needed to move to production.

Before Claude Fable 5, this type of work had to wait for Base44's top three engineers or a specialist to free up. Now, the model executes tasks while Orlev's team reviews, tests, and approves the code before shipping it.

Claude Fable 5 gives Base44's product, engineering, and design teams confidence to build more ambitious parts of their Superagents platform.

What’s next

As Claude model capabilities advance, so do the Base44 team’s goals for the platform. The team aims to turn Base44 from a tool that builds apps into one that also helps people manage and grow what they've built. Base44 Superagents, now public, run workflows around those apps.

Knowing that they can trust Fable 5 with complex tasks, Orlev now encourages product managers and designers to build in parts of the platform they were previously not willing to touch for fear of breaking anything.

“Fable has given us the confidence to make bolder moves with the business,” Orlev says. “It’s bringing the product to a whole new area and possibilities that before that we were, I would say, scared to do.”

Get started with Claude Fable 5.

Transform how your organization operates with Claude

Get the developer newsletter

Product updates, how-tos, community spotlights, and more. Delivered monthly to your inbox.

Please provide your email address if you'd like to receive our monthly developer newsletter. You can unsubscribe at any time.