Working with Claude Fable 5 in Claude Cowork

Claude Fable 5 can carry long, complex work on its own. Here’s how to get the most out of it in Claude Cowork, starting with as little as an idea and getting to finished work.

  • ProductClaude Cowork
  • DateJuly 16, 2026
  • Reading time16 min
  • Share

Claude Fable 5 is Anthropic’s most capable generally available model, built for long-running, complex and asynchronous work. Claude Fable 5 is particularly effective carrying out multi-step workflows (such as conducting deep research that it incorporates in a first-draft memo, performing due diligence before generating board presentations, or going through a folder to redline multiple contracts, to name a few) on its own for extended periods of time, testing and evaluating its results as it goes.

Maximizing the model’s capabilities requires a change in how you work with it. As models improve over time, we've refined our recommendations for getting more out of Claude, including prompting best practices, providing context, and building skills that capture repeatable processes like weekly team updates, sales call prep, or customer feedback analysis. Those practices still matter with Claude Fable 5, in fact, the model performs even better with them in place.

Claude Fable 5 applies your context, preferences, and skills across entire tasks, even those that take days to complete, while previous models may have lost track over long stretches and needed reminding. Working with it resembles working with a highly capable colleague: you explain the situation, agree on what a strong final result looks like, and let your colleague work. Less of your time goes to checking each step, so more of it can go to deciding what the work should be.

Our prompting guide for Claude Fable 5 provides a detailed list of capability improvements and recommended behavior and prompting changes. In this article, we cover how some of those apply to Claude Cowork, Anthropic’s agentic AI system for knowledge work.

How Claude Fable 5 complements Claude Cowork

Claude Cowork is built for creating finished work. Give it an objective, and it manages the rest, even when the task is large and complex. A big job gets broken into parts that run at the same time, each with its own subagent, a separate instance of Claude that takes one part of the job to complete and reports back. That is how Claude gets through large amounts of information quickly. Claude also manages large tasks by setting a plan at the start, and it can check its own results against it as it goes.

Claude Fable 5 has a wide lead over our other models on long, complex tasks and Claude Cowork tasks are often exactly that, with dozens of steps, each building on the last. Take a project like building next year’s budget based on this year’s actuals. Claude gets access to and reads the spreadsheets, pulls the run rates, projects each line, reconciles the projections against targets, and writes the summary. If it misreads a run rate early, the error will flow into each projection after it. Claude Fable 5 plans the workflow before starting and checks results as it goes, so it can catch the misread number while the job runs and correct it.

Decide when to use Claude Fable 5

Claude Fable 5 isn’t the default model in Claude Cowork; you need to select it. As of the time of publication, the default is Claude Sonnet 5, and it is the right choice for everyday tasks you yourself would handle in quick passes. Claude Opus is a dependable choice for deep work with a clear shape, where you know what the end result looks like. Claude Fable 5 is for the projects that feel the most complex or ambiguous, and may have been out of reach for prior models. It spends more time thinking and more of your usage limits, but that may be worth it on work that’s time-consuming or costly to get wrong. We recommend that you reserve Claude Fable 5 for your most important work, especially jobs that use multiple tools and require a series of judgment calls.

You can further tune your choice with Claude’s effort setting. At higher effort, Claude Fable 5 plans more before it kicks off a job and checks in more throughout its run. Keep effort higher for complex or multi-step projects you expect Claude to complete from beginning to end. At lower effort, you’ll get a faster response, while still taking advantage of Claude Fable 5 intelligence. Consider using it for tasks that still need frontier judgement, but not deep explorations, such as agentic runs made of many easy steps or work where the result is easy for Claude to check. In our testing, Claude Fable 5 at lower effort often matched or exceeded the performance of earlier models at their highest effort levels. For a more detailed look under the hood, we explain how model choice and effort interact in Claude Code.

It’s also worth noting that Claude Fable 5 comes with a new set of classifiers: separate AI systems that detect potential misuse in requests related to cybersecurity or to biology and chemistry. When they trigger, the response is automatically handled by Claude Opus 4.8 instead, and users are informed whenever this occurs. Opus 4.8 is a highly capable model in its own right, and the chat stays on Opus from there; start a new one to get back to Claude Fable 5. We tuned these safeguards conservatively so we could release a Mythos-class model for general use both safely and quickly, so they'll sometimes catch harmless requests, including phrases in Claude Cowork that only touch on related topics. We're working to reduce these false positives as we refine the safeguards.

Start with as little as an idea

When you kick off a task, you don't always know what you're trying to accomplish. That early stretch is where Claude Fable 5 can be a powerful thought partner, and in Claude Cowork it works from your skills, tools, and knowledge.

For example, if you see a news announcement relevant to your industry or company, you can ask Claude: "Here's the announcement, tell me what changes for us, considering everything you know about my organization." You read the output and as you start to develop a strategy, Claude builds a plan to produce the assets that you need, starting in the same conversation in Claude Cowork where the brainstorming happened.

Brainstorming in Claude Cowork gives the model your real material to think with: it can read the files you've shared and use the tools you've connected while you talk, so it can offer relevant suggestions. It notices gaps in an idea while the idea is still easy to change, and it shows you directions you hadn't considered. And when the task begins in the same conversation, Claude Fable 5 already carries the goal you settled on, the constraints you named, and the decisions you made along the way.

For example, a data scientist at Anthropic came to Claude Cowork with an idea for a new analytics dashboard while the team was still figuring out what it should show. Because Claude Fable 5 could read the team's usage data during the conversation, it knew which problems take weeks to get noticed, and it ranked the metrics that would have caught them sooner. By the end of the conversation, the data scientist had a shortlist of metrics worth adding and a clickable prototype.

Here are two prompts that can help you evolve your idea into an output:

  • Ask Claude to interview you: “Before you start, ask me everything you need to know to get this right.”
  • Ask for directions: “Here is roughly what I want. Give me three ways you could take it, with a quick sample of each.”

Provide context with your constraints

Context is the information Claude works from, and in Claude Cowork that means your prompt, whatever files and folders you’ve shared, and any tools you’ve connected, such as Asana, Hubspot, Jira, Slack, or others.

When you give Claude Fable 5 a task in Claude Cowork, think of how you'd brief a colleague on a report. You wouldn't hand them a list of rules, but chances are you'd tell them who it's for, when it's needed, and what it has to accomplish, and trust them to make good decisions from there. Claude Fable 5 works the same way.

Constraints are still useful: "keep it under two pages and use plain language" is a fine instruction. But a constraint only tells Claude what not to do. Context tells it what the work is for, so it can make the right call in situations your constraints didn't anticipate.

Claude Fable 5 handles long, multi-step tasks well partly because of this context: when a question or decision point comes up while it works, it looks for the answer in the context you shared. It also uses that context to check its own work as it goes, so give it something concrete to judge against, such as an early draft of a report and the final version, and Claude will work out what your standards are based on what changed between the two.

Context also gives Claude an understanding of your situation, so it can infer or find details you never specified in the prompt. Sharing additional context lets Claude search through a wider base of knowledge than you could fit in a prompt.

One thing to note about chats with lots of context: in order to stay caught up, Claude reads the whole conversation again with every new message you send, so a long conversation may use more of your usage. It helps to start new tasks in a fresh conversation. Scheduled tasks count towards your limit too, so check yours occasionally and turn off any you no longer need.

Delegate larger, more complex jobs to Claude Fable 5

You may be used to breaking a task into parts and prompting Claude for each one. Claude Fable 5 needs far fewer of those intermediate prompts, so you can delegate complete jobs in Claude Cowork.

You should still write out the steps yourself when the process matters to you, for example if a metric has to be calculated the exact same way each time. But if the outcome is what matters, describe the goal and let Claude do the rest. A step-by-step prompt can also limit it to the steps you thought of; a goal gives it room to find a better path.

Delegating in Claude Cowork means handing Claude a decision you would normally make yourself. Here are three ways you can do that:

  • Delegate the approach: Give Claude the material and describe the outcome you want, for example, "Here is last quarter's customer feedback. Find out why cancellations rose and what we should change." There may be several reasonable ways through that folder, and the right one depends on what's in the feedback. That's a choice Claude Fable 5 makes well: it reads everything, picks an approach, and checks its conclusion against the feedback before bringing it to you. You can judge the answer without needing to specify the details of how it gets there.

  • Delegate the procedure: A skill teaches Claude a procedure your team uses—how you build a report, format a deck, run an analysis. You don't need to say which skills to use or in what order. Say "put together the quarterly review the way we always do it," and Claude Fable 5 picks the right skills at the right moment.

  • Delegate the timing: For work you want repeated, describe the outcome and Claude will set up the schedule and turn it into a recurring task: "I want to start every Monday knowing what changed in the pipeline and what needs a decision."

Bring Claude Fable 5 harder work than you're used to giving AI, even work you assumed wasn't possible. Even if the work is messy or unclear, or could take hours or days to finish. Describe it and see whether the model can work at that level. Pick an outcome you're responsible for and say how you'd judge it, then let Claude propose the steps to get there. Some of this work may turn into a scheduled task that runs on its own. Claude can save the procedure as a skill and put it on a schedule, working through the tools you're already connected to.

Review Claude’s thought process

Part of what lets Claude Fable 5 carry long work is that it knows how to set and follow a plan well. In Claude Cowork, you can see that plan while Claude works: the panel beside the conversation lists what it intends to do, then the files it's reading and writing and the tools and skills it's using.

That panel is your chance to catch problems and redirect early. A mistake you'd otherwise find in the finished output instead shows up as one wrong step in the plan. You can correct the plan in one sentence and Claude adjusts without starting over.

When the work is finished, review it the way you would a colleague's: open the files Claude produced and read them. If something appears off, the record of the run is still in the conversation. Scroll back through the steps Claude listed as it worked, including the files it read and the tools it used, and expand its thinking to see the reasoning behind a decision. Or ask directly: "Where did this figure come from?" and Claude will point you to the source.

Start with work you know how to verify, like the first draft of next quarter’s plan for your team. If you know the priorities well, you can quickly tell if Claude’s pass holds up. Delegate bigger jobs as the results prove reliable.

Invest in your Claude Cowork setup

A more capable model raises the value of each connection you’ve made, from the folders you’ve shared to the tools your team works in. Here are our recommendations for giving Claude Fable 5 the context it needs to do its best work:

  • Connect your tools: Connect Claude to the tools you use daily first, like your email, calendar, documents, or your team's chat. Each connection widens what Claude can do without you copying things in. Claude Fable 5 is good at deciding when a tool is worth using: with your tools connected, it notices when the answer is in your calendar or a chat thread and goes to get it, instead of waiting to be pointed there.
  • Tune the writing to your voice: Each new model arrives with its own writing defaults: voice, length, and phrases it reaches for first in its outputs. You may notice Claude Fable 5 has certain defaults, such as more terse or hard to follow writing style in longer sessions. Voice, tone, and style can easily be customized; you can tailor them to your preferences by prompting or adding them to your project instructions. For example, you can add something like "use plain, straightforward, direct language." If you use memory, check occasionally what Claude has saved about your writing preferences. For documents where you want a specific voice, use connectors or existing files to have Claude read through your past writing and save what it finds as a skill it can call on the next time you do similar work. We've found Claude Fable 5 follows standing instructions more closely than earlier models, and is better at using saved material when needed.
  • Revisit what you set up for earlier models: Saved instructions, like Skills and memory files, written for an earlier model often carry corrections that model needed. Carried forward, old corrections can constrain a new model. Ask Claude Fable 5 to do an audit: 'Go through my skills and saved memory. Which still fit, and which were written for an older model?'

What comes next

As frontier intelligence continues to evolve, Claude Cowork will become increasingly capable, enabling even longer running work and unlocking additional knowledge work use cases. Learning how to prompt, manage context, check Claude’s work, and delegate tasks will help you take advantage of all Claude Fable 5 and future models have to offer.

This article was written by Josefina Albert on Anthropic’s Education team.

Get started with Claude Cowork today.

Transform how your organization operates with Claude

Get the developer newsletter

Product updates, how-tos, community spotlights, and more. Delivered monthly to your inbox.

Please provide your email address if you'd like to receive our monthly developer newsletter. You can unsubscribe at any time.

Working with Claude Fable 5 in Claude Cowork | Claude by Anthropic