Workload Authorization Grant: an open standard for secure agent access

  • Product Claude Managed Agents, Claude Tag
  • Date December 8, 2026
  • Reading time 5 min
  • Share

Today we're introducing support for Workload Authorization Grant (WAG), an open standard built on OAuth that lets agents access tools and systems with a traceable identity and scoped access. This gives enterprises more control and visibility over their agents, making it easier to scale them securely.

WAG is co-authored by Anthropic and is supported in Claude Tag and Claude Managed Agents in beta.

Agents need their own credentials for scalable and secure access to systems

Authorization today often assumes a person is behind every request. This works when an agent acts for one person and can use their sign-in, but it breaks down when agents work on behalf of teams and organizations, where they often rely on a shared API key or a service account. When credentials aren't tied to a single agent:

  • Systems can't tell which agent is calling
  • Agents often get more access than they need
  • Cutting off one agent means replacing the key for all of them

With WAG, each agent gets its own short-lived credential from its platform, such as Claude Tag or Claude Managed Agents. The agent presents it to a system's authorization server, which checks that it came from a trusted platform and returns an access token. There are no shared keys, and access is scoped to the agent's permissions.

This approach gives enterprises more visibility and control. Each agent can be traced across systems and given only the access required. With no shared key, access can easily be revoked without affecting other deployments.

Agent platforms, MCP servers, and identity providers add support

WAG is an open standard, so any agent platform, MCP server or identity provider can adopt it:

  • Agent platforms issue WAGs so agents can operate across an organization with access their security team can see and control. Claude Managed Agents issues WAGs from a credential vault, so long-running agents can reach MCP servers without stored API keys. In Claude Tag, admins use federated agent access to choose which Slack channels can reach a system.
  • MCP servers accept WAGs so agents can take actions in them, with every request tied to a specific agent. Datadog and PostHog support WAG in their MCP servers. Datadog's agents, built on Claude Managed Agents, use WAG to sign in to its MCP server and complete tasks for users.
  • Identity providers sit between agents and MCP servers, so a server only needs to trust a company's identity provider, rather than every agent platform separately. Defakto, an agentic IdP, supports WAG today, and Okta is building support.

CVS Health uses WAG to connect agents built on Claude Managed Agents to its internal MCP servers. By adding this setup to its supported reference architecture, teams across the organization can build agents without an administrator setting each one up by hand.

Built as an open standard

WAG is proposed as an IETF draft, co-authored by engineers from Anthropic, Defakto, Okta, OpenAI, and Ping Identity. It builds on OAuth, the standard most apps already use to grant access. We encourage developers of agent platforms and MCP servers to learn more about supporting WAG.

Getting started

WAG is available today as a public beta in Claude Tag and a private beta in Claude Managed Agents for hosted and self-hosted deployments. To get started, explore the docs for Claude Tag or request access for Claude Managed Agents.

If you're building an MCP server, you can learn how to accept WAGs from Claude Managed Agents, or add support for any agent platform using the protocol extension.

To adopt WAG in an agent platform or other tool, read the specification and follow its development on GitHub.

Transform how your organization operates with Claude

Get the developer newsletter

Product updates, how-tos, community spotlights, and more. Delivered monthly to your inbox.

Please provide your email address if you'd like to receive our monthly developer newsletter. You can unsubscribe at any time.