Secure access to the Claude Platform with Workload Identity Federation

  • ProductClaude Platform
  • DateJune 17, 2026
  • Reading time3 min
  • Share

Workload Identity Federation (WIF) is now generally available on the Claude Platform. WIF is compatible with any OIDC-compliant identity provider and covers all Claude API endpoints, including when accessing the endpoints through our first-party SDKs and Claude Code.

With WIF for workloads and ant auth login for interactive sessions, developers never have to handle a static API key when building with the Claude Platform.

How Workload Identity Federation works

WIF replaces static API keys with short-lived, scoped credentials issued at request time. Whether you're a two-person startup running GitHub Actions or an enterprise with detailed credential policies, you can now authenticate with the Claude Platform the same way you authenticate with the rest of your stack.

With WIF, there are no static Anthropic credentials to create, rotate, or leak. Workloads authenticate with the identity they already have: an AWS IAM role, a GCP or Kubernetes service account, an Azure managed identity, a GitHub Actions token, Okta, or other OIDC-compliant providers.

We're also introducing service accounts to the Claude Platform, so each workload can have its own identity, roles, and audit trail instead of a shared API key. First, a federation rule binds an external identity to a service account. Then, when a workload requests access, the Claude Platform verifies the workload's signed OIDC token, matches its claims against your federation rules, and issues a short-lived access token bounded by the service account's roles. Every exchange and request is recorded against that service account in your audit logs.

Set up your first workload in minutes

The Claude Console has a guided setup flow for configuring workload identities. The setup validates each step and finishes with a test command that confirms your workload can authenticate.

Run your whole organization without static keys

WIF is compatible with the Admin API for organization management. Federation rules can be configured for least-privilege access through fine-grained scopes.

Federation configuration is also fully programmatic for organizations operating at scale. New Admin API endpoints let you create and update issuers, service accounts, and federation rules.

Getting started

API keys work alongside WIF, so you can migrate one workload at a time. Read the setup guides for each identity provider, or open the Claude Console to connect your first workload.

Transform how your organization operates with Claude

Get the developer newsletter

Product updates, how-tos, community spotlights, and more. Delivered monthly to your inbox.

Please provide your email address if you'd like to receive our monthly developer newsletter. You can unsubscribe at any time.