Workspaces in the Anthropic API Console

Workspaces make it easier for developers to manage multiple Claude deployments at once.

  • ProductClaude Platform
  • DateSeptember 10, 2024
  • Reading time3 min
  • Share

We're introducing Workspaces in the Anthropic API Console to help developers efficiently manage multiple Claude deployments. Workspaces are unique environments that enable you to organize resources, streamline access controls, and set custom spend and rate limits on a more granular level.

Managing multiple deployments

For developers using Claude across different environments—like development, staging, and production—and different use cases, Workspaces provide an abstraction layer for your overall organization and individual API keys.

Product image showing different workspaces

With Workspaces, you can:

  • Set granular spend limits: Implement monthly spend limits on a per-workspace basis, giving you fine-grained control over your API usage costs.
  • Group related resources: Organize API keys, usage data, and settings into logical groups that align with your projects or environments.
  • Manage rate limits: Adjust rate limits for each workspace independently, while staying within the overall organization rate limits, to better manage the load across various deployments.
  • Streamline access control: Improve account security by assigning user permissions at the workspace level.
  • Monitor usage efficiently: Gain insights into API usage and costs broken down by workspace, making it easier to track and optimize your resource allocation.

Getting started

Workspaces are now available to all Anthropic API users in our Console. To get started, you can create a Workspace with a workspace-scoped API key here. To learn more, explore our detailed guides in our Help Center.

Transform how your organization operates with Claude

Get the developer newsletter

Product updates, how-tos, community spotlights, and more. Delivered monthly to your inbox.

Please provide your email address if you'd like to receive our monthly developer newsletter. You can unsubscribe at any time.