What’s new in Claude: Turning Claude into your thinking partner

Over the past several weeks, we've released features that help Claude transform your most creative ideas into finished work. Here's how.

  • Product Claude apps
  • Date November 20, 2025
  • Reading time 3 min
  • Share

Your best work doesn't happen all at once. It starts as a rough idea, then takes shape through conversation, iteration, and building.

We’ve shipped a lot of new features in Claude over the past few months—memory, voice, file creation, and more. Together, they add up to something bigger: Claude as a thinking partner. Now, Claude isn’t just answering questions but staying with you through the messy process of thinking and building. Here’s how it works.

Remember your conversations

A good thinking partner doesn't make you start from scratch every time. Claude now keeps track of your preferences, projects, and working style with memory, so context carries forward across conversations. Tell Claude you prefer prose over bullet points, or that you're planning a Q1 launch, and it'll remember.

Think out loud

Sometimes you need to talk through an idea before it's ready to write down. Voice mode lets you have natural conversations with Claude on mobile, for brainstorming, quick questions, or working through problems. Dictation is available on mobile and desktop when you'd rather talk than type.

Work wherever you are

A thinking partner isn't useful if it's stuck in one place. Claude now meets you where you're working: on mobile to draft messages, create calendar invites, or make plans using your location.

In your browser with Claude in Chrome to handle forms, extract data, and automate repetitive steps. And connected to tools like Notion, Canva, Slack, Linear, Figma, and more so Claude can pull in context and take action directly.

When you're ready to build, Claude can run analysis, create polished documents, spreadsheets, and presentations, or help you prototype websites and interactive tools right in the conversation.

No matter where you start, Claude helps you get it done.

Try Claude today.

Transform how your organization operates with Claude

Get the developer newsletter

Product updates, how-tos, community spotlights, and more. Delivered monthly to your inbox.

Please provide your email address if you'd like to receive our monthly developer newsletter. You can unsubscribe at any time.