Zero data retention with Enterprise Frontier Safeguards is now in beta
Over the past few months, we've been developing Enterprise Frontier Safeguards (EFS) for our business customers. EFS provides state-of-the-art detection of sophisticated misuse, while remaining compatible with zero data retention (ZDR): neither Anthropic nor any cloud providers retain enterprises' data.
Since we announced EFS in September, we've been developing it further with over 100 of our customers—including a quarter of the Fortune 100 and many companies in industries with strict rules on data visibility (like healthcare, financial services, and law). Leading enterprises like Bridgewater, Salesforce, and Stripe have been evaluating EFS in private beta.
“Enterprise Frontier Safeguards gives us exactly what we asked for: our logs stay in a Wells-managed environment under Wells-managed keys. We keep custody of our data while Anthropic operates the detection. That split is what lets our teams put frontier models to work safely and meet our obligations to customers, employees, and regulators. We helped shape these safeguards because our industry needs them.”
“Where we have regulated or highly sensitive data, having Enterprise Frontier Safeguards with zero data retention will allow us to confidently accelerate our AI deployment across those highly regulated and sensitive client engagements.”
“As a company that runs critical infrastructure, safety matters as much to us as model capability. We need a solution that gives us strong safeguards while allowing us to keep our data in our own account. Enterprise Frontier Safeguards delivers just that.”
“At Stripe, protecting customer data is foundational to how we operate. Anthropic’s Enterprise Frontier Safeguards will enable us to use frontier models with added protection against misuse. It will also let us retain conversation logs in Stripe’s AWS environment, with access and review governed by Stripe’s security controls.”
“With EFS, customers can keep sensitive data in their own environments, protected with their own encryption keys, while still preserving the specialized safety mechanisms frontier capabilities require. That balance, keeping enterprises in control of their data without abandoning frontier-model safety, is critical to broader adoption of advanced AI in security-sensitive organizations like Cisco.”
Now, we're opening up EFS in public beta. In this post, we explain how EFS works in more detail, how it stays compatible with ZDR, and how businesses can join the beta program.
How EFS provides automated safety monitoring with ZDR
Customers who rely on legacy ZDR are protected by Claude's classifiers: our real-time safeguards that screen individual requests to assess whether they might cause harm. But sophisticated attacks generally occur across multiple queries—and any single request might, in isolation, look harmless.
For example, our September threat intelligence report describes an operation against roughly fifty organizations in which an AI agent divided the work of an attack among many other agents running in parallel. It saved the credentials it had harvested between sessions, so that the attackers could easily resume their campaign. Viewed one request at a time, this attack would have appeared as separate, more benign tasks.
To catch attacks like these, we use a second defensive layer, known as automated safety monitoring. This layer looks for patterns of misuse across many requests. Through EFS, Anthropic can provide automated safety monitoring without storing any customer data. Instead, our automated safety monitoring system analyzes data stored entirely on infrastructure controlled by our customers.

When automated safety monitoring finds a risk, it creates a Safety Case for you to review. These cases can be read from your cloud storage or through an API, and can be integrated with security information and event management systems. They do not include inputs and outputs.

Once it's set up, automated safety monitoring can help your team detect intentional misuse that could lead to serious harm (like offensive cyber operations). It can also help detect agents that take actions beyond a user's intentions, such as—in extreme cases—using a software exploit to access an internal database or external system.
Zero data retention and EFS
With EFS, you bring your own storage for storing inputs and outputs. Neither Anthropic nor your cloud provider keeps a copy of your data once it is delivered to storage you control. This provides you the following guarantees:
- Zero data retention. Neither Anthropic nor your cloud provider retains your data. You bring your own storage and store your own data. Inputs and outputs are deleted promptly after they're written to your own storage. You configure your own access policies and audit logging, and encrypt safety data with your own keys.
- No operator human review. Neither Anthropic nor your cloud provider personnel access your inputs and outputs. Only automated safety monitoring can access this data.
- We never train on your data. Inputs and outputs are used only for automated safety monitoring, never for model or classifier training.

You can use EFS through the Claude Platform, Claude Platform on AWS, Amazon Bedrock, or Claude on Google Cloud. When you use EFS through Amazon Bedrock or Claude on Google Cloud (Google Managed), it's operated by your cloud provider, and the end-to-end data flow stays within that cloud's boundary.
You can use Amazon S3 or Google Cloud Storage in your own account for your storage, depending on where you use Claude. Your cloud provider bills you for that storage as usual, including reads, writes, and key operations (plus any applicable network transfer).
Get started
EFS is available on the Claude Platform, Claude Platform on AWS, Amazon Bedrock, and Claude on Google Cloud. Support for EFS in Microsoft Foundry is coming soon.
Eligible customers will be notified with instructions on how to get started. Read our developer docs to learn how to set it up, and our security whitepaper (opens in new tab) for how the architecture works, or deploy it through consulting partners like Accenture, Deloitte, KPMG, and PwC.